---
title: App Attest for iOS and macOS apps
url: https://platform.claude.com/docs/en/manage-claude/app-attest
description: Let genuine installations of your iOS or macOS app call the Claude API directly from the device, using Apple's App Attest service.
---

App Attest authenticates iOS and macOS apps that call the Claude API directly from the device, with usage billed to your workspace. This page explains how App Attest works, how to register your app in the Claude Console, and how to revoke an app integration.

Apps use App Attest through the [Claude for Foundation Models](https://github.com/anthropics/ClaudeForFoundationModels) Swift package, which is in beta: it requires the OS 27 betas, and APIs might change during the beta. For the Swift configuration, see [Apple Foundation Models](https://platform.claude.com/docs/en/cli-sdks-libraries/libraries/apple-foundation-models#app-attest-production).

## How App Attest works

Each installation of your app uses Apple’s [App Attest](https://developer.apple.com/documentation/devicecheck/establishing-your-app-s-integrity) service to prove that it is a genuine, unmodified build of the app you registered. Anthropic then issues the device a short-lived access token that bills usage to your workspace. The app ships no API key, and there is no proxy for you to operate.

App Attest authentication is available only when your app sends its requests to the Claude API at `api.anthropic.com`.

The first time your app uses Claude on a device, the app requests a challenge from Anthropic, attests the device with Apple’s `DCAppAttestService`, and exchanges the verified attestation for an access token. The Claude for Foundation Models package runs this flow automatically and requests new tokens as they expire; there is no attestation code for you to write.

Tokens are scoped to your workspace, expire after 1 hour, and can only [send messages](https://platform.claude.com/docs/en/api/messages/create) and [count tokens](https://platform.claude.com/docs/en/api/messages/count_tokens). They carry no end-user identity: App Attest identifies your app, not the person using it, so handle any per-user logic in your app.

## Set up App Attest

<Note>
  App Attest requires a physical device. The Simulator, and hardware without a Secure Enclave, cannot perform App Attest. While developing in the Simulator, authenticate with an [API key](https://platform.claude.com/docs/en/manage-claude/authentication#api-keys) instead.
</Note>

To set up App Attest, you need your Apple Developer Team ID and the admin role in your Claude Console organization. Configure your Xcode project and register your app in the [Claude Console](https://platform.claude.com/):

1. In Xcode, add the **App Attest** capability to your app target under **Signing & Capabilities**.
2. In the Claude Console, go to the [App integrations](https://platform.claude.com/keys/app-integrations) page (`platform.claude.com/keys/app-integrations`) and click **Create app integration**.
3. Enter a name. From the **Workspace** dropdown menu, select the workspace to bill for the app’s usage. App Attest doesn’t work in a workspace with [Anthropic Human Review](https://platform.claude.com/docs/en/manage-claude/enterprise-frontier-safeguards/human-review-and-access-transparency#turn-off-anthropic-human-review) turned off. Each app integration belongs to one workspace, which you can’t change later.
4. Enter your Apple Developer Team ID and one or more bundle IDs (up to 32), then click **Create app integration**.
5. Copy the client ID (`clid_...`) from the integration’s **Overview** tab.
6. In your app, pass the client ID to [`.appAttest(clientID:)`](https://platform.claude.com/docs/en/cli-sdks-libraries/libraries/apple-foundation-models#app-attest-production).

## Models and data retention

Your app can call any Claude model that’s available to all customers. It can’t use relaxed safeguards or models that need special access, such as Claude Mythos models. Anyone can install your app, so this applies even if your organization has that access through the [Cyber Verification Program](https://support.claude.com/en/articles/14604842) or a similar program.

[Covered Models](https://platform.claude.com/docs/en/manage-claude/api-and-data-retention#model-specific-data-retention-requirements), such as Claude Opus 5.6 and Claude Fable 5.2, require 30-day data retention. When your app calls one, Anthropic retains the request, including the earlier messages it contains, and the response. Declare this in your [App Store privacy details](https://developer.apple.com/app-store/app-privacy-details/) and your privacy policy.

If your organization has legacy zero data retention (Legacy ZDR), your app’s requests to Covered Models return a 400 error. This happens even if your Developer API keys can call them with Legacy ZDR. To allow your app’s requests, [enable 30-day retention for the app’s workspace](https://platform.claude.com/docs/en/manage-claude/api-and-data-retention#enable-30-day-retention-for-a-workspace). The setting also covers the workspace’s Developer API key requests.

## Revoke an app integration

To stop a compromised or retired app, revoke its integration. Revocation is permanent and covers every bundle ID in the integration. It revokes the integration’s outstanding tokens, and devices can no longer request new ones.

1. In the Claude Console, go to the [App integrations](https://platform.claude.com/keys/app-integrations) page (`platform.claude.com/keys/app-integrations`).
2. Find the integration. The list covers every workspace in your organization, and the **Workspace** column shows which one each integration belongs to. To narrow the list to one workspace, select it in the **Workspace** filter.
3. At the end of the integration’s row, open the **More actions** menu (three dots) and select **Revoke**, then confirm.

To restore access, create a new app integration and update your app to use its client ID.

## Next steps

<CardGroup cols={2}>
  <Card title="Apple Foundation Models" icon="code" href="https://platform.claude.com/docs/en/cli-sdks-libraries/libraries/apple-foundation-models#app-attest-production">
    Configure App Attest in the Claude for Foundation Models Swift package
  </Card>

  <Card title="Authentication" icon="lock" href="https://platform.claude.com/docs/en/manage-claude/authentication">
    Compare CLI sign-in, Workload Identity Federation, App Attest, and API keys
  </Card>
</CardGroup>