---
title: Authentication
url: https://platform.claude.com/docs/en/manage-claude/authentication
description: "Choose how your code authenticates to call Claude: CLI sign-in, Workload Identity Federation, App Attest, or a Developer API key."
---

Every request to the Claude API carries a credential, which tells the API who is calling, such as you or a service account in your organization. This page helps you choose the credential your code uses to call Claude, for example to send a message. The methods on this page are for accounts and organizations in the Claude Console (`platform.claude.com`).

To manage an organization instead, such as inviting members or reading usage, see [Admin API keys and tokens](https://platform.claude.com/docs/en/manage-claude/admin-api-keys).

## Choose your path

Choose by where your code runs:

<CardGroup cols={2}>
  <Card title="CLI sign-in" icon="terminal" href="https://platform.claude.com/docs/en/manage-claude/authentication#sign-in-with-the-cli">
    On your own computer, as you work

    Scoped to one workspace, as you
  </Card>

  <Card title="Workload Identity Federation" icon="cloud" href="https://platform.claude.com/docs/en/manage-claude/workload-identity-federation">
    In CI or on a server or cluster with an identity provider

    Scoped to one workspace, as a service account
  </Card>

  <Card title="App Attest" icon="verified" href="https://platform.claude.com/docs/en/manage-claude/app-attest">
    In an iOS or macOS app

    Reaches Messages and token counting in one workspace
  </Card>

  <Card title="Developer API key" icon="key" href="https://platform.claude.com/docs/en/manage-claude/api-keys">
    On a server with no identity provider or in a tool that asks for a key

    Reaches one workspace or several
  </Card>
</CardGroup>

CLI sign-in, Workload Identity Federation, and App Attest give your code a short-lived access token for one workspace in your organization (see [Workspaces](https://platform.claude.com/docs/en/manage-claude/workspaces)). There’s no key to create, copy, or rotate.

With Workload Identity Federation, your code acts as a service account: a named identity in your organization that isn’t a person. For more, see [Service accounts](https://platform.claude.com/docs/en/manage-claude/workload-identity-federation#service-accounts) on the Workload Identity Federation page.

For a web app, see [Browser-based applications](https://platform.claude.com/docs/en/manage-claude/authentication#browser-based-applications) on this page.

On a cloud platform, use that platform’s credentials:

* [Claude Platform on AWS](https://platform.claude.com/docs/en/build-with-claude/claude-platform-on-aws)
* [Claude Models on Google Cloud](https://platform.claude.com/docs/en/build-with-claude/claude-models-on-google-cloud/overview)
* [Claude in Microsoft Foundry](https://platform.claude.com/docs/en/build-with-claude/claude-in-microsoft-foundry)
* [Claude in Amazon Bedrock (`bedrock-mantle`)](https://platform.claude.com/docs/en/build-with-claude/claude-in-amazon-bedrock), for the Messages API at `/anthropic/v1/messages`
* [Claude on Amazon Bedrock (`bedrock-runtime`)](https://platform.claude.com/docs/en/build-with-claude/claude-on-amazon-bedrock-legacy), for the `InvokeModel` and `Converse` APIs and for SDK clients such as `AnthropicBedrock`

## Sign in with the CLI

On your own computer, sign in with the `ant` CLI.

<Steps>
  <Step title="Install the CLI">
    <Tabs noDeepLinks>
      <Tab title="curl (macOS, Linux, WSL)">
        ```bash
        curl -fsSL https://platform.claude.com/install/ant.sh | sh
        ```
      </Tab>

      <Tab title="Homebrew (macOS)">
        ```bash
        brew install anthropics/tap/ant
        ```
      </Tab>

      <Tab title="go install">
        You can also install the CLI from source with `go install`, which requires Go 1.26.11 or later.

        ```bash
        go install github.com/anthropics/anthropic-cli/v2/cmd/ant@latest
        ```

        `go install` places the binary in `$(go env GOPATH)/bin`. Add that directory to your `PATH` if it isn’t already there:

        ```bash
        export PATH="$PATH:$(go env GOPATH)/bin"
        ```
      </Tab>
    </Tabs>

    On Windows, you can install the CLI inside [Windows Subsystem for Linux (WSL)](https://learn.microsoft.com/windows/wsl/install) with the curl command. If you sign in with the CLI inside WSL, also run your code there so that it finds your sign-in.
  </Step>

  <Step title="Sign in">
    ```bash CLI
    ant auth login
    ```

    Your browser opens. The first time you sign in, select an organization if you belong to more than one, and then a workspace.
  </Step>
</Steps>

The CLI then stores an access token on your computer for the workspace you selected. How your code sends the token depends on the tool:

* **SDK and CLI:** They find the token on their own. A client created with no arguments uses it (in Java, with `fromEnv()`).
* **cURL:** Add `-H "Authorization: Bearer $(ant auth print-credentials --access-token)"` to each request. Each time it runs, `ant auth print-credentials` renews the token first if it has expired or is about to. For an example, see [Authenticate curl requests with CLI credentials](https://platform.claude.com/docs/en/cli-sdks-libraries/cli/scripting#authenticate-curl-requests-with-cli-credentials) on the CLI scripting and automation page.

If `ant auth print-credentials` warns that it couldn’t renew the token, run `ant auth login` again.

If another credential is also set, see [Which credential is used](https://platform.claude.com/docs/en/manage-claude/authentication#which-credential-is-used).

To switch workspaces or organizations, see [CLI authentication options](https://platform.claude.com/docs/en/cli-sdks-libraries/cli/authentication). That page also covers signing in on a computer with no browser.

## Workload Identity Federation

Workload Identity Federation (WIF) lets code in CI, on a server, or in a cluster call the API with short-lived tokens. WIF needs an identity provider: a service that gives your workload a signed token saying what it is. GitHub Actions, AWS, Google Cloud, and Kubernetes all do this, and many platforms call these tokens OIDC tokens. For how WIF uses these tokens, see the [Workload Identity Federation](https://platform.claude.com/docs/en/manage-claude/workload-identity-federation) page.

If your host gives your code no such token, use a [Developer API key](https://platform.claude.com/docs/en/manage-claude/api-keys).

An organization admin sets up WIF in the Claude Console. To set it up, follow the guide for your identity provider, such as [Use WIF with GitHub Actions](https://platform.claude.com/docs/en/manage-claude/wif-providers/github-actions). For the other providers, see [Identity providers](https://platform.claude.com/docs/en/manage-claude/workload-identity-federation#identity-providers). For what each part of the setup does, see [Set up federation](https://platform.claude.com/docs/en/manage-claude/workload-identity-federation#set-up-federation).

## App Attest

App Attest lets an iOS or macOS app call Claude straight from the device.

To register your app and learn how App Attest works, see [App Attest for iOS and macOS apps](https://platform.claude.com/docs/en/manage-claude/app-attest).

## API keys

An API key is a secret that you create and send with each request.

There are two kinds of API key, each named for its main job:

| Key | What it works with |
| ----- | ----- |
| **Developer API key** | The APIs that call Claude, such as Messages, Files, and Managed Agents |
| **Admin API key** | The APIs that manage and report on an organization, such as the [Admin API](https://platform.claude.com/docs/en/manage-claude/admin-api) and the [Compliance API](https://platform.claude.com/docs/en/manage-claude/compliance-api) |

An Admin API key can’t call Claude. The Claude Console calls a Developer API key an “API key” and lists these keys on its **API keys** page.

To create a Developer API key, see [Get your Claude API key](https://platform.claude.com/docs/en/get-api-key). For the types of Developer API key, such as personal and service account keys, and how to send one, see [Developer API keys](https://platform.claude.com/docs/en/manage-claude/api-keys).

## Which credential is used

If `ANTHROPIC_API_KEY` is set, the SDK and the CLI use it and don’t look for a CLI sign-in or Workload Identity Federation. A credential that your code passes to the SDK comes before that variable.

To stop using a key, follow these steps:

1. Unset `ANTHROPIC_API_KEY` everywhere your code runs.
2. To check which credential the CLI now uses, run `ant auth status` (see [Check authentication status](https://platform.claude.com/docs/en/cli-sdks-libraries/cli/authentication#check-authentication-status) on the CLI authentication options page).

For the order of every credential, including `ANTHROPIC_AUTH_TOKEN` and credentials passed in code, see [Credential precedence](https://platform.claude.com/docs/en/manage-claude/wif-reference#credential-precedence) on the WIF reference page.

## Browser-based applications

Call the Claude API from your own back end, not from code that runs in your users’ browsers. Anyone who uses a webpage can read a credential in that page’s code. Typically, your web front end calls your back end, which holds the credential and calls the Claude API.

### Requests sent from a browser

A request sent directly from a browser is a cross-origin (CORS) request. The API accepts one only when it includes the `anthropic-dangerous-direct-browser-access: true` header. The TypeScript SDK sends this header when you set `dangerouslyAllowBrowser` to `true`. For the cases where exposing a key this way is acceptable, see [Runtime support](https://platform.claude.com/docs/en/cli-sdks-libraries/sdks/typescript#runtime-support) in the TypeScript SDK guide.

Some organization and workspace settings block browser requests, even with that header. These settings include the following:

* [Legacy zero data retention (Legacy ZDR)](https://platform.claude.com/docs/en/manage-claude/api-and-data-retention#zero-data-retention-zdr-scope)
* [HIPAA readiness](https://platform.claude.com/docs/en/manage-claude/api-and-data-retention#hipaa-readiness)

No Claude Console setting overrides the block. For a blocked request, the API returns a 401 `authentication_error`, even though the credential is valid. The error’s message begins `CORS requests are not allowed for this Organization`.

Both the `anthropic-dangerous-direct-browser-access` header rule and the block apply only to requests that include an `Origin` header. Browsers add that header, and server-side HTTP clients normally don’t.

If your back end passes on requests that start in a browser, have it create a new request to the Claude API. A request forwarded as it is keeps the browser’s `Origin` header, so the API treats it as a request from a browser.
