---
title: Manage WIF with the Admin API
url: https://platform.claude.com/docs/en/manage-claude/wif-admin-api
description: Create and manage Workload Identity Federation service accounts, issuers, and rules programmatically for infrastructure-as-code and CI workflows.
---

The Admin API lets you create and manage [Workload Identity Federation](https://platform.claude.com/docs/en/manage-claude/workload-identity-federation) (WIF) resources programmatically: service accounts, federation issuers, and federation rules. Use it to keep your federation configuration in infrastructure as code, provision it from CI, and reproduce it across organizations instead of clicking through the Claude Console. These endpoints share the `/v1/organizations` path prefix with the rest of the [Admin API](https://platform.claude.com/docs/en/manage-claude/admin-api).

## Prerequisites

Every request on this page authenticates with an OAuth bearer token that carries the `org:admin` scope. Anthropic grants the scope only to users and service accounts with the admin role. The scope grants access to the whole organization, and these endpoints ignore any workspace binding. There are two ways to obtain a token, and they carry different permissions. A token from your own login acts as a user. A federated token acts as a service account and cannot perform every operation on this page.

### Interactive (your terminal)

You need the [latest version of the `ant` CLI](https://platform.claude.com/docs/en/cli-sdks-libraries/cli/quickstart#installation). Use the same shell to sign in and to make the requests on this page.

Unlike a usual sign-in, which works in one workspace, an admin sign-in can make changes across your organization.

The following commands change environment variables, so run them in a shell that you keep for administration. They list your profiles, unset `ANTHROPIC_API_KEY`, sign in under a separate profile with the `org:admin` scope, and export the token. The `--admin` flag in the `ant auth login` command adds the `org:admin` scope to the scopes that a sign-in already requests.

The sign-in also makes the `admin` profile the CLI’s active profile. Your other shells use it too. Until you switch back, clients in those shells that use the active profile, such as the `ant` CLI, can run as an admin.

```bash CLI
# List your profiles. An asterisk marks the active one.
# Note it, so that you can switch back later:
ant profile list

# Unset the API key variable.
# While that variable is set, the SDK and the CLI use the key and not the token:
unset ANTHROPIC_API_KEY

ant auth login --profile admin --admin
export ANTHROPIC_AUTH_TOKEN=$(ant auth print-credentials \
  --profile admin --access-token)
```

In this shell, the SDK and the `ant` CLI send the exported token on every call, whichever profile is active.

If the sign-in fails with `This organization doesn't allow signing in without an API key`, rerun the commands with `--scope "org:admin"` in place of `--admin`. The resulting token can manage your organization but can’t call Claude.

For organization webhooks, sign in another way, as the [Sign in for organization webhooks](https://platform.claude.com/docs/en/manage-claude/admin-api-keys#sign-in-for-organization-webhooks) section describes.

Interactive tokens are short-lived. If requests start returning 401, rerun the `export` command to refresh the token. If they still return 401, rerun the `ant auth login` command that you used, and then rerun the `export` command.

When you complete your admin work, follow the cleanup steps in the Admin API keys and tokens page’s [Renew the access token and clean up](https://platform.claude.com/docs/en/manage-claude/admin-api-keys#renew-the-access-token-and-clean-up) section. They undo what the sign-in commands changed, which includes the active profile.

### Workload (CI and automation)

Create a federation rule with `oauth_scope: org:admin` that targets a service account whose `organization_role` is `admin`. You must create the rule itself in the Claude Console. Granting a workload organization-admin access is a deliberate human action, not something automation can bootstrap for itself. The next section walks through this setup, which you do once for each organization.

## Bootstrap a workload to manage WIF

One Console-created rule is enough to put the rest of your federation configuration under infrastructure as code. Grant a single trusted workload the `org:admin` scope, and let that workload manage federation issuers and every workspace-scoped federation rule through this API.

<Steps>
  <Step title="Create the org:admin rule in the Console">
    In the Claude Console, go to the [Workload identity](https://platform.claude.com/keys/workload-identity) page (`platform.claude.com/keys/workload-identity`) and select **Connect workload**. Create one federation rule for your automation workload, for example a GitHub Actions workflow in your infrastructure repository. Under **Advanced rule options**, set the rule’s OAuth scope to `org:admin`. The wizard then creates the new service account with the Admin organization role, or asks you to pick an existing admin service account as the target.

    <Warning>
      Match the rule to one exact workload identity, not a broad pattern. `subject_prefix` is an exact match unless it ends in `*`. For GitHub Actions, pin the subject to a protected branch, such as `repo:my-org/my-repo:ref:refs/heads/main`. A trailing wildcard such as `repo:my-org/my-repo:*` also matches `pull_request` runs, including runs triggered from forks. With that pattern, anyone who can open a pull request against the repository can mint an `org:admin` token. See [Restrict which workflows can authenticate](https://platform.claude.com/docs/en/manage-claude/wif-providers/github-actions#restrict-which-workflows-can-authenticate).
    </Warning>
  </Step>

  <Step title="Exchange the workload’s identity token">
    A workload that uses the SDK or the `ant` CLI does not perform the exchange itself. The client exchanges the identity token on the first request. Before the resulting access token expires, it reads the identity token again and repeats the exchange. Construct the client with no arguments, exactly as for inference in [Construct the SDK client](https://platform.claude.com/docs/en/manage-claude/workload-identity-federation#construct-the-sdk-client), and point it at the rule with the federation environment variables:

    ```bash
    export ANTHROPIC_FEDERATION_RULE_ID=fdrl_...        # the org:admin rule from step 1
    export ANTHROPIC_ORGANIZATION_ID=00000000-0000-0000-0000-000000000000
    export ANTHROPIC_SERVICE_ACCOUNT_ID=svac_...       # the rule's target service account
    export ANTHROPIC_IDENTITY_TOKEN_FILE=/path/to/jwt  # or ANTHROPIC_IDENTITY_TOKEN
    # ANTHROPIC_WORKSPACE_ID is required only if the rule is enabled for all
    # workspaces or more than one; the org:admin endpoints ignore the binding.
    unset ANTHROPIC_API_KEY ANTHROPIC_AUTH_TOKEN       # both take precedence over federation
    ```

    The SDK also accepts these settings as explicit constructor arguments, shown in [Construct the SDK client](https://platform.claude.com/docs/en/manage-claude/workload-identity-federation#construct-the-sdk-client). The `ant` CLI reads these variables too, or takes `--federation-rule`, `--organization-id`, `--service-account-id`, and `--identity-token-file` flags. See [Environment variables](https://platform.claude.com/docs/en/manage-claude/wif-reference#environment-variables) and [Credential precedence](https://platform.claude.com/docs/en/manage-claude/wif-reference#credential-precedence) for the full list of variables and their order.

    For a workload that runs more than one `ant` command, use a [federation profile](https://platform.claude.com/docs/en/manage-claude/wif-reference#profile-configuration-file) rather than flags or environment variables. A profile caches the access token between commands. With flags or variables, every command exchanges the identity token again. By default, Anthropic accepts an identity token with a `jti` claim only once, and GitHub Actions tokens carry that claim. Anthropic rejects a second command that presents the same token.

    When the rule is enabled for all workspaces or more than one, give the `ant` CLI a federation profile that sets `workspace_id`, and set `ANTHROPIC_PROFILE` to its name. Unlike the SDK, the CLI passes `ANTHROPIC_WORKSPACE_ID` into the exchange only through a federation profile, and `--workspace-id` never reaches the exchange.

    A workload that calls the API with curl exchanges the JWT for a short-lived `org:admin` bearer token itself. It uses the same [token exchange](https://platform.claude.com/docs/en/manage-claude/workload-identity-federation#authenticate-from-your-workload) as any other federated workload, and sends the token in the `authorization: Bearer` header.
  </Step>

  <Step title="Manage issuers and workspace-scoped rules through the API">
    With the client configured (or, for curl, the minted token in `ANTHROPIC_AUTH_TOKEN`), the workload creates and manages your federation configuration using the endpoints on this page.
  </Step>
</Steps>

For the operations a federated token can and cannot perform, see [Permissions and constraints](https://platform.claude.com/docs/en/manage-claude/wif-admin-api#permissions-and-constraints). If you already created issuers, service accounts, or rules with the **Connect workload** wizard, list them with the following endpoints. Then import them into your infrastructure-as-code state instead of recreating them.

## Authentication

All endpoints live under `https://api.anthropic.com/v1/organizations/`. Every request to the federation and service-account endpoints needs the API version header and the access token.

In the SDK, these endpoints are `client.organization.service_accounts` (typescript: `client.organization.serviceAccounts`; csharp, go: `client.Organization.ServiceAccounts`; java: `client.organization().serviceAccounts()`; php: `$client->organization->serviceAccounts`; rust: `client.organization().service_accounts()`), `client.organization.federation.issuers` (csharp, go: `client.Organization.Federation.Issuers`; java, rust: `client.organization().federation().issuers()`; php: `$client->organization->federation->issuers`), and `client.organization.federation.rules` (csharp, go: `client.Organization.Federation.Rules`; java, rust: `client.organization().federation().rules()`; php: `$client->organization->federation->rules`) (`ant organization:service-accounts`, `ant organization:federation:issuers`, and `ant organization:federation:rules` in the CLI). The SDK and the `ant` CLI send the access token from `ANTHROPIC_AUTH_TOKEN`. In an automated workload, they perform the federation exchange themselves, as described in [Bootstrap a workload to manage WIF](https://platform.claude.com/docs/en/manage-claude/wif-admin-api#bootstrap-a-workload-to-manage-wif).

<CodeGroup>
  ```bash cURL
  curl --fail-with-body -sS "https://api.anthropic.com/v1/organizations/service_accounts" \
    -H "authorization: Bearer $ANTHROPIC_AUTH_TOKEN" \
    -H "anthropic-version: 2026-10-21"
  ```

  ```bash CLI
  ant organization:service-accounts list
  ```

  ```python Python
  client = anthropic.Anthropic()

  service_accounts = client.organization.service_accounts.list()

  for service_account in service_accounts:
      print(f"{service_account.id}: {service_account.name}")
  ```

  ```typescript TypeScript
  const client = new Anthropic();

  for await (const serviceAccount of client.organization.serviceAccounts.list()) {
    console.log(`${serviceAccount.id}: ${serviceAccount.name}`);
  }
  ```

  ```csharp C#
  AnthropicClient client = new();

  var page = await client.Organization.ServiceAccounts.List();

  await foreach (var serviceAccount in page.Paginate())
  {
      Console.WriteLine($"{serviceAccount.ID}: {serviceAccount.Name}");
  }
  ```

  ```go Go
  client := anthropic.NewClient()

  serviceAccounts := client.Organization.ServiceAccounts.ListAutoPaging(context.Background(), anthropic.OrganizationServiceAccountListParams{})

  for serviceAccounts.Next() {
  	serviceAccount := serviceAccounts.Current()
  	fmt.Printf("%s: %s\n", serviceAccount.ID, serviceAccount.Name)
  }
  if err := serviceAccounts.Err(); err != nil {
  	log.Fatal(err)
  }
  ```

  ```java Java
  AnthropicClient client = AnthropicOkHttpClient.fromEnv();

  var serviceAccounts = client.organization().serviceAccounts().list();

  for (var serviceAccount : serviceAccounts.autoPager()) {
      IO.println(serviceAccount.id() + ": " + serviceAccount.name());
  }
  ```

  ```php PHP
  $client = new Client();

  $serviceAccounts = $client->organization->serviceAccounts->list();

  foreach ($serviceAccounts->getItems() as $serviceAccount) {
      echo "{$serviceAccount->id}: {$serviceAccount->name}\n";
  }
  ```

  ```ruby Ruby
  client = Anthropic::Client.new

  service_accounts = client.organization.service_accounts.list

  service_accounts.data.each do |service_account|
    puts "#{service_account.id}: #{service_account.name}"
  end
  ```

  ```rust Rust
  // cargo add anthropic --features admin
  let client = Client::from_env()?;

  let params = ServiceAccountListParams::new();
  let mut service_accounts = client
      .organization()
      .service_accounts()
      .list(params)
      .auto_pager();

  while let Some(service_account) = service_accounts.try_next().await? {
      println!("{}: {}", service_account.id, service_account.name);
  }
  ```
</CodeGroup>

These endpoints do not accept Admin API keys, so the `x-api-key` examples on the [Admin API](https://platform.claude.com/docs/en/manage-claude/admin-api) page do not apply here.

## Service accounts

A [service account](https://platform.claude.com/docs/en/manage-claude/workload-identity-federation#service-accounts) (`svac_...`) is the non-human identity that a federated token acts as. Set `organization_role` to `developer`.

Create a service account:

<CodeGroup>
  ```bash cURL
  curl --fail-with-body -sS "https://api.anthropic.com/v1/organizations/service_accounts" \
    -H "authorization: Bearer $ANTHROPIC_AUTH_TOKEN" \
    -H "anthropic-version: 2026-10-21" \
    -H "content-type: application/json" \
    -d '{
      "name": "inference-worker",
      "organization_role": "developer"
    }'
  ```

  ```bash CLI
  ant organization:service-accounts create \
    --name inference-worker \
    --organization-role developer
  ```

  ```python Python
  client = anthropic.Anthropic()

  service_account = client.organization.service_accounts.create(
      name="inference-worker", organization_role="developer"
  )

  print(f"id: {service_account.id}")
  print(f"name: {service_account.name}")
  ```

  ```typescript TypeScript
  const client = new Anthropic();

  const serviceAccount = await client.organization.serviceAccounts.create({
    name: "inference-worker",
    organization_role: "developer"
  });

  console.log(`id: ${serviceAccount.id}`);
  console.log(`name: ${serviceAccount.name}`);
  ```

  ```csharp C#
  using Anthropic.Models.Organization.ServiceAccounts;

  AnthropicClient client = new();

  var serviceAccount = await client.Organization.ServiceAccounts.Create(new()
  {
      Name = "inference-worker",
      OrganizationRole = OrganizationRole.Developer
  });

  Console.WriteLine($"id: {serviceAccount.ID}");
  Console.WriteLine($"name: {serviceAccount.Name}");
  ```

  ```go Go
  client := anthropic.NewClient()

  serviceAccount, err := client.Organization.ServiceAccounts.New(context.Background(), anthropic.OrganizationServiceAccountNewParams{
  	Name:             "inference-worker",
  	OrganizationRole: anthropic.OrganizationServiceAccountNewParamsOrganizationRoleDeveloper,
  })
  if err != nil {
  	log.Fatal(err)
  }

  fmt.Printf("id: %s\n", serviceAccount.ID)
  fmt.Printf("name: %s\n", serviceAccount.Name)
  ```

  ```java Java
  import com.anthropic.models.organization.serviceaccounts.ServiceAccountCreateParams;

  void main() {
      AnthropicClient client = AnthropicOkHttpClient.fromEnv();

      var params = ServiceAccountCreateParams.builder()
          .name("inference-worker")
          .organizationRole(ServiceAccountCreateParams.OrganizationRole.DEVELOPER)
          .build();
      var serviceAccount = client.organization().serviceAccounts().create(params);

      IO.println("id: " + serviceAccount.id());
      IO.println("name: " + serviceAccount.name());
  }
  ```

  ```php PHP
  use Anthropic\Organization\ServiceAccounts\ServiceAccountCreateParams\OrganizationRole;
  // ...

  $client = new Client();

  $serviceAccount = $client->organization->serviceAccounts->create(
      name: 'inference-worker',
      organizationRole: OrganizationRole::DEVELOPER,
  );

  echo "id: {$serviceAccount->id}\n";
  echo "name: {$serviceAccount->name}\n";
  ```

  ```ruby Ruby
  client = Anthropic::Client.new

  service_account = client.organization.service_accounts.create(
    name: "inference-worker",
    organization_role: :developer
  )

  puts "id: #{service_account.id}"
  puts "name: #{service_account.name}"
  ```

  ```rust Rust
  use anthropic::{
      Client,
      types::organization::service_accounts::{
          ServiceAccountCreateOrganizationRole, ServiceAccountCreateParams,
      },
  };

  #[tokio::main]
  async fn main() -> anthropic::Result<()> {
      let client = Client::from_env()?;

      let params = ServiceAccountCreateParams::new("inference-worker")
          .organization_role(ServiceAccountCreateOrganizationRole::Developer);
      let service_account = client
          .organization()
          .service_accounts()
          .create(params)
          .await?;

      println!("id: {}", service_account.id);
      println!("name: {}", service_account.name);
      Ok(())
  }
  ```
</CodeGroup>

List service accounts:

<CodeGroup>
  ```bash cURL
  curl --fail-with-body -sS "https://api.anthropic.com/v1/organizations/service_accounts?limit=20" \
    -H "authorization: Bearer $ANTHROPIC_AUTH_TOKEN" \
    -H "anthropic-version: 2026-10-21"
  ```

  ```bash CLI
  ant organization:service-accounts list --limit 20
  ```

  ```python Python
  client = anthropic.Anthropic()

  service_accounts = client.organization.service_accounts.list(limit=20)

  for service_account in service_accounts:
      print(f"{service_account.id}: {service_account.name}")
  ```

  ```typescript TypeScript
  const client = new Anthropic();

  for await (const serviceAccount of client.organization.serviceAccounts.list({
    limit: 20
  })) {
    console.log(`${serviceAccount.id}: ${serviceAccount.name}`);
  }
  ```

  ```csharp C#
  AnthropicClient client = new();

  var page = await client.Organization.ServiceAccounts.List(new() { Limit = 20 });

  await foreach (var serviceAccount in page.Paginate())
  {
      Console.WriteLine($"{serviceAccount.ID}: {serviceAccount.Name}");
  }
  ```

  ```go Go
  client := anthropic.NewClient()

  serviceAccounts := client.Organization.ServiceAccounts.ListAutoPaging(context.Background(), anthropic.OrganizationServiceAccountListParams{
  	Limit: anthropic.Int(20),
  })

  for serviceAccounts.Next() {
  	serviceAccount := serviceAccounts.Current()
  	fmt.Printf("%s: %s\n", serviceAccount.ID, serviceAccount.Name)
  }
  if err := serviceAccounts.Err(); err != nil {
  	log.Fatal(err)
  }
  ```

  ```java Java
  import com.anthropic.models.organization.serviceaccounts.ServiceAccountListParams;

  void main() {
      AnthropicClient client = AnthropicOkHttpClient.fromEnv();

      var params = ServiceAccountListParams.builder()
          .limit(20)
          .build();
      var serviceAccounts = client.organization().serviceAccounts().list(params);

      for (var serviceAccount : serviceAccounts.autoPager()) {
          IO.println(serviceAccount.id() + ": " + serviceAccount.name());
      }
  }
  ```

  ```php PHP
  $client = new Client();

  $serviceAccounts = $client->organization->serviceAccounts->list(limit: 20);

  foreach ($serviceAccounts->getItems() as $serviceAccount) {
      echo "{$serviceAccount->id}: {$serviceAccount->name}\n";
  }
  ```

  ```ruby Ruby
  client = Anthropic::Client.new

  service_accounts = client.organization.service_accounts.list(limit: 20)

  service_accounts.data.each do |service_account|
    puts "#{service_account.id}: #{service_account.name}"
  end
  ```

  ```rust Rust
  let client = Client::from_env()?;

  let params = ServiceAccountListParams::new().limit(20);
  let mut service_accounts = client
      .organization()
      .service_accounts()
      .list(params)
      .auto_pager();

  while let Some(service_account) = service_accounts.try_next().await? {
      println!("{}: {}", service_account.id, service_account.name);
  }
  ```
</CodeGroup>

Archive a service account:

<CodeGroup>
  ```bash cURL
  curl --fail-with-body -sS -X POST "https://api.anthropic.com/v1/organizations/service_accounts/svac_01ABCDEFabcdef0123456789XY/archive" \
    -H "authorization: Bearer $ANTHROPIC_AUTH_TOKEN" \
    -H "anthropic-version: 2026-10-21"
  ```

  ```bash CLI
  ant organization:service-accounts archive svac_01ABCDEFabcdef0123456789XY
  ```

  ```python Python
  client = anthropic.Anthropic()

  service_account = client.organization.service_accounts.archive(
      "svac_01ABCDEFabcdef0123456789XY"
  )

  print(f"id: {service_account.id}")
  print(f"archived_at: {service_account.archived_at}")
  ```

  ```typescript TypeScript
  const client = new Anthropic();

  const serviceAccount = await client.organization.serviceAccounts.archive(
    "svac_01ABCDEFabcdef0123456789XY"
  );

  console.log(`id: ${serviceAccount.id}`);
  console.log(`archived_at: ${serviceAccount.archived_at}`);
  ```

  ```csharp C#
  AnthropicClient client = new();

  var serviceAccount = await client.Organization.ServiceAccounts.Archive(
      "svac_01ABCDEFabcdef0123456789XY"
  );

  Console.WriteLine($"id: {serviceAccount.ID}");
  Console.WriteLine($"archived_at: {serviceAccount.ArchivedAt:O}");
  ```

  ```go Go
  client := anthropic.NewClient()

  serviceAccount, err := client.Organization.ServiceAccounts.Archive(
  	context.Background(),
  	"svac_01ABCDEFabcdef0123456789XY",
  )
  if err != nil {
  	log.Fatal(err)
  }

  fmt.Printf("id: %s\n", serviceAccount.ID)
  fmt.Printf("archived_at: %s\n", serviceAccount.ArchivedAt)
  ```

  ```java Java
  AnthropicClient client = AnthropicOkHttpClient.fromEnv();

  var serviceAccount = client.organization().serviceAccounts()
      .archive("svac_01ABCDEFabcdef0123456789XY");

  IO.println("id: " + serviceAccount.id());
  IO.println("archived_at: " + serviceAccount.archivedAt().orElseThrow());
  ```

  ```php PHP
  $client = new Client();

  $serviceAccount = $client->organization->serviceAccounts->archive(
      serviceAccountID: 'svac_01ABCDEFabcdef0123456789XY',
  );

  echo "id: {$serviceAccount->id}\n";
  echo "archived_at: {$serviceAccount->archivedAt?->format(DATE_ATOM)}\n";
  ```

  ```ruby Ruby
  client = Anthropic::Client.new

  service_account_id = "svac_01ABCDEFabcdef0123456789XY"
  service_account = client.organization.service_accounts.archive(service_account_id)

  puts "id: #{service_account.id}"
  puts "archived_at: #{service_account.archived_at}"
  ```

  ```rust Rust
  let client = Client::from_env()?;

  let service_account = client
      .organization()
      .service_accounts()
      .archive("svac_01ABCDEFabcdef0123456789XY")
      .await?;

  println!("id: {}", service_account.id);
  if let Some(archived_at) = &service_account.archived_at {
      println!("archived_at: {archived_at}");
  }
  ```
</CodeGroup>

The create endpoint returns the new service account:

```json
{
  "id": "svac_...",
  "name": "inference-worker",
  "organization_role": "developer",
  "created_at": "...",
  "type": "service_account",
  "...": "..."
}
```

To read or update a single service account, use `GET` and `POST` on `/v1/organizations/service_accounts/{service_account_id}`. A service account must be a member of a workspace before federated tokens can act in it. Every service account has an implicit membership in your organization’s default workspace. Manage explicit memberships in other workspaces with `GET`, `POST`, and `DELETE` on `/v1/organizations/service_accounts/{service_account_id}/workspaces`, where `DELETE` targets `.../workspaces/{workspace_id}`.

For complete parameter details and response schemas, see the [Service accounts API reference](https://platform.claude.com/docs/en/api/organization/service_accounts).

## Federation issuers

A [federation issuer](https://platform.claude.com/docs/en/manage-claude/workload-identity-federation#federation-issuers) (`fdis_...`) registers an OIDC identity provider with your organization. The `jwks` field is a discriminated union that controls how Anthropic fetches the provider’s signing keys:

| `jwks` value | When to use |
| ----- | ----- |
| `{"type": "discovery"}` | The provider serves `/.well-known/openid-configuration` at the issuer URL. |
| `{"type": "explicit_url", "url": "..."}` | Point at a JWKS endpoint directly. |
| `{"type": "inline", "keys": [...]}` | Upload the key set for providers that are not reachable from the public internet. |

Register an issuer. This example registers GitHub Actions with JWKS discovery:

<CodeGroup>
  ```bash cURL
  curl --fail-with-body -sS "https://api.anthropic.com/v1/organizations/federation_issuers" \
    -H "authorization: Bearer $ANTHROPIC_AUTH_TOKEN" \
    -H "anthropic-version: 2026-10-21" \
    -H "content-type: application/json" \
    -d '{
      "name": "github-actions",
      "issuer_url": "https://token.actions.githubusercontent.com",
      "jwks": {"type": "discovery"}
    }'
  ```

  ```bash CLI
  ant organization:federation:issuers create \
    --name github-actions \
    --issuer-url https://token.actions.githubusercontent.com \
    --jwks '{type: discovery}'
  ```

  ```python Python
  client = anthropic.Anthropic()

  issuer = client.organization.federation.issuers.create(
      name="github-actions",
      issuer_url="https://token.actions.githubusercontent.com",
      jwks={"type": "discovery"},
  )

  print(f"id: {issuer.id}")
  print(f"name: {issuer.name}")
  print(f"issuer_url: {issuer.issuer_url}")
  ```

  ```typescript TypeScript
  const client = new Anthropic();

  const issuer = await client.organization.federation.issuers.create({
    name: "github-actions",
    issuer_url: "https://token.actions.githubusercontent.com",
    jwks: { type: "discovery" }
  });

  console.log(`id: ${issuer.id}`);
  console.log(`name: ${issuer.name}`);
  console.log(`issuer_url: ${issuer.issuer_url}`);
  ```

  ```csharp C#
  using Anthropic.Models.Organization.Federation.Issuers;

  AnthropicClient client = new();

  var issuer = await client.Organization.Federation.Issuers.Create(new()
  {
      Name = "github-actions",
      IssuerUrl = "https://token.actions.githubusercontent.com",
      Jwks = new JwksDiscovery()
  });

  Console.WriteLine($"id: {issuer.ID}");
  Console.WriteLine($"name: {issuer.Name}");
  Console.WriteLine($"issuer_url: {issuer.IssuerUrl}");
  ```

  ```go Go
  client := anthropic.NewClient()

  issuer, err := client.Organization.Federation.Issuers.New(context.Background(), anthropic.OrganizationFederationIssuerNewParams{
  	Name:      "github-actions",
  	IssuerURL: "https://token.actions.githubusercontent.com",
  	JWKS: anthropic.OrganizationFederationIssuerNewParamsJWKSUnion{
  		OfDiscovery: &anthropic.JWKSDiscoveryParam{},
  	},
  })
  if err != nil {
  	log.Fatal(err)
  }

  fmt.Printf("id: %s\n", issuer.ID)
  fmt.Printf("name: %s\n", issuer.Name)
  fmt.Printf("issuer_url: %s\n", issuer.IssuerURL)
  ```

  ```java Java
  import com.anthropic.models.organization.federation.issuers.JwksDiscovery;
  import com.anthropic.models.organization.federation.issuers.IssuerCreateParams;

  void main() {
      AnthropicClient client = AnthropicOkHttpClient.fromEnv();

      var params = IssuerCreateParams.builder()
          .name("github-actions")
          .issuerUrl("https://token.actions.githubusercontent.com")
          .jwks(JwksDiscovery.builder().build())
          .build();
      var issuer = client.organization().federation().issuers().create(params);

      IO.println("id: " + issuer.id());
      IO.println("name: " + issuer.name());
      IO.println("issuer_url: " + issuer.issuerUrl());
  }
  ```

  ```php PHP
  $client = new Client();

  $issuer = $client->organization->federation->issuers->create(
      name: 'github-actions',
      issuerURL: 'https://token.actions.githubusercontent.com',
      jwks: ['type' => 'discovery'],
  );

  echo "id: {$issuer->id}\n";
  echo "name: {$issuer->name}\n";
  echo "issuer_url: {$issuer->issuerURL}\n";
  ```

  ```ruby Ruby
  client = Anthropic::Client.new

  issuer = client.organization.federation.issuers.create(
    name: "github-actions",
    issuer_url: "https://token.actions.githubusercontent.com",
    jwks: {type: :discovery}
  )

  puts "id: #{issuer.id}"
  puts "name: #{issuer.name}"
  puts "issuer_url: #{issuer.issuer_url}"
  ```

  ```rust Rust
  use anthropic::{
      Client,
      types::organization::federation::issuers::{IssuerCreateParams, Jwks},
  };

  #[tokio::main]
  async fn main() -> anthropic::Result<()> {
      let client = Client::from_env()?;

      let params = IssuerCreateParams::builder()
          .name("github-actions")
          .issuer_url("https://token.actions.githubusercontent.com")
          .jwks(Jwks::discovery())
          .build();
      let issuer = client
          .organization()
          .federation()
          .issuers()
          .create(params)
          .await?;

      println!("id: {}", issuer.id);
      println!("name: {}", issuer.name);
      println!("issuer_url: {}", issuer.issuer_url);
      Ok(())
  }
  ```
</CodeGroup>

List issuers:

<CodeGroup>
  ```bash cURL
  curl --fail-with-body -sS "https://api.anthropic.com/v1/organizations/federation_issuers?limit=20" \
    -H "authorization: Bearer $ANTHROPIC_AUTH_TOKEN" \
    -H "anthropic-version: 2026-10-21"
  ```

  ```bash CLI
  ant organization:federation:issuers list --limit 20
  ```

  ```python Python
  client = anthropic.Anthropic()

  issuers = client.organization.federation.issuers.list(limit=20)

  for issuer in issuers:
      print(f"{issuer.id}: {issuer.name}")
  ```

  ```typescript TypeScript
  const client = new Anthropic();

  for await (const issuer of client.organization.federation.issuers.list({ limit: 20 })) {
    console.log(`${issuer.id}: ${issuer.name}`);
  }
  ```

  ```csharp C#
  AnthropicClient client = new();

  var page = await client.Organization.Federation.Issuers.List(new() { Limit = 20 });

  await foreach (var issuer in page.Paginate())
  {
      Console.WriteLine($"{issuer.ID}: {issuer.Name}");
  }
  ```

  ```go Go
  client := anthropic.NewClient()

  issuers := client.Organization.Federation.Issuers.ListAutoPaging(context.Background(), anthropic.OrganizationFederationIssuerListParams{
  	Limit: anthropic.Int(20),
  })

  for issuers.Next() {
  	issuer := issuers.Current()
  	fmt.Printf("%s: %s\n", issuer.ID, issuer.Name)
  }
  if err := issuers.Err(); err != nil {
  	log.Fatal(err)
  }
  ```

  ```java Java
  import com.anthropic.models.organization.federation.issuers.IssuerListParams;

  void main() {
      AnthropicClient client = AnthropicOkHttpClient.fromEnv();

      var params = IssuerListParams.builder()
          .limit(20)
          .build();
      var issuers = client.organization().federation().issuers().list(params);

      for (var issuer : issuers.autoPager()) {
          IO.println(issuer.id() + ": " + issuer.name());
      }
  }
  ```

  ```php PHP
  $client = new Client();

  $issuers = $client->organization->federation->issuers->list(limit: 20);

  foreach ($issuers->getItems() as $issuer) {
      echo "{$issuer->id}: {$issuer->name}\n";
  }
  ```

  ```ruby Ruby
  client = Anthropic::Client.new

  issuers = client.organization.federation.issuers.list(limit: 20)

  issuers.data.each do |issuer|
    puts "#{issuer.id}: #{issuer.name}"
  end
  ```

  ```rust Rust
  let client = Client::from_env()?;

  let params = IssuerListParams::new().limit(20);
  let mut issuers = client
      .organization()
      .federation()
      .issuers()
      .list(params)
      .auto_pager();

  while let Some(issuer) = issuers.try_next().await? {
      println!("{}: {}", issuer.id, issuer.name);
  }
  ```
</CodeGroup>

Archive an issuer:

<CodeGroup>
  ```bash cURL
  curl --fail-with-body -sS -X POST "https://api.anthropic.com/v1/organizations/federation_issuers/fdis_01ABCDEFabcdef0123456789XY/archive" \
    -H "authorization: Bearer $ANTHROPIC_AUTH_TOKEN" \
    -H "anthropic-version: 2026-10-21"
  ```

  ```bash CLI
  ant organization:federation:issuers archive \
    --federation-issuer-id fdis_01ABCDEFabcdef0123456789XY
  ```

  ```python Python
  client = anthropic.Anthropic()

  issuer = client.organization.federation.issuers.archive(
      "fdis_01ABCDEFabcdef0123456789XY"
  )

  print(f"id: {issuer.id}")
  print(f"archived_at: {issuer.archived_at}")
  ```

  ```typescript TypeScript
  const client = new Anthropic();

  const issuer = await client.organization.federation.issuers.archive(
    "fdis_01ABCDEFabcdef0123456789XY"
  );

  console.log(`id: ${issuer.id}`);
  console.log(`archived_at: ${issuer.archived_at}`);
  ```

  ```csharp C#
  AnthropicClient client = new();

  var issuer = await client.Organization.Federation.Issuers.Archive(
      "fdis_01ABCDEFabcdef0123456789XY"
  );

  Console.WriteLine($"id: {issuer.ID}");
  Console.WriteLine($"archived_at: {issuer.ArchivedAt:O}");
  ```

  ```go Go
  client := anthropic.NewClient()

  issuer, err := client.Organization.Federation.Issuers.Archive(
  	context.Background(),
  	"fdis_01ABCDEFabcdef0123456789XY",
  )
  if err != nil {
  	log.Fatal(err)
  }

  fmt.Printf("id: %s\n", issuer.ID)
  fmt.Printf("archived_at: %s\n", issuer.ArchivedAt)
  ```

  ```java Java
  AnthropicClient client = AnthropicOkHttpClient.fromEnv();

  var issuer = client.organization().federation().issuers()
      .archive("fdis_01ABCDEFabcdef0123456789XY");

  IO.println("id: " + issuer.id());
  IO.println("archived_at: " + issuer.archivedAt().orElseThrow());
  ```

  ```php PHP
  $client = new Client();

  $issuer = $client->organization->federation->issuers->archive(
      federationIssuerID: 'fdis_01ABCDEFabcdef0123456789XY',
  );

  echo "id: {$issuer->id}\n";
  echo "archived_at: {$issuer->archivedAt?->format(DATE_ATOM)}\n";
  ```

  ```ruby Ruby
  client = Anthropic::Client.new

  issuer_id = "fdis_01ABCDEFabcdef0123456789XY"
  issuer = client.organization.federation.issuers.archive(issuer_id)

  puts "id: #{issuer.id}"
  puts "archived_at: #{issuer.archived_at}"
  ```

  ```rust Rust
  let client = Client::from_env()?;

  let issuer = client
      .organization()
      .federation()
      .issuers()
      .archive("fdis_01ABCDEFabcdef0123456789XY")
      .await?;

  println!("id: {}", issuer.id);
  if let Some(archived_at) = &issuer.archived_at {
      println!("archived_at: {archived_at}");
  }
  ```
</CodeGroup>

To read or update a single issuer, use `GET` and `POST` on `/v1/organizations/federation_issuers/{issuer_id}`. An OAuth caller cannot update an issuer that backs a rule whose `oauth_scope` is anything other than `workspace:developer` or `workspace:inference`. See [Permissions and constraints](https://platform.claude.com/docs/en/manage-claude/wif-admin-api#permissions-and-constraints).

For complete parameter details and response schemas, see the [Federation issuers API reference](https://platform.claude.com/docs/en/api/organization/federation/issuers).

## Federation rules

A [federation rule](https://platform.claude.com/docs/en/manage-claude/workload-identity-federation#federation-rules) (`fdrl_...`) binds an issuer to a service account. JWTs from the issuer that satisfy the rule’s match conditions can mint tokens that act as the rule’s target. The `workspace_id` in the create request enables the rule in that workspace at creation. Add more workspaces later through the `/federation_rules/{rule_id}/workspaces` subresource. Create requests require either `workspace_id` or `applies_to_all_workspaces: true`.

Create a rule. This example lets GitHub Actions deploys from the main branch act as the service account:

<CodeGroup>
  ```bash cURL
  curl --fail-with-body -sS "https://api.anthropic.com/v1/organizations/federation_rules" \
    -H "authorization: Bearer $ANTHROPIC_AUTH_TOKEN" \
    -H "anthropic-version: 2026-10-21" \
    -H "content-type: application/json" \
    -d '{
      "name": "gha-deploy",
      "issuer_id": "fdis_01ABCDEFabcdef0123456789XY",
      "match": {
        "subject_prefix": "repo:my-org/my-repo:ref:refs/heads/main",
        "claims": {"repository_owner": "my-org"}
      },
      "target": {
        "type": "service_account",
        "service_account_id": "svac_01ABCDEFabcdef0123456789XY"
      },
      "workspace_id": "wrkspc_01JwQvzr7rXLA5AGx3HKfFUJ",
      "oauth_scope": "workspace:developer",
      "token_lifetime_seconds": 600
    }'
  ```

  ```bash CLI
  ant organization:federation:rules create <<'YAML'
  name: gha-deploy
  issuer_id: fdis_01ABCDEFabcdef0123456789XY
  match:
    subject_prefix: "repo:my-org/my-repo:ref:refs/heads/main"
    claims:
      repository_owner: my-org
  target:
    type: service_account
    service_account_id: svac_01ABCDEFabcdef0123456789XY
  workspace_id: wrkspc_01JwQvzr7rXLA5AGx3HKfFUJ
  oauth_scope: "workspace:developer"
  token_lifetime_seconds: 600
  YAML
  ```

  ```python Python
  client = anthropic.Anthropic()

  rule = client.organization.federation.rules.create(
      name="gha-deploy",
      issuer_id="fdis_01ABCDEFabcdef0123456789XY",
      match={
          "subject_prefix": "repo:my-org/my-repo:ref:refs/heads/main",
          "claims": {"repository_owner": "my-org"},
      },
      target={
          "type": "service_account",
          "service_account_id": "svac_01ABCDEFabcdef0123456789XY",
      },
      workspace_id="wrkspc_01JwQvzr7rXLA5AGx3HKfFUJ",
      oauth_scope="workspace:developer",
      token_lifetime_seconds=600,
  )

  print(f"id: {rule.id}")
  print(f"name: {rule.name}")
  ```

  ```typescript TypeScript
  const client = new Anthropic();

  const rule = await client.organization.federation.rules.create({
    name: "gha-deploy",
    issuer_id: "fdis_01ABCDEFabcdef0123456789XY",
    match: {
      subject_prefix: "repo:my-org/my-repo:ref:refs/heads/main",
      claims: { repository_owner: "my-org" }
    },
    target: {
      type: "service_account",
      service_account_id: "svac_01ABCDEFabcdef0123456789XY"
    },
    workspace_id: "wrkspc_01JwQvzr7rXLA5AGx3HKfFUJ",
    oauth_scope: "workspace:developer",
    token_lifetime_seconds: 600
  });

  console.log(`id: ${rule.id}`);
  console.log(`name: ${rule.name}`);
  ```

  ```csharp C#
  AnthropicClient client = new();

  var rule = await client.Organization.Federation.Rules.Create(new()
  {
      Name = "gha-deploy",
      IssuerID = "fdis_01ABCDEFabcdef0123456789XY",
      Match = new()
      {
          SubjectPrefix = "repo:my-org/my-repo:ref:refs/heads/main",
          Claims = new Dictionary<string, string> { ["repository_owner"] = "my-org" }
      },
      Target = new() { ServiceAccountID = "svac_01ABCDEFabcdef0123456789XY" },
      WorkspaceID = "wrkspc_01JwQvzr7rXLA5AGx3HKfFUJ",
      OAuthScope = "workspace:developer",
      TokenLifetimeSeconds = 600
  });

  Console.WriteLine($"id: {rule.ID}");
  Console.WriteLine($"name: {rule.Name}");
  ```

  ```go Go
  client := anthropic.NewClient()

  rule, err := client.Organization.Federation.Rules.New(context.Background(), anthropic.OrganizationFederationRuleNewParams{
  	Name:     "gha-deploy",
  	IssuerID: "fdis_01ABCDEFabcdef0123456789XY",
  	Match: anthropic.FederationRuleMatchParam{
  		SubjectPrefix: anthropic.String("repo:my-org/my-repo:ref:refs/heads/main"),
  		Claims:        map[string]string{"repository_owner": "my-org"},
  	},
  	Target: anthropic.ServiceAccountTargetParam{
  		ServiceAccountID: "svac_01ABCDEFabcdef0123456789XY",
  	},
  	WorkspaceID:          anthropic.String("wrkspc_01JwQvzr7rXLA5AGx3HKfFUJ"),
  	OAuthScope:           "workspace:developer",
  	TokenLifetimeSeconds: anthropic.Int(600),
  })
  if err != nil {
  	log.Fatal(err)
  }

  fmt.Printf("id: %s\n", rule.ID)
  fmt.Printf("name: %s\n", rule.Name)
  ```

  ```java Java
  import com.anthropic.core.JsonValue;
  import com.anthropic.models.organization.federation.rules.FederationRuleMatch;
  import com.anthropic.models.organization.federation.rules.ServiceAccountTarget;
  import com.anthropic.models.organization.federation.rules.RuleCreateParams;

  void main() {
      AnthropicClient client = AnthropicOkHttpClient.fromEnv();

      var match = FederationRuleMatch.builder()
          .subjectPrefix("repo:my-org/my-repo:ref:refs/heads/main")
          .claims(FederationRuleMatch.Claims.builder()
              .putAdditionalProperty("repository_owner", JsonValue.from("my-org"))
              .build())
          .build();
      var params = RuleCreateParams.builder()
          .name("gha-deploy")
          .issuerId("fdis_01ABCDEFabcdef0123456789XY")
          .match(match)
          .target(ServiceAccountTarget.of("svac_01ABCDEFabcdef0123456789XY"))
          .workspaceId("wrkspc_01JwQvzr7rXLA5AGx3HKfFUJ")
          .oauthScope("workspace:developer")
          .tokenLifetimeSeconds(600)
          .build();
      var rule = client.organization().federation().rules().create(params);

      IO.println("id: " + rule.id());
      IO.println("name: " + rule.name());
  }
  ```

  ```php PHP
  $client = new Client();

  $rule = $client->organization->federation->rules->create(
      name: 'gha-deploy',
      issuerID: 'fdis_01ABCDEFabcdef0123456789XY',
      match: [
          'subjectPrefix' => 'repo:my-org/my-repo:ref:refs/heads/main',
          'claims' => ['repository_owner' => 'my-org'],
      ],
      target: [
          'type' => 'service_account',
          'serviceAccountID' => 'svac_01ABCDEFabcdef0123456789XY',
      ],
      workspaceID: 'wrkspc_01JwQvzr7rXLA5AGx3HKfFUJ',
      oauthScope: 'workspace:developer',
      tokenLifetimeSeconds: 600,
  );

  echo "id: {$rule->id}\n";
  echo "name: {$rule->name}\n";
  ```

  ```ruby Ruby
  client = Anthropic::Client.new

  rule = client.organization.federation.rules.create(
    name: "gha-deploy",
    issuer_id: "fdis_01ABCDEFabcdef0123456789XY",
    match: {
      subject_prefix: "repo:my-org/my-repo:ref:refs/heads/main",
      claims: {repository_owner: "my-org"}
    },
    target: {
      type: :service_account,
      service_account_id: "svac_01ABCDEFabcdef0123456789XY"
    },
    workspace_id: "wrkspc_01JwQvzr7rXLA5AGx3HKfFUJ",
    oauth_scope: "workspace:developer",
    token_lifetime_seconds: 600
  )

  puts "id: #{rule.id}"
  puts "name: #{rule.name}"
  ```

  ```rust Rust
  let client = Client::from_env()?;

  let rule_match = FederationRuleMatch::new()
      .subject_prefix("repo:my-org/my-repo:ref:refs/heads/main")
      .claims([("repository_owner", "my-org")]);
  let target = FederationRuleTarget::service_account("svac_01ABCDEFabcdef0123456789XY");
  let params = RuleCreateParams::builder()
      .name("gha-deploy")
      .issuer_id("fdis_01ABCDEFabcdef0123456789XY")
      .rule_match(rule_match)
      .target(target)
      .workspace_id("wrkspc_01JwQvzr7rXLA5AGx3HKfFUJ")
      .oauth_scope("workspace:developer")
      .token_lifetime_seconds(600)
      .build();
  let rule = client
      .organization()
      .federation()
      .rules()
      .create(params)
      .await?;

  println!("id: {}", rule.id);
  println!("name: {}", rule.name);
  ```
</CodeGroup>

List rules, optionally filtered by issuer:

<CodeGroup>
  ```bash cURL
  curl --fail-with-body -sS "https://api.anthropic.com/v1/organizations/federation_rules?issuer_id=fdis_01ABCDEFabcdef0123456789XY" \
    -H "authorization: Bearer $ANTHROPIC_AUTH_TOKEN" \
    -H "anthropic-version: 2026-10-21"
  ```

  ```bash CLI
  ant organization:federation:rules list \
    --issuer-id fdis_01ABCDEFabcdef0123456789XY
  ```

  ```python Python
  client = anthropic.Anthropic()

  rules = client.organization.federation.rules.list(
      issuer_id="fdis_01ABCDEFabcdef0123456789XY"
  )

  for rule in rules:
      print(f"{rule.id}: {rule.name}")
  ```

  ```typescript TypeScript
  const client = new Anthropic();

  for await (const rule of client.organization.federation.rules.list({
    issuer_id: "fdis_01ABCDEFabcdef0123456789XY"
  })) {
    console.log(`${rule.id}: ${rule.name}`);
  }
  ```

  ```csharp C#
  AnthropicClient client = new();

  var page = await client.Organization.Federation.Rules.List(new()
  {
      IssuerID = "fdis_01ABCDEFabcdef0123456789XY"
  });

  await foreach (var rule in page.Paginate())
  {
      Console.WriteLine($"{rule.ID}: {rule.Name}");
  }
  ```

  ```go Go
  client := anthropic.NewClient()

  rules := client.Organization.Federation.Rules.ListAutoPaging(context.Background(), anthropic.OrganizationFederationRuleListParams{
  	IssuerID: anthropic.String("fdis_01ABCDEFabcdef0123456789XY"),
  })

  for rules.Next() {
  	rule := rules.Current()
  	fmt.Printf("%s: %s\n", rule.ID, rule.Name)
  }
  if err := rules.Err(); err != nil {
  	log.Fatal(err)
  }
  ```

  ```java Java
  import com.anthropic.models.organization.federation.rules.RuleListParams;

  void main() {
      AnthropicClient client = AnthropicOkHttpClient.fromEnv();

      var params = RuleListParams.builder()
          .issuerId("fdis_01ABCDEFabcdef0123456789XY")
          .build();
      var rules = client.organization().federation().rules().list(params);

      for (var rule : rules.autoPager()) {
          IO.println(rule.id() + ": " + rule.name());
      }
  }
  ```

  ```php PHP
  $client = new Client();

  $rules = $client->organization->federation->rules->list(
      issuerID: 'fdis_01ABCDEFabcdef0123456789XY',
  );

  foreach ($rules->getItems() as $rule) {
      echo "{$rule->id}: {$rule->name}\n";
  }
  ```

  ```ruby Ruby
  client = Anthropic::Client.new

  rules = client.organization.federation.rules.list(
    issuer_id: "fdis_01ABCDEFabcdef0123456789XY"
  )

  rules.data.each do |rule|
    puts "#{rule.id}: #{rule.name}"
  end
  ```

  ```rust Rust
  let client = Client::from_env()?;

  let params = RuleListParams::new().issuer_id("fdis_01ABCDEFabcdef0123456789XY");
  let mut rules = client
      .organization()
      .federation()
      .rules()
      .list(params)
      .auto_pager();

  while let Some(rule) = rules.try_next().await? {
      println!("{}: {}", rule.id, rule.name);
  }
  ```
</CodeGroup>

Archive a rule:

<CodeGroup>
  ```bash cURL
  curl --fail-with-body -sS -X POST "https://api.anthropic.com/v1/organizations/federation_rules/fdrl_01ABCDEFabcdef0123456789XY/archive" \
    -H "authorization: Bearer $ANTHROPIC_AUTH_TOKEN" \
    -H "anthropic-version: 2026-10-21"
  ```

  ```bash CLI
  ant organization:federation:rules archive \
    --federation-rule-id fdrl_01ABCDEFabcdef0123456789XY
  ```

  ```python Python
  client = anthropic.Anthropic()

  rule = client.organization.federation.rules.archive("fdrl_01ABCDEFabcdef0123456789XY")

  print(f"id: {rule.id}")
  print(f"archived_at: {rule.archived_at}")
  ```

  ```typescript TypeScript
  const client = new Anthropic();

  const rule = await client.organization.federation.rules.archive(
    "fdrl_01ABCDEFabcdef0123456789XY"
  );

  console.log(`id: ${rule.id}`);
  console.log(`archived_at: ${rule.archived_at}`);
  ```

  ```csharp C#
  AnthropicClient client = new();

  var rule = await client.Organization.Federation.Rules.Archive(
      "fdrl_01ABCDEFabcdef0123456789XY"
  );

  Console.WriteLine($"id: {rule.ID}");
  Console.WriteLine($"archived_at: {rule.ArchivedAt:O}");
  ```

  ```go Go
  client := anthropic.NewClient()

  rule, err := client.Organization.Federation.Rules.Archive(
  	context.Background(),
  	"fdrl_01ABCDEFabcdef0123456789XY",
  )
  if err != nil {
  	log.Fatal(err)
  }

  fmt.Printf("id: %s\n", rule.ID)
  fmt.Printf("archived_at: %s\n", rule.ArchivedAt)
  ```

  ```java Java
  AnthropicClient client = AnthropicOkHttpClient.fromEnv();

  var rule = client.organization().federation().rules()
      .archive("fdrl_01ABCDEFabcdef0123456789XY");

  IO.println("id: " + rule.id());
  IO.println("archived_at: " + rule.archivedAt().orElseThrow());
  ```

  ```php PHP
  $client = new Client();

  $rule = $client->organization->federation->rules->archive(
      federationRuleID: 'fdrl_01ABCDEFabcdef0123456789XY',
  );

  echo "id: {$rule->id}\n";
  echo "archived_at: {$rule->archivedAt?->format(DATE_ATOM)}\n";
  ```

  ```ruby Ruby
  client = Anthropic::Client.new

  rule_id = "fdrl_01ABCDEFabcdef0123456789XY"
  rule = client.organization.federation.rules.archive(rule_id)

  puts "id: #{rule.id}"
  puts "archived_at: #{rule.archived_at}"
  ```

  ```rust Rust
  let client = Client::from_env()?;

  let rule = client
      .organization()
      .federation()
      .rules()
      .archive("fdrl_01ABCDEFabcdef0123456789XY")
      .await?;

  println!("id: {}", rule.id);
  if let Some(archived_at) = &rule.archived_at {
      println!("archived_at: {archived_at}");
  }
  ```
</CodeGroup>

The list endpoint returns a page of rules and the cursor for the next page:

```json
{
  "data": [{ "id": "fdrl_...", "name": "gha-deploy", "...": "..." }],
  "next_page": "..."
}
```

To read or update a single rule, use `GET` and `POST` on `/v1/organizations/federation_rules/{rule_id}`. To manage the workspaces a rule can mint tokens in, use `GET` and `POST` on `/v1/organizations/federation_rules/{rule_id}/workspaces`, and `DELETE` on `/v1/organizations/federation_rules/{rule_id}/workspaces/{workspace_id}`.

For complete parameter details and response schemas, see the [Federation rules API reference](https://platform.claude.com/docs/en/api/organization/federation/rules).

## Permissions and constraints

<Note>
  * OAuth-authenticated callers can only create or modify rules whose `oauth_scope` is `workspace:developer` or `workspace:inference`. To create or modify a rule with any other scope (such as `org:admin` or `workspace:manage_tunnels`), use the Console.
  * An OAuth caller cannot update a federation issuer that backs a rule whose `oauth_scope` is anything other than `workspace:developer` or `workspace:inference` (such as `org:admin` or `workspace:manage_tunnels`). Consider registering a dedicated issuer for the bootstrap rule so the issuers behind workspace-scoped rules stay updatable through the API.
  * These endpoints do not accept Admin API keys, for reads or writes. Use an `org:admin` OAuth token.
  * A federated token cannot set `organization_role` to `admin` on a new or existing service account, even one that is already `admin`. To set that role, use an [interactive token](https://platform.claude.com/docs/en/manage-claude/wif-admin-api#interactive-your-terminal) or the Console.
</Note>

A federated token also cannot [invite, change, or remove admins](https://platform.claude.com/docs/en/manage-claude/sensitive-actions#manage-admins) of your organization.

A rule with `oauth_scope: org:admin` must target a service account whose `organization_role` is `admin`. Resource names must match `^[a-z0-9-]+$`, be 1 to 255 characters, and be unique within an organization for each resource type. For the full field-level constraints, see [Validation rules](https://platform.claude.com/docs/en/manage-claude/wif-reference#validation-rules).

## Pagination and archiving

The service-account, federation-issuer, and federation-rule list endpoints accept `limit` (the page size, 1 to 100, default 20) and a `page` cursor taken from the previous response. Pass the response’s `next_page` value as the `page` query parameter on the next request. The SDK fetches further pages on demand when you iterate with `for` (typescript: `for await`; csharp: `Paginate()`; go: `ListAutoPaging()`; java: `autoPager()`; php: `pagingEachItem()`; ruby: `auto_paging_each`; rust: `auto_pager()`), and so does the `ant` CLI. The rule-workspaces subresource list returns the full set without pagination. Lists hide archived resources by default. Pass `include_archived=true` to include them.

Archiving is a soft delete. It is idempotent, so archiving an already-archived resource succeeds. Archiving an issuer or a service account returns `400` while a live federation rule references it. Archive the rule first.

## See also

* [Workload Identity Federation](https://platform.claude.com/docs/en/manage-claude/workload-identity-federation): concepts and the Console setup walkthrough
* [WIF reference](https://platform.claude.com/docs/en/manage-claude/wif-reference): environment variables, validation rules, OAuth scopes, and error codes
* [Admin API](https://platform.claude.com/docs/en/manage-claude/admin-api): the rest of the organization management surface
* [Admin API reference](https://platform.claude.com/docs/en/api/organization): generated request and response schemas for the service account and federation endpoints