---
title: WIF reference
url: https://platform.claude.com/docs/en/manage-claude/wif-reference
description: Environment variables, validation rules, profile configuration, and error reference for Workload Identity Federation.
---

This page collects the configuration surfaces, validation constraints, and error mappings for [Workload Identity Federation](https://platform.claude.com/docs/en/manage-claude/workload-identity-federation) (WIF). For setup walkthroughs, see [Identity providers](https://platform.claude.com/docs/en/manage-claude/workload-identity-federation#identity-providers).

## Token exchange request

`POST /v1/oauth/token` accepts a JSON body using the [RFC 7523](https://www.rfc-editor.org/rfc/rfc7523) `jwt-bearer` grant. The SDK builds this request for you from the [environment variables](https://platform.claude.com/docs/en/manage-claude/wif-reference#environment-variables).

| Field | Required | Description |
| ----- | ----- | ----- |
| `grant_type` | Yes | Always `urn:ietf:params:oauth:grant-type:jwt-bearer`. |
| `assertion` | Yes | The OIDC JWT issued by your identity provider. |
| `federation_rule_id` | Yes | Tagged ID (`fdrl_...`) of the federation rule to evaluate. |
| `organization_id` | Yes | UUID of your Anthropic organization. |
| `service_account_id` | No | Tagged ID (`svac_...`) of the rule’s target service account. The rule, not this field, determines which account the token acts as. If you send the field, it must be that account’s ID. |
| `workspace_id` | Conditional | Tagged ID (`wrkspc_...`) of the workspace to scope the minted token to. Required when the rule is enabled for all workspaces or for more than one. When omitted, the server selects the rule’s sole enabled workspace. The literal `default` also works for the organization’s Default Workspace but is deprecated. Use that workspace’s `wrkspc_...` ID. |

## Token exchange response

`POST /v1/oauth/token` returns a standard OAuth 2.0 token response ([RFC 6749 §5.1](https://www.rfc-editor.org/rfc/rfc6749#section-5.1)):

| Field | Type | Description |
| ----- | ----- | ----- |
| `access_token` | string | The short-lived Anthropic token, prefixed `sk-ant-oat01-...`. Pass it as `Authorization: Bearer <token>`. |
| `token_type` | string | Always `Bearer`. |
| `expires_in` | integer | Seconds until the token expires. |
| `scope` | string | The OAuth scope granted by the matched rule. |

## Environment variables

The SDK reads these variables to perform a federated token exchange with no constructor arguments.

| Variable | Required | Description |
| ----- | ----- | ----- |
| `ANTHROPIC_FEDERATION_RULE_ID` | Yes | Tagged ID (`fdrl_...`) of the federation rule to evaluate. |
| `ANTHROPIC_ORGANIZATION_ID` | Yes | UUID of your Anthropic organization. Find it on the [Organization](https://platform.claude.com/settings/organization) page in the Claude Console. |
| `ANTHROPIC_IDENTITY_TOKEN_FILE` | One of `_TOKEN_FILE` or `_TOKEN` | Filesystem path to the JWT issued by your identity provider (IdP). The SDK rereads this file on every exchange so that projected tokens that rotate on disk are always current. `/var/run/secrets/anthropic.com/token` is an example. |
| `ANTHROPIC_IDENTITY_TOKEN` | One of `_TOKEN_FILE` or `_TOKEN` | The literal JWT as a string. Use when your platform injects the token as an environment variable rather than a file. `eyJhbGciOiJSUzI1NiIs...` is an example. |
| `ANTHROPIC_SERVICE_ACCOUNT_ID` | No | Tagged ID (`svac_...`) of the rule’s target service account. The rule, not this variable, determines which account the token acts as. If you set the variable, it must be that account’s ID. |
| `ANTHROPIC_WORKSPACE_ID` | Conditional | Tagged ID (`wrkspc_...`) of the workspace to scope the minted token to. Required when the federation rule is enabled for all workspaces or for more than one. Optional when the rule is bound to a single workspace. |
| `ANTHROPIC_PROFILE` | No | Name of a [configuration profile](https://platform.claude.com/docs/en/manage-claude/wif-reference#profile-configuration-file) to load. Takes precedence over the federation environment variables in this table. `staging-profile` is an example. |

The direct environment-variable federation path activates only when `ANTHROPIC_FEDERATION_RULE_ID`, `ANTHROPIC_ORGANIZATION_ID`, and one of `ANTHROPIC_IDENTITY_TOKEN_FILE` or `ANTHROPIC_IDENTITY_TOKEN` are all set. The SDK also reads `ANTHROPIC_WORKSPACE_ID`, but this path activates with or without it.

The exchange scopes the minted token to the workspace that `ANTHROPIC_WORKSPACE_ID` names, so switching workspaces requires a new exchange. Without a profile, the `ant` CLI does not pass this variable into the exchange. With the `ant` CLI, set `workspace_id` in a federation profile and set `ANTHROPIC_PROFILE` to its name. `ANTHROPIC_WORKSPACE_ID` also accepts the literal `default` for the Default Workspace, but that form is deprecated. Use the workspace’s `wrkspc_...` ID.

<Warning>
  A variable that is set to an empty string can occupy its slot in the credential precedence chain. Unset unused credential variables rather than blanking them.
</Warning>

### Credential precedence

The SDK resolves credentials in this order. The first source that yields a credential wins.

| Order | Source | Notes |
| ----- | ----- | ----- |
| 1 | Constructor argument (API key, access token, or credentials) | Always overrides everything else. |
| 2 | `ANTHROPIC_API_KEY` or `ANTHROPIC_AUTH_TOKEN` | Overrides federation entirely. Unset these when migrating from API keys. |
| 3 | `ANTHROPIC_PROFILE` | Loads `<config_dir>/configs/<name>.json`. If the named profile is missing, the SDK reports an error instead of trying the next source. |
| 4 | Federation environment variables | `ANTHROPIC_FEDERATION_RULE_ID` + `ANTHROPIC_ORGANIZATION_ID` + `ANTHROPIC_IDENTITY_TOKEN[_FILE]`. |
| 5 | Active profile | Resolved from `<config_dir>/active_config`, falling back to a profile named `default`. |

In the `ant` CLI, the settings for [Claude Models on Google Cloud (Anthropic managed)](https://platform.claude.com/docs/en/build-with-claude/claude-models-on-google-cloud/anthropic-managed#authentication) rank after the federation environment variables and before the active profile. The settings are the project, the workspace ID, and the location. You set them with the `--google-cloud-*` flags or the `ANTHROPIC_GOOGLE_CLOUD_*` variables. The CLI uses these settings when any one of them is set. With these settings, the CLI gets its credential from Google Application Default Credentials.

When a profile is loaded, environment variables fill any fields the profile omits but never override fields the profile sets explicitly. For example, `ANTHROPIC_WORKSPACE_ID` fills `workspace_id` only when the active profile does not set it.

The `ant` CLI’s `--profile` flag doesn’t follow the order in the table. With the [latest version of `ant`](https://platform.claude.com/docs/en/cli-sdks-libraries/cli/quickstart#installation), API requests that use a profile passed with `--profile` ignore `ANTHROPIC_API_KEY`, `ANTHROPIC_AUTH_TOKEN`, and `ANTHROPIC_BASE_URL`. For details, see [Switch between workspaces](https://platform.claude.com/docs/en/cli-sdks-libraries/cli/authentication#switch-between-workspaces) in CLI authentication options.

## Profile configuration file

A profile is a named configuration file that the SDK and the `ant` CLI both read. Profiles let you ship federation parameters with your container image or switch between environments without changing code.

### Configuration directory

The SDK locates the configuration directory in this order:

1. `$ANTHROPIC_CONFIG_DIR`.
2. `~/.config/anthropic` on Linux and macOS.
3. `%APPDATA%\Anthropic` on Windows.

### Active profile

The active profile name resolves in this order:

1. `$ANTHROPIC_PROFILE`.
2. The contents of `<config_dir>/active_config`. `ant profile activate <name>` writes this one-line file. So does `ant auth login` when it names a profile or when the file doesn’t exist yet.
3. The literal name `default`.

Claude Code and the Claude Agent SDK honor this same resolution order, so a federation profile configured here also authenticates those tools without additional setup.

### File layout

| Path | Contents | Sensitivity |
| ----- | ----- | ----- |
| `<config_dir>/configs/<profile>.json` | `version`, the `authentication` block, `organization_id`, `workspace_id`, and `base_url`. | Non-secret. Safe to commit or build into an image. |
| `<config_dir>/credentials/<profile>.json` | `version`, the cached `access_token`, `expires_at`, and (for interactive sign-in) `refresh_token`. | Secret. The SDK writes this file with mode `0600`. |

Both the config file and the credentials file carry a top-level string `version` field in `major.minor` format, such as `"1.0"`. The SDK writes this field automatically. If you omit it when authoring a config by hand, the SDK treats the file as the current version.

### Federation profile example

```json configs/production.json
{
  "version": "1.0",
  "authentication": {
    "type": "oidc_federation",
    "federation_rule_id": "fdrl_...",
    "service_account_id": "svac_...",
    "identity_token": {
      "source": "file",
      "path": "/var/run/secrets/anthropic.com/token"
    }
  },
  "organization_id": "00000000-0000-0000-0000-000000000000",
  "workspace_id": "wrkspc_...",
  "base_url": "https://api.anthropic.com"
}
```

If you omit `authentication.identity_token`, the SDK falls back to `ANTHROPIC_IDENTITY_TOKEN_FILE` or `ANTHROPIC_IDENTITY_TOKEN` from the environment.

## OAuth scopes

The `oauth_scope` you set on a federation rule determines which Claude API endpoints the minted access token can call.

| Scope | Grants access to |
| ----- | ----- |
| `workspace:developer` | All non-administrative Claude API endpoints in the rule’s workspace: [Messages](https://platform.claude.com/docs/en/api/messages) (including streaming and token counting), [Models](https://platform.claude.com/docs/en/api/models/list), [Managed Agents](https://platform.claude.com/docs/en/managed-agents/overview) and their sessions, [Files](https://platform.claude.com/docs/en/build-with-claude/files), and [Skills](https://platform.claude.com/docs/en/build-with-claude/skills-guide). This matches the access a workspace API key in the same workspace has. |
| `workspace:inference` | The inference endpoints in the rule’s workspace: [Messages](https://platform.claude.com/docs/en/api/messages) (including streaming and token counting), [Models](https://platform.claude.com/docs/en/api/models/list), and the [OpenAI-compatible chat endpoint](https://platform.claude.com/docs/en/cli-sdks-libraries/libraries/openai-sdk). Use this for workloads that only need to call Claude and never need to manage Files, Skills, or other resources. |
| `workspace:manage_tunnels` | The [MCP tunnels API](https://platform.claude.com/docs/en/agents-and-tools/mcp-tunnels/reference#tunnels-api): create, list, and get tunnels, register and archive CA certificates, reveal and rotate the tunnel token, and archive tunnels. The Console’s create-tunnel modal window locks this scope when you create a rule from it. |
| `org:admin` | Full access to the [Admin API](https://platform.claude.com/docs/en/manage-claude/admin-api) (such as organization members, invites, workspaces, and API keys). An `org:admin` access token can only create or modify rules scoped to `workspace:developer` or `workspace:inference`. It cannot update an issuer that backs a rule with any other scope. See [Permissions and constraints](https://platform.claude.com/docs/en/manage-claude/wif-admin-api#permissions-and-constraints). |
| `flagged_messages:read` | The Safety Cases API [endpoint that reads a flagged message](https://platform.claude.com/docs/en/manage-claude/enterprise-frontier-safeguards/safety-cases-api#read-a-message) from any workspace in the organization. |

A request to an endpoint outside the token’s scope returns HTTP 403.

### Permission boundaries

A federation rule’s `oauth_scope` is a ceiling: the minted token can never exceed it. The target service account’s `organization_role` (`developer` or `admin`) determines which scopes a rule can grant. A rule that grants `org:admin` must target a service account with `organization_role=admin`. Effective permissions are the intersection of the rule’s scope and the service account’s role.

| Rule `oauth_scope` | Service account `organization_role` | Effective permissions |
| ----- | ----- | ----- |
| `workspace:developer` | `admin` | Claude API access in the rule’s workspace only. The scope caps the token below the role. |
| `org:admin` | `admin` | Full Admin API access (such as organization members, invites, workspaces, and API keys), apart from a few requests. See [Permissions and constraints](https://platform.claude.com/docs/en/manage-claude/wif-admin-api#permissions-and-constraints). |

A rule with `flagged_messages:read` has these requirements:

* Its service account needs the `admin` organization role.
* An organization admin must create it in the Claude Console.
* Only an organization admin can edit it or change its issuer’s signing keys.

## Validation rules

Anthropic enforces these constraints when you create or update issuers and rules, and when it verifies an incoming JWT at exchange time.

For complete parameter details and response schemas, see the [Service accounts API reference](https://platform.claude.com/docs/en/api/organization/service_accounts), [Federation issuers API reference](https://platform.claude.com/docs/en/api/organization/federation/issuers), and [Federation rules API reference](https://platform.claude.com/docs/en/api/organization/federation/rules).

### Resource fields

| Field | Constraint |
| ----- | ----- |
| Issuer, rule, and service account `name` | Must match `^[a-z0-9-]+$`, length 1 to 255 characters. |
| `workspace_id` | Required on create unless `applies_to_all_workspaces` is true. The workspace (`wrkspc_...`) whose quota, billing, and rate limits apply to tokens minted under this rule. Must be a workspace in the same organization, and the target service account must be a member of that workspace. |
| `applies_to_all_workspaces` | Boolean. Set `true` to enable the rule in every workspace in the organization instead of naming one. Either this or `workspace_id` is required on create. |
| `token_lifetime_seconds` | Integer between `60` and `86400` (1 minute to 24 hours). Default `3600`. Anthropic rejects values outside this range at request time. See [Token lifetime and refresh](https://platform.claude.com/docs/en/manage-claude/workload-identity-federation#token-lifetime-and-refresh). |

### URL fields

Anthropic validates the `issuer_url`, `jwks.discovery_base`, and `jwks.url` fields:

| Constraint | Detail |
| ----- | ----- |
| Scheme | Must be `https`. |
| Port | Must be `443` (explicit or default). |
| Host | Must be a public DNS hostname for your OIDC provider. Must resolve to public IP addresses. Anthropic does not accept IP literals. |

URL validation failures return `400 invalid_request_error` with the field name as a prefix on the error message (for example, `issuer_url: url must use https scheme`).

<Note>
  URL constraints apply only to URLs that Anthropic connects to. Anthropic never fetches the `issuer_url` in `explicit_url` and `inline` JSON Web Key Set (JWKS) modes, or in `discovery` mode when `jwks.discovery_base` is set. It only compares that URL against the JWT `iss` claim as a string, so the URL may reference an internal hostname or non-standard port.
</Note>

### JWT verification

| Constraint | Detail |
| ----- | ----- |
| Maximum size | The `assertion` JWT must be at most 16 KiB. |
| Signing algorithm | Anthropic accepts only asymmetric algorithms (RSA and ECDSA families: ES256, ES384, ES512, RS256, RS384, RS512, PS256, PS384, PS512). It rejects HMAC (`HS256`, `HS384`, `HS512`) and `none`. |
| Key ID | The JWT header must carry a `kid` that matches a key in the issuer’s JWKS. Anthropic rejects tokens without `kid`. |
| Required claims | `sub` must be present. `iat` must be present and not in the future. `exp` must be present and in the future. |
| Single use | An assertion that carries a `jti` claim can be exchanged only once for each issuer. Anthropic rejects a repeat exchange with the same `jti` as a replay. The issuer’s `check_jti` field (enabled by default) controls this check. Assertions without a `jti` claim are not subject to it. See the [Federation issuers API reference](https://platform.claude.com/docs/en/api/organization/federation/issuers). |
| Maximum lifetime | The token’s lifetime (`exp` minus `iat`) must not exceed the issuer’s configured maximum (1 hour by default, configurable for each issuer in the Claude Console). |
| Clock skew | Anthropic applies a 30-second leeway to `exp`, `nbf`, and `iat`. |

## Rule matching semantics

A federation rule’s `match` block determines whether Anthropic accepts an incoming JWT. The JWT must satisfy every populated matcher. Set at least one of `subject_prefix`, `claims`, or `condition`. Anthropic rejects a `match` block that contains only `audience` or no matchers at all. This guards against rules that would accept every token from an issuer.

| Matcher | Type | Semantics |
| ----- | ----- | ----- |
| `subject_prefix` | string | Exact match against the JWT `sub` claim. A trailing `*` makes it a prefix match (the `sub` value must start with the characters before the `*`). Case-sensitive. |
| `audience` | string | The JWT `aud` claim must contain this exact string. When `aud` is an array, any element matching exactly satisfies the check. |
| `claims` | map\<string, string> | Each key is a top-level claim name and each value is the required exact string value. For nested, numeric, boolean, or complex claims such as lists and maps, use `condition` with a Common Expression Language (CEL) expression instead. |
| `condition` | string (CEL) | A [CEL](https://cel.dev/) expression that must evaluate to `true`. |

### CEL evaluation environment

The `condition` expression has access to a single variable:

| Variable | Type | Contents |
| ----- | ----- | ----- |
| `claims` | map | The full decoded JWT claim set. Nested objects are accessible as nested maps. |

Example:

```text wrap
claims.sub.startsWith("repo:acme-corp/") && claims.ref in ["refs/heads/main", "refs/heads/release"]
```

<Warning>
  CEL conditions are security boundaries. An expression that evaluates to `true` for more inputs than intended grants broader access than intended. Prefer the static matchers when they express your constraint.
</Warning>

## Errors

### Token exchange errors

`POST /v1/oauth/token` returns errors in the standard [API error shape](https://platform.claude.com/docs/en/api/errors). The SDK reports an exchange failure as `WorkloadIdentityError` (ruby: `Anthropic::Credentials::WorkloadIdentityError`; go: `error`; java: `UnexpectedStatusCodeException`; csharp: `WorkloadIdentityException`; php: `OAuthException`), which gives the HTTP status and the error details from the response body. Except in C# and PHP, the SDK also gives the request ID: on the error, in the exception’s response headers, or in the error’s message.

| Status | Error | Cause | Resolution |
| ----- | ----- | ----- | ----- |
| 400 | `invalid_request_error` | `federation_rule_id` is malformed or a required request field is missing. | Check the `fdrl_` ID and that the request body includes all required fields. |
| 400 | `invalid_request_error` | `workspace_id` is present but is not a well-formed `wrkspc_...` ID or the literal `default`. | Fix the `workspace_id` value. The response message names the expected format. |
| 401 | `authentication_error` | The JWT `iss` claim does not equal the registered `issuer_url` exactly. | Compare byte-for-byte, including trailing slashes and scheme: `jq -rR 'split(".")[1] \| gsub("-";"+") \| gsub("_";"/") \| @base64d \| fromjson \| .iss' <<< "$JWT"`. |
| 401 | `authentication_error` | JWKS fetch failed, JWKS is stale, or the JWT was signed with a key not in the JWKS. | For `inline` mode, update the issuer with the rotated keys. For `discovery` and `explicit_url`, confirm the JWKS endpoint is reachable on port 443. If the issuer recently rotated its signing key, see [Key rotation and caching](https://platform.claude.com/docs/en/manage-claude/wif-reference#key-rotation-and-caching). |
| 401 | `authentication_error` | The JWT `exp` claim is in the past (beyond the 30-second skew window). | Confirm your identity provider is projecting a fresh token and the SDK is rereading the token file. |
| 401 | `authentication_error` | The JWT was verified but its claims do not satisfy the rule’s `match` block. | Decode the JWT and compare each claim against the rule. `subject_prefix` is case-sensitive. `audience` requires an exact element match. |
| 401 | `authentication_error` | The `federation_rule_id` does not exist or is archived, or the JWT is not authorized for it (one error covers these cases to prevent enumeration). | Confirm the rule ID in the Claude Console and that the rule has not been archived. |
| 401 | `authentication_error` | The federation rule is enabled for all workspaces or for more than one, and the request omits `workspace_id`. The authentication history entry shows the reason `workspace_id_required`. | Set `ANTHROPIC_WORKSPACE_ID` (or the `workspace_id` body field on a raw request) to the `wrkspc_...` ID you want the token scoped to. With the `ant` CLI, set `workspace_id` in a federation profile and set `ANTHROPIC_PROFILE` to its name. See [Token exchange request](https://platform.claude.com/docs/en/manage-claude/wif-reference#token-exchange-request). |

Every assertion denial returns the same opaque `401` `authentication_error` with the fixed message `Authentication failed`, regardless of which check failed. A distinguishable error would let a caller probe rule configuration. The [authentication history](https://platform.claude.com/keys/workload-identity?tab=history) in the Claude Console records the deny reason on the attempt’s entry. For example, it shows `match_subject_prefix` when the `sub` claim fails the rule’s `subject_prefix`, or `workspace_id_required` when the rule spans multiple workspaces and the request names none. Requests rejected before the rule’s organization is confirmed (the `400 invalid_request_error` family in the previous table) leave no history entry. Their response messages name the problem directly. A `401` with no matching history entry usually means that Anthropic did not recognize the `federation_rule_id`.

### Common SDK-side failures

| Symptom | Cause | Resolution |
| ----- | ----- | ----- |
| SDK reports missing credentials instead of exchanging | One of `ANTHROPIC_FEDERATION_RULE_ID`, `ANTHROPIC_ORGANIZATION_ID`, or `ANTHROPIC_IDENTITY_TOKEN[_FILE]` is unset and no profile is active. | Set all three variables, or configure a profile. |
| SDK authenticates with an API key instead of federating | `ANTHROPIC_API_KEY` or `ANTHROPIC_AUTH_TOKEN` is set and wins precedence. | Unset the key or token variable. |
| File-not-found error on first request | The path in `ANTHROPIC_IDENTITY_TOKEN_FILE` does not exist. The SDK opens the file lazily at exchange time. | Confirm the projected-token volume is mounted and the path matches. |
| Token exchange succeeds but a Claude API request returns 403 | The minted token’s scope does not grant access to that endpoint. | Check the rule’s `oauth_scope` against [OAuth scopes](https://platform.claude.com/docs/en/manage-claude/wif-reference#oauth-scopes). |
| Authentication fails with empty credential | A credential environment variable is exported but set to an empty string. Empty values can win their precedence slot. | Unset the variable with `unset VAR` rather than `VAR=""`. |

## Troubleshoot a failed exchange

A `401` `authentication_error` response is intentionally opaque, and its message is always `Authentication failed`. The deny reason appears in the authentication history, not in the response.

<Tip>
  Start with the [authentication history page](https://platform.claude.com/keys/workload-identity?tab=history) in the Claude Console. Recent exchange attempts show the issuer and rule that Anthropic evaluated, the JWT claims that it inspected, and which validation step failed. This information usually makes the following checks unnecessary.
</Tip>

One common opaque failure is a replayed assertion. An assertion that carries a `jti` claim can be [exchanged only once](https://platform.claude.com/docs/en/manage-claude/wif-reference#jwt-verification). A workload that resends the same JWT (a retry loop, or a refresh that rereads an unrotated token) fails on the second exchange. The authentication history page shows these attempts with the reason `jti_reused`. To fix this, mint a fresh assertion for each exchange.

If you need to debug from the JWT itself, work through these checks in order:

<Steps>
  <Step title="Decode the JWT">
    Decode the assertion you sent so you can compare each claim against your issuer and rule configuration:

    ```bash
    jq -rR 'split(".")[1] | gsub("-";"+") | gsub("_";"/") | @base64d | fromjson' <<< "$JWT"
    ```
  </Step>

  <Step title="Check iss matches the issuer">
    The decoded `iss` claim must equal the registered `issuer_url` byte for byte, including scheme, port, and any trailing slash. A mismatch on a single character fails verification.
  </Step>

  <Step title="Check aud matches the rule">
    The decoded `aud` claim must contain the rule’s `audience` value as an exact match. When `aud` is an array, one element must match exactly.
  </Step>

  <Step title="Check sub and each claims entry">
    Compare `sub` against the rule’s `subject_prefix`. The comparison is case-sensitive. A trailing `*` makes it a prefix match, and anything else is exact. Compare every key in the rule’s `claims` map against the same-named top-level claim.
  </Step>

  <Step title="Check exp, nbf, and iat">
    `exp` must be in the future and `nbf`/`iat` must be in the past, within the 30-second skew window. If the workload host’s clock has drifted, Anthropic rejects an otherwise valid token.
  </Step>

  <Step title="Check JWKS reachability">
    For `discovery` mode, fetch `<jwks.discovery_base or issuer_url>/.well-known/openid-configuration` over public HTTPS on port 443 and confirm `jwks_uri` resolves. For `explicit_url`, fetch the JWKS URL directly. For `inline`, confirm the issuer’s signing key has not rotated since you registered the keys.

    If the issuer rotated its signing key and immediately started signing with it, exchanges can fail for up to a minute while Anthropic’s JWKS cache refreshes. See [Key rotation and caching](https://platform.claude.com/docs/en/manage-claude/wif-reference#key-rotation-and-caching).
  </Step>
</Steps>

## JWKS source modes

When you register a federation issuer, the `jwks` field controls how Anthropic obtains the public keys used to verify JWT signatures from that issuer. Its `type` field selects the source mode:

| `jwks.type` | `jwks` shape | Behavior | Use when |
| ----- | ----- | ----- | ----- |
| `discovery` (default) | `{ "type": "discovery", "discovery_base": "https://..." }` (set the optional `discovery_base` when the discovery URL differs from `issuer_url`) | Anthropic fetches `<discovery_base or issuer_url>/.well-known/openid-configuration`, reads `jwks_uri` from the discovery document, and fetches the JWKS from there. | Your IdP serves a standard OIDC discovery document on the public internet. Most managed providers (EKS, GKE, Cloud Run, GitHub Actions, Entra ID) support this. |
| `explicit_url` | `{ "type": "explicit_url", "url": "https://..." }` | Anthropic fetches the JWKS directly from `url`. Anthropic uses the `issuer_url` only for string comparison against the JWT `iss` claim and never connects to it. | Your IdP does not serve a discovery document, or discovery is internal-only but the JWKS is publicly reachable. |
| `inline` | `{ "type": "inline", "keys": [...] }` | You supply the array of JWK objects inline (the `keys` array from the JWKS document, not the wrapper object). Anthropic makes no outbound request. Anthropic uses the `issuer_url` only for `iss` comparison. | Air-gapped environments, self-managed Kubernetes clusters with cluster-internal issuer URLs, or when you want explicit control over key rotation. |

Each `type` takes its own companion fields, so those fields are mutually exclusive. Both `discovery` and `explicit_url` also accept an optional `ca_cert_pem` string for issuers that serve TLS from a private CA.

### Key rotation and caching

In `discovery` and `explicit_url` modes, Anthropic caches the fetched JWKS. After your identity provider publishes a new signing key, exchanges of tokens signed with it might fail with a signature error for up to 1 minute while the cache refreshes.

To avoid this window, publish a new signing key in the JWKS at least 15 minutes before your identity provider starts signing tokens with it. Keep the replaced key in the JWKS until the tokens it signed have expired. Managed identity providers typically do this on their own. If you operate your own issuer, confirm that your rotation policy publishes new keys ahead of first use. Examples are a self-managed Kubernetes cluster, a SPIRE OIDC discovery provider, and an Okta custom authorization server with a configured rotation schedule.

<Warning>
  In `inline` mode there is no automatic key refresh. When your identity provider rotates its signing keys, you must update the issuer configuration with the new JWKS or all token exchanges fail signature verification.
</Warning>