---
title: Workload Identity Federation
url: https://platform.claude.com/docs/en/manage-claude/workload-identity-federation
description: Authenticate workloads to the Claude API with short-lived identity tokens from your own identity provider.
---

Workload Identity Federation (WIF) authenticates your workloads to the Claude API with short-lived OpenID Connect (OIDC) tokens. The tokens come from an [identity provider](https://platform.claude.com/docs/en/manage-claude/workload-identity-federation#identity-providers) (IdP) you already operate: AWS IAM, Google Cloud, or any standards-compliant OIDC issuer.

Your workload presents a signed JWT from your identity provider. Anthropic validates it against trust rules you configure in the Claude Console and returns a short-lived Anthropic access token bound to a service account in your organization. There are no static secrets to mint, store in CI, rotate, or leak.

## Concepts

You configure three resources in the Claude Console before any workload can federate. Together they express “tokens signed by issuer X, with claims that look like Y, may act as service account Z.”

### Service accounts

A **service account** (`svac_...`) is a named, non-human identity inside your Anthropic organization. It is the principal that a [service account key](https://platform.claude.com/docs/en/manage-claude/api-keys#key-types) or a federated token acts as. Service accounts live at the organization level. Unlike a human user, a service account has no email, no password, and no Console login. Every service account is a member of your organization’s default workspace. To let a service account act in any other workspace, add it as a member of that workspace. This applies to federated tokens and to service account keys scoped to the organization.

Each federated token is scoped to one workspace. If the federation rule is enabled for one workspace, the token is scoped to that workspace. If the rule is enabled for all workspaces or for more than one, the exchange request must set `workspace_id` to one of them. Otherwise, the exchange fails. It also fails if the service account isn’t a member of the token’s workspace. A federated token follows its workspace’s rate limits and usage attribution, the same as an API key.

A workspace API key *is* a credential, whereas a service account *has* credentials. Because each workload authenticates as a named service account, you can more easily audit which workloads acted as which service account.

### Federation issuers

A **federation issuer** (`fdis_...`) registers an OIDC identity provider with your organization. Registering an issuer tells Anthropic “JWTs signed by this provider may assert workload identity for my org.”

An issuer has two pieces of configuration:

* **Issuer URL:** The exact `iss` claim value that appears in the provider’s JWTs, for example `https://token.actions.githubusercontent.com` or `https://oidc.eks.us-west-2.amazonaws.com/id/EXAMPLE`.
* **JWKS source:** How Anthropic fetches the public keys to verify JWT signatures. Use `discovery` (the default) for any provider that serves `/.well-known/openid-configuration` at its issuer URL. Use `explicit_url` to point at a JWKS endpoint directly. Use `inline` to upload the key set for issuers that are not reachable from the public internet, for example a private Kubernetes cluster.

Issuer and JWKS URLs must be `https`, on port 443, and use a public DNS hostname that resolves to public IP addresses. Anthropic does not accept IP literals. These constraints apply only to URLs Anthropic fetches. In `explicit_url` and `inline` modes, Anthropic compares the `issuer_url` as a string, and the URL may reference an internal hostname.

You typically register one issuer for each environment: your production EKS cluster, your staging cluster, and GitHub Actions are three separate issuers.

### Federation rules

A **federation rule** (`fdrl_...`) binds an issuer to a service account: “when a JWT from issuer X has claims that look like Y, mint a token for service account Z with scope S.”

A rule defines match conditions, a target, and the authorization scope and token lifetime that apply when the rule matches:

* **Match:** The conditions an incoming JWT must satisfy. You can match on a `subject_prefix`, an exact `audience`, a map of exact claim values, a [Common Expression Language (CEL)](https://cel.dev/) `condition` expression for complex logic, or any combination. A `subject_prefix` is an exact match, such as `system:serviceaccount:prod:worker`, or a prefix match with a trailing `*`. Set at least one of `subject_prefix`, `claims`, or `condition`. All configured matchers must pass for Anthropic to accept the JWT.
* **Target:** The service account the matched JWT maps to.
* **Authorization:** The OAuth `scope` granted on the minted token. The default is `workspace:developer`, which grants the same access as a workspace API key. Some products lock the scope when you create a rule from their flow. For example, the [MCP tunnels](https://platform.claude.com/docs/en/agents-and-tools/mcp-tunnels/overview) create-tunnel modal creates rules scoped to `workspace:manage_tunnels`. See [OAuth scopes](https://platform.claude.com/docs/en/manage-claude/wif-reference#oauth-scopes). The rule also sets `token_lifetime_seconds` (60 to 86,400, default 3,600).

A single issuer can have many rules: one for each team, namespace, or permission level. Anthropic evaluates rules by ID. The client specifies which rule to use in the exchange request, and Anthropic verifies that the JWT satisfies that rule’s match criteria. There is no implicit rule search.

## How it works

1. **Your IdP issues a JWT to the workload.** On most platforms, the JWT is already available to the workload through a Kubernetes projected service-account token, the Google Cloud metadata server, the Azure Instance Metadata Service (IMDS), or the GitHub Actions OIDC endpoint. The JWT’s `iss` claim identifies the provider, and its `sub` and other claims identify the specific workload.
2. **The SDK exchanges the JWT for an Anthropic access token.** The SDK posts the JWT to `POST /v1/oauth/token` using the [RFC 7523](https://www.rfc-editor.org/rfc/rfc7523) `jwt-bearer` grant. Anthropic verifies the JWT against the issuer’s JWKS and the federation rule’s match conditions. It then returns a short-lived `sk-ant-oat01-...` token that acts on behalf of the rule’s target service account.
3. **The SDK sends the token on every request and refreshes it before it expires.** Your application code constructs the client with no API key and calls the API as usual. The SDK reruns the exchange before the token expires.

Short-lived tokens limit the harm from a leak, but federation is not a complete security solution on its own. Federated authentication is only as strong as the upstream identity provider that signs the JWT. Pair Workload Identity Federation with the controls your IdP already supports (workload identity binding, conditional access, audit logging) for defense in depth.

## Set up federation

These steps are for workloads that call the Claude API directly. To call Claude through a cloud platform’s own endpoint, use that platform’s credentials instead. For example, Claude Models on Google Cloud (Anthropic managed) uses [Google Cloud credentials](https://platform.claude.com/docs/en/build-with-claude/claude-models-on-google-cloud/anthropic-managed#authentication).

You need the admin role in your Anthropic organization. You also need an OIDC-capable identity provider with a reachable JWKS endpoint, or a JWKS document you can paste for air-gapped clusters. Your workload must be able to obtain an identity token from that provider.

The **Connect workload** wizard creates all three resources (the issuer, the service account, and the federation rule) in one guided flow, then verifies the connection end to end.

<Steps>
  <Step title="Open Connect workload">
    In the Claude Console, go to the [Workload identity](https://platform.claude.com/keys/workload-identity) page (`platform.claude.com/keys/workload-identity`) and select **Connect workload**.
  </Step>

  <Step title="Choose your provider">
    Select the tile for your identity provider: GitHub Actions, AWS, Google Cloud, Microsoft Entra ID, or Kubernetes. Each tile prefills the issuer URL pattern and the match fields that provider’s JWTs support. For any other standards-compliant provider (such as SPIFFE or Okta), select **Custom OIDC**.
  </Step>

  <Step title="Fill in the guided fields">
    The wizard walks you through the provider-specific fields: the issuer configuration, the match conditions for incoming JWTs, and names for the service account and federation rule it creates. The wizard prefills `oauth_scope=workspace:developer` and `token_lifetime_seconds=600`. Adjust these if your workload needs a different scope or lifetime. When a request omits `token_lifetime_seconds`, the API default is 3,600 seconds.
  </Step>

  <Step title="Verify the issuer">
    Optionally select **Verify issuer** to dry-run the issuer configuration before the wizard creates anything. Verification confirms Anthropic can fetch and parse the JWKS from the URLs you entered, which catches reachability and configuration mistakes early.
  </Step>

  <Step title="Test the connection">
    The wizard creates the issuer, service account, and federation rule, then listens for a successful token exchange for 15 minutes. Trigger an exchange from your workload within that window (see [Authenticate from your workload](https://platform.claude.com/docs/en/manage-claude/workload-identity-federation#authenticate-from-your-workload)) to confirm the setup works. If the window elapses, the resources persist. You can rerun the test from the federation rule’s detail page. Note the rule’s ID (`fdrl_...`) and the service account ID (`svac_...`) the wizard creates. Your workload passes both in every token-exchange request, along with your organization ID and, when the rule covers more than one workspace, your workspace ID.
  </Step>
</Steps>

To manage these resources programmatically, see [Manage WIF with the Admin API](https://platform.claude.com/docs/en/manage-claude/wif-admin-api). For complete parameter details and response schemas, see the [Service accounts API reference](https://platform.claude.com/docs/en/api/organization/service_accounts), [Federation issuers API reference](https://platform.claude.com/docs/en/api/organization/federation/issuers), and [Federation rules API reference](https://platform.claude.com/docs/en/api/organization/federation/rules).

## Authenticate from your workload

With federation configured, your workload exchanges its IdP-issued JWT for an Anthropic token at runtime. The SDK handles the exchange and refresh loop for you. For debugging, or for a language without SDK support, [Token exchange request](https://platform.claude.com/docs/en/manage-claude/wif-reference#token-exchange-request) lists the fields of the underlying HTTP request.

### Construct the SDK client

You can construct the client with explicit credentials or with no arguments. With no arguments, the SDK resolves credentials from environment variables or the active profile, as described under [Credential precedence](https://platform.claude.com/docs/en/manage-claude/workload-identity-federation#credential-precedence). The zero-argument form is the recommended pattern for production workloads. Ship the same container image everywhere and inject `ANTHROPIC_FEDERATION_RULE_ID`, `ANTHROPIC_ORGANIZATION_ID`, `ANTHROPIC_SERVICE_ACCOUNT_ID`, `ANTHROPIC_WORKSPACE_ID`, and `ANTHROPIC_IDENTITY_TOKEN_FILE` for each environment.

<CodeGroup>
  ```bash cURL
  # 1. Acquire your IdP's JWT (platform-specific; see the per-provider guides).
  JWT=$(cat /var/run/secrets/anthropic.com/token)

  # 2. Exchange it for a short-lived Anthropic access token.
  ACCESS_TOKEN=$(curl -sS https://api.anthropic.com/v1/oauth/token \
    -H "content-type: application/json" \
    -d @- <<JSON | jq -r .access_token
  {
    "grant_type": "urn:ietf:params:oauth:grant-type:jwt-bearer",
    "assertion": "$JWT",
    "federation_rule_id": "fdrl_...",
    "organization_id": "00000000-0000-0000-0000-000000000000",
    "service_account_id": "svac_...",
    "workspace_id": "wrkspc_..."
  }
  JSON
  )
  # The response's expires_in is the token's lifetime in seconds; re-exchange before it elapses.

  # 3. Call the API with the access token in the Authorization: Bearer header.
  curl -sS https://api.anthropic.com/v1/messages \
    -H "authorization: Bearer $ACCESS_TOKEN" \
    -H "anthropic-version: 2026-10-21" \
    -H "content-type: application/json" \
    -d '{
      "model": "claude-opus-5-6",
      "max_tokens": 1024,
      "messages": [{"role": "user", "content": "Hello, Claude"}]
    }'
  ```

  ```bash CLI
  # The CLI exchanges the identity token for an access token itself.
  # For a rule enabled for all workspaces or more than one, set ANTHROPIC_PROFILE
  # to a federation profile that sets workspace_id.
  export ANTHROPIC_IDENTITY_TOKEN_FILE=/var/run/secrets/anthropic.com/token
  export ANTHROPIC_FEDERATION_RULE_ID=fdrl_...
  export ANTHROPIC_ORGANIZATION_ID=00000000-0000-0000-0000-000000000000
  export ANTHROPIC_SERVICE_ACCOUNT_ID=svac_...

  ant messages create \
    --model claude-opus-5-6 \
    --max-tokens 1024 \
    --message '{role: user, content: "Hello, Claude"}'
  ```

  ```python Python
  from anthropic import Anthropic, WorkloadIdentityCredentials, IdentityTokenFile

  client = Anthropic(
      credentials=WorkloadIdentityCredentials(
          identity_token_provider=IdentityTokenFile(
              "/var/run/secrets/anthropic.com/token"
          ),
          federation_rule_id="fdrl_...",
          organization_id="00000000-0000-0000-0000-000000000000",
          service_account_id="svac_...",
          workspace_id="wrkspc_...",
      ),
  )

  message = client.messages.create(
      model="claude-opus-5-6",
      max_tokens=1024,
      messages=[{"role": "user", "content": "Hello, Claude"}],
  )
  print(next(block.text for block in message.content if block.type == "text"))
  ```

  ```typescript TypeScript
  import Anthropic from "@anthropic-ai/sdk";
  import { oidcFederationProvider } from "@anthropic-ai/sdk/lib/credentials/oidc-federation";
  import { identityTokenFromFile } from "@anthropic-ai/sdk/lib/credentials/identity-token";

  const client = new Anthropic({
    credentials: oidcFederationProvider({
      identityTokenProvider: identityTokenFromFile("/var/run/secrets/anthropic.com/token"),
      federationRuleId: "fdrl_...",
      organizationId: "00000000-0000-0000-0000-000000000000",
      serviceAccountId: "svac_...",
      workspaceId: "wrkspc_...",
      baseURL: "https://api.anthropic.com",
      fetch
    })
  });

  const message = await client.messages.create({
    model: "claude-opus-5-6",
    max_tokens: 1024,
    messages: [{ role: "user", content: "Hello, Claude" }]
  });
  for (const block of message.content) {
    if (block.type === "text") {
      console.log(block.text);
    }
  }
  ```

  ```csharp C#
  using Anthropic.Credentials;
  // ...

  var credentials = new WorkloadIdentityCredentials(new WorkloadIdentityOptions
  {
      FederationRuleId = "fdrl_...",
      OrganizationId = "00000000-0000-0000-0000-000000000000",
      ServiceAccountId = "svac_...",
      WorkspaceId = "wrkspc_...",
      IdentityTokenProvider = new FileIdentityTokenProvider("/var/run/secrets/anthropic.com/token"),
  });
  using var client = new AnthropicClient(new ClientOptions { Credentials = credentials });

  var message = await client.Messages.Create(new()
  {
      Model = Model.ClaudeOpus5_6,
      MaxTokens = 1024,
      Messages = [new UserMessageParam { Content = "Hello, Claude" }],
  });
  foreach (var block in message.Content)
  {
      if (block.Value is TextBlock textBlock)
      {
          Console.WriteLine(textBlock.Text);
      }
  }
  ```

  ```go Go
  client := anthropic.NewClient(
  	option.WithFederationTokenProvider(
  		option.IdentityTokenFile("/var/run/secrets/anthropic.com/token"),
  		option.FederationOptions{
  			FederationRuleID: "fdrl_...",
  			OrganizationID:   "00000000-0000-0000-0000-000000000000",
  			ServiceAccountID: "svac_...",
  			WorkspaceID:      "wrkspc_...",
  		},
  	),
  )

  message, err := client.Messages.New(context.TODO(), anthropic.MessageNewParams{
  	Model:     anthropic.ModelClaudeOpus5_6,
  	MaxTokens: 1024,
  	Messages: []anthropic.MessageParam{
  		anthropic.NewUserMessage(anthropic.NewTextBlock("Hello, Claude")),
  	},
  })
  if err != nil {
  	log.Fatal(err)
  }
  for _, block := range message.Content {
  	if textBlock, ok := block.AsAny().(anthropic.TextBlock); ok {
  		fmt.Println(textBlock.Text)
  		break
  	}
  }
  ```

  ```java Java
  import com.anthropic.client.AnthropicClient;
  import com.anthropic.client.okhttp.AnthropicOkHttpClient;
  import com.anthropic.config.AuthenticationConfig;
  import com.anthropic.config.AuthenticationType;
  import com.anthropic.config.IdentityTokenConfig;
  import com.anthropic.config.InMemoryProfileConfigProvider;
  import com.anthropic.config.ProfileConfig;
  import com.anthropic.models.messages.MessageCreateParams;
  import com.anthropic.models.messages.Model;

  void main() {
      AnthropicClient client = AnthropicOkHttpClient.builder()
          .fromEnv()
          .configurationProvider(InMemoryProfileConfigProvider.of(ProfileConfig.builder()
              .organizationId("00000000-0000-0000-0000-000000000000")
              .workspaceId("wrkspc_...")
              .authentication(AuthenticationConfig.builder()
                  .type(AuthenticationType.OIDC_FEDERATION)
                  .federationRuleId("fdrl_...")
                  .serviceAccountId("svac_...")
                  .identityToken(IdentityTokenConfig.builder()
                      .source("file")
                      .path("/var/run/secrets/anthropic.com/token")
                      .build())
                  .build())
              .build()))
          .build();

      var message = client.messages().create(MessageCreateParams.builder()
          .model(Model.CLAUDE_OPUS_5_6)
          .maxTokens(1024)
          .addUserMessage("Hello, Claude")
          .build());

      IO.println(message.content());
  }
  ```

  ```php PHP
  use Anthropic\Client;
  use Anthropic\Lib\Credentials\CredentialResult;
  use Anthropic\Lib\Credentials\IdentityTokenFile;
  use Anthropic\Lib\Credentials\TokenCache;
  use Anthropic\Lib\Credentials\WorkloadIdentityCredentials;

  $client = new Client(credentials: new CredentialResult(
      provider: new TokenCache(
          new WorkloadIdentityCredentials(
              identityProvider: new IdentityTokenFile('/var/run/secrets/anthropic.com/token'),
              federationRuleId: 'fdrl_...',
              organizationId: '00000000-0000-0000-0000-000000000000',
              serviceAccountId: 'svac_...',
              workspaceId: 'wrkspc_...',
          ),
      ),
  ));

  $message = $client->messages->create(
      model: 'claude-opus-5-6',
      maxTokens: 1024,
      messages: [['role' => 'user', 'content' => 'Hello, Claude']],
  );

  $textBlock = array_find($message->content, static fn ($block): bool => $block->type === 'text');
  echo $textBlock->text . PHP_EOL;
  ```

  ```ruby Ruby
  client = Anthropic::Client.new(
    credentials: Anthropic::Credentials::WorkloadIdentity.new(
      identity_token_provider: Anthropic::Credentials::IdentityTokenFile.new(
        "/var/run/secrets/anthropic.com/token"
      ),
      federation_rule_id: "fdrl_...",
      organization_id: "00000000-0000-0000-0000-000000000000",
      service_account_id: "svac_...",
      workspace_id: "wrkspc_..."
    )
  )

  message = client.messages.create(
    model: "claude-opus-5-6",
    max_tokens: 1024,
    messages: [{role: "user", content: "Hello, Claude"}]
  )

  puts message.content.find { it.type == :text }.text
  ```

  ```rust Rust
  use anthropic::{
      ClientBuilder,
      credentials::{IdentityToken, WorkloadIdentity},
      types::messages::{MessageCreateParams, MessageParam, Model},
  };

  #[tokio::main]
  async fn main() -> anthropic::Result<()> {
      let workload = WorkloadIdentity::builder()
          .identity_token(IdentityToken::file("/var/run/secrets/anthropic.com/token"))
          .federation_rule_id("fdrl_...")
          .organization_id("00000000-0000-0000-0000-000000000000")
          .service_account_id("svac_...")
          .workspace_id("wrkspc_...")
          .build();
      let client = ClientBuilder::from_env().credentials(workload).build()?;

      let question = MessageParam::user("Hello, Claude");
      let params = MessageCreateParams::builder()
          .model(Model::ClaudeOpus5_6)
          .max_tokens(1024)
          .messages([question])
          .build();
      let message = client.messages().create(params).await?;
      println!("{}", message.text());
      Ok(())
  }
  ```
</CodeGroup>

The token-exchange response follows [RFC 6749 §5.1](https://www.rfc-editor.org/rfc/rfc6749#section-5.1). See [Token exchange response](https://platform.claude.com/docs/en/manage-claude/wif-reference#token-exchange-response) for the field reference.

## Credential precedence

The SDK resolves credentials in a five-tier order: constructor arguments, then `ANTHROPIC_API_KEY` / `ANTHROPIC_AUTH_TOKEN`, then an explicit `ANTHROPIC_PROFILE`, then the federation environment variables, then the implicit active profile. The first source that yields a credential wins.

<Warning>
  `ANTHROPIC_API_KEY` sits above the federation tiers, so a leftover key in the environment silently overrides federation. When migrating a workload from API keys to Workload Identity Federation, confirm `ANTHROPIC_API_KEY` is unset everywhere that workload runs (container environment, CI secrets, shell profiles). The CLI’s [`ant auth status`](https://platform.claude.com/docs/en/cli-sdks-libraries/cli/authentication#check-authentication-status) command reports which source won.
</Warning>

For the full precedence table, the meaning of each tier, and the profile file schema, see [Credential precedence in the WIF reference](https://platform.claude.com/docs/en/manage-claude/wif-reference#credential-precedence).

## Migrate from API keys

To switch an existing workload from a static API key to federation without downtime:

1. **Configure federation in parallel.** Complete the steps in [Set up federation](https://platform.claude.com/docs/en/manage-claude/workload-identity-federation#set-up-federation) and confirm the federation rule matches your workload’s token. Leave the existing `ANTHROPIC_API_KEY` in place for now.
2. **Check which credential wins.** Run `ant auth status` from inside the workload (or inspect SDK debug logs). Because `ANTHROPIC_API_KEY` sits above the federation tiers in the precedence chain, the API key still wins at this stage.
3. **Unset `ANTHROPIC_API_KEY` everywhere it is injected.** Remove it from CI secrets, container environment, and shell profiles (see the preceding warning). Rerun `ant auth status` and confirm the federation source now wins.
4. **Delete the API key.** Once the workload is running on the federated token, delete the key on the [API keys](https://platform.claude.com/keys/api-keys) page (`platform.claude.com/keys/api-keys`) in the Claude Console.

## Token lifetime and refresh

The minted Anthropic token’s lifetime is the lesser of (a) the rule’s `token_lifetime_seconds` (default 3,600 seconds) and (b) twice the remaining lifetime of the IdP JWT you presented. The result is never less than 60 seconds. The second bound prevents an Anthropic token from outliving the upstream identity it was derived from by more than a small margin.

The SDK caches the token and refreshes it on a two-tier schedule:

* **Advisory refresh** at expiry minus 120 seconds. The SDK attempts a new exchange. If the token endpoint is unreachable, the SDK continues serving the cached token, which is still valid for roughly 90 more seconds.
* **Mandatory refresh** at expiry minus 30 seconds. A failed exchange at this point results in an error. The cached token is too close to expiry to be safe.

Because the SDK rereads `ANTHROPIC_IDENTITY_TOKEN_FILE` on every exchange, it automatically picks up rotated projected tokens (Kubernetes service-account tokens, for example, rotate well before their `exp`).

By default, identity tokens that carry a `jti` claim are single-use. Each exchange must present a JWT that has not been exchanged before. Presenting the same JWT again fails with the reason `jti_reused` on the [authentication history page](https://platform.claude.com/keys/workload-identity?tab=history) in the Claude Console. If your workload fetches its own tokens from your identity provider, mint a fresh JWT for each exchange instead of reusing a cached one. Retry loops are the usual cause of reuse. The SDK rereads `ANTHROPIC_IDENTITY_TOKEN_FILE` on every exchange, so the file must hold a new token before each refresh. A refresh that rereads an unrotated token fails the same way, as does a restarted process that presents a token it already exchanged. Rotating the token well within the minted token’s lifetime keeps the file ahead of the refresh schedule. If your token source cannot rotate that often, you can disable `check_jti` for that issuer as a last resort. This removes replay protection for every rule on the issuer. See [JWT verification](https://platform.claude.com/docs/en/manage-claude/wif-reference#jwt-verification) for details.

## Identity providers

Each guide covers where the JWT comes from on that platform, what its claims look like, and the issuer and rule configuration to register.

<CardGroup cols={3}>
  <Card title="AWS" icon="cloud" href="https://platform.claude.com/docs/en/manage-claude/wif-providers/aws">
    STS web identity tokens, or EKS projected service-account tokens.
  </Card>

  <Card title="GitHub Actions" icon="github-logo" href="https://platform.claude.com/docs/en/manage-claude/wif-providers/github-actions">
    CI workflows using the Actions OIDC token.
  </Card>

  <Card title="Google Cloud" icon="cloud" href="https://platform.claude.com/docs/en/manage-claude/wif-providers/gcp">
    Google-signed identity tokens from the metadata server.
  </Card>

  <Card title="Idira Secure Workload Access" icon="lock" href="https://platform.claude.com/docs/en/manage-claude/wif-providers/idira-swa">
    Workloads with SPIFFE JWT-SVIDs from Idira Secure Workload Access.
  </Card>

  <Card title="Kubernetes" icon="cube" href="https://platform.claude.com/docs/en/manage-claude/wif-providers/kubernetes">
    Self-managed and on-premise clusters using projected service-account tokens.
  </Card>

  <Card title="Microsoft Entra ID" icon="cloud" href="https://platform.claude.com/docs/en/manage-claude/wif-providers/azure">
    Managed Identity (IMDS) and Entra Workload ID on AKS.
  </Card>

  <Card title="Okta" icon="lock" href="https://platform.claude.com/docs/en/manage-claude/wif-providers/okta">
    Okta service applications using client-credentials flow.
  </Card>

  <Card title="SPIFFE" icon="fingerprint" href="https://platform.claude.com/docs/en/manage-claude/wif-providers/spiffe">
    Workloads with SPIFFE JWT-SVIDs from SPIRE or another conformant issuer.
  </Card>
</CardGroup>

## See also

* [Manage WIF with the Admin API](https://platform.claude.com/docs/en/manage-claude/wif-admin-api): create issuers, service accounts, and rules from infrastructure as code
* [WIF reference](https://platform.claude.com/docs/en/manage-claude/wif-reference): environment variables, profile file schema, validation rules, and error codes
* [Authentication](https://platform.claude.com/docs/en/manage-claude/authentication): all the SDK’s authentication options
* [Admin API reference](https://platform.claude.com/docs/en/api/beta/organization): generated request and response schemas for every Admin API endpoint
