---
title: Developer API keys
url: https://platform.claude.com/docs/en/manage-claude/api-keys
description: Compare the types of Developer API key, use a key, select a workspace, and manage expiration.
---

A Developer API key is a secret that you create in the Claude Console and send with each request. Keys suit tools that need one and servers where no [identity provider](https://platform.claude.com/docs/en/manage-claude/authentication#workload-identity-federation) is available.

**Is this the key you need?** A Developer API key calls Claude, and an [Admin API key](https://platform.claude.com/docs/en/manage-claude/admin-api-keys) manages an organization. To compare them, see the [two kinds of API key](https://platform.claude.com/docs/en/manage-claude/authentication#api-keys).

**You might not need a key.** To choose a method that doesn’t use one, see [Choose your path](https://platform.claude.com/docs/en/manage-claude/authentication#choose-your-path) on the Authentication page.

## Key types

When you create a key, the **Linked account** setting determines its type. Choose yourself for a personal key or a service account for a service account key. **Not linked** makes a legacy workspace key.

If a tool that only you run asks for a key, use a personal key. If a shared or unattended workload has to use a key, give it a service account key, which doesn’t stop working when one person leaves.

The type determines who the key acts as, where it works, and when it stops working:

* **Personal key:** It acts as you, with your roles. It works in one workspace or in the workspaces where your role allows API use (see [Workspace roles and permissions](https://platform.claude.com/docs/en/manage-claude/workspaces#workspace-roles-and-permissions) on the Workspaces page). It stops working when you leave the organization or are removed from it.
* **Service account key:** It acts as a [service account](https://platform.claude.com/docs/en/manage-claude/workload-identity-federation#service-accounts). It works in one workspace or in the workspaces where the service account’s role allows API use. It stops working when the service account is archived.
* **Workspace key (legacy):** It acts as no one. It works in the workspace it was created in. It stops working when that workspace is archived.

Personal keys and service account keys are tied to an identity, so they don’t outlive the people or service accounts that own them.

Workspace keys are legacy, so use a personal or service account key for new integrations. To move off a workspace key, see [Replace a workspace key](https://platform.claude.com/docs/en/manage-claude/api-keys#replacing-workspace-api-keys).

### Scope

A personal or service account key is scoped to one workspace or to the organization:

* **Scoped to one workspace:** The key works only in that workspace. It also stops working when its owner loses access to the workspace or when the workspace is archived.
* **Scoped to the organization:** The key works in several workspaces, so each Claude API request names one (see [Select a workspace](https://platform.claude.com/docs/en/manage-claude/api-keys#select-a-workspace)).

## Key expiration

You choose a key’s expiration when you create it on the [API keys](https://platform.claude.com/keys/api-keys) page (`platform.claude.com/keys/api-keys`) in the Claude Console, and you can’t change the expiration afterward. The choices are:

* A preset: 3 hours, 1 day, 7 days, or 30 days
* A custom date and time
* **Never**, for keys you keep in a secrets manager and rotate yourself

If your organization has a maximum expiration policy, the Console limits presets and custom dates to that maximum and doesn’t offer **Never**.

If the key lasts at least 3 days, Anthropic emails the key’s creator before it expires.

After a key expires, requests made with it return a 401 `authentication_error`. An expired key can only be deleted, not turned back on, so create a new key to restore access.

The API keys table in the Console shows each key’s expiration. The [Admin API](https://platform.claude.com/docs/en/manage-claude/admin-api) reports each key’s `expires_at` on [List API Keys](https://platform.claude.com/docs/en/api/organization/api_keys/list) and [Retrieve API Key](https://platform.claude.com/docs/en/api/organization/api_keys/retrieve), so you can rotate keys before they expire.

## Who can create which key

| Key | Who can create it |
| ----- | ----- |
| Personal key, scoped to one workspace | Workspace Developer, Workspace Limited Developer, or Workspace Admin in that workspace. Organization developers who are members of that workspace can too. Organization admins have the Workspace Admin role in every workspace. |
| Personal key, scoped to the organization | Organization developers and admins |
| Service account key | Organization admins |
| Workspace key (legacy) | Workspace Developer, Workspace Limited Developer, or Workspace Admin in that workspace. Organization admins have the Workspace Admin role in every workspace. |

The default workspace has no member list, so organization developers and admins can create personal and workspace keys there.

For what each role allows, see [Organization roles and permissions](https://platform.claude.com/docs/en/manage-claude/admin-api#organization-roles-and-permissions) on the Admin API page and [Workspace roles and permissions](https://platform.claude.com/docs/en/manage-claude/workspaces#workspace-roles-and-permissions) on the Workspaces page.

An organization admin can turn off key creation on the [Security](https://platform.claude.com/settings/security) page in the Claude Console. **Allow creating new API keys** controls the whole organization. **Allow creating new API keys in default workspace** controls only keys scoped to the default workspace.

If you can’t create the key you need, what to do depends on why:

* **You have the organization user role:** Use a workspace where you’re a Workspace Developer, Workspace Limited Developer, or Workspace Admin. On the [API keys](https://platform.claude.com/keys/api-keys) page, click **Create key**. If the dialog first offers other ways to connect, click **Somewhere else**. Then, set **Scope** to that workspace.
* **Create key is missing or disabled, or the Console says you don’t have permission:** Ask an organization admin. They can change your role, change the key creation settings, or create a service account key for your workload.

## Create and use a key

To create a key step by step, see [Get your Claude API key](https://platform.claude.com/docs/en/get-api-key).

The SDK and the CLI read a key from the `ANTHROPIC_API_KEY` environment variable. A direct HTTP request sends the key in the `Authorization` header after `Bearer`. It can send it in the legacy `x-api-key` header instead. Send only one. With `Authorization`, a request looks like this:

```http
POST /v1/messages
Authorization: Bearer YOUR_API_KEY
anthropic-version: 2026-10-21
content-type: application/json
```

Keep keys out of source control, client-side code, and prompts. To set `ANTHROPIC_API_KEY` in your shell, including on Windows, see [API key](https://platform.claude.com/docs/en/cli-sdks-libraries/cli/authentication#api-key) on the CLI authentication options page.

The following samples show how each tool takes the key:

<CodeGroup>
  ```bash cURL
  curl https://api.anthropic.com/v1/messages \
    -H "x-api-key: $ANTHROPIC_API_KEY" \
    -H "anthropic-version: 2026-10-21" \
    -H "content-type: application/json" \
    -d '{
      "model": "claude-opus-5-6",
      "max_tokens": 1024,
      "messages": [{"role": "user", "content": "Hello, Claude"}]
    }'
  ```

  ```bash CLI
  export ANTHROPIC_API_KEY=sk-ant-...
  ```

  ```python Python
  client = Anthropic()  # reads ANTHROPIC_API_KEY
  # Or pass a key that you load from a secrets manager:
  # client = Anthropic(api_key=key_from_your_secrets_manager)
  ```

  ```typescript TypeScript
  const client = new Anthropic(); // reads ANTHROPIC_API_KEY
  // Or pass a key that you load from a secrets manager:
  // const client = new Anthropic({ apiKey: keyFromYourSecretsManager });
  ```

  ```csharp C#
  AnthropicClient client = new(); // reads ANTHROPIC_API_KEY
  // Or pass a key that you load from a secrets manager:
  // AnthropicClient client = new() { ApiKey = keyFromYourSecretsManager };
  ```

  ```go Go
  client := anthropic.NewClient() // reads ANTHROPIC_API_KEY
  // Or pass a key that you load from a secrets manager
  // (import github.com/anthropics/anthropic-sdk-go/v2/option):
  // client := anthropic.NewClient(option.WithAPIKey(keyFromYourSecretsManager))
  ```

  ```java Java
  AnthropicClient client = AnthropicOkHttpClient.fromEnv(); // reads ANTHROPIC_API_KEY
  // Or pass a key that you load from a secrets manager:
  // AnthropicClient client = AnthropicOkHttpClient.builder()
  //     .apiKey(keyFromYourSecretsManager)
  //     .build();
  ```

  ```php PHP
  $client = new Client(); // reads ANTHROPIC_API_KEY
  // Or pass a key that you load from a secrets manager:
  // $client = new Client(apiKey: $keyFromYourSecretsManager);
  ```

  ```ruby Ruby
  client = Anthropic::Client.new # reads ANTHROPIC_API_KEY
  # Or pass a key that you load from a secrets manager:
  # client = Anthropic::Client.new(api_key: key_from_your_secrets_manager)
  ```

  ```rust Rust
  let client = Client::from_env()?; // reads ANTHROPIC_API_KEY

  // Or pass a key that you load from a secrets manager:
  // let client = Client::new(key_from_your_secrets_manager)?;
  ```
</CodeGroup>

### Run the docs’ samples with a key

First, set `ANTHROPIC_API_KEY` to your key. If the key is scoped to the organization, every Claude API sample must also name a workspace (see [Select a workspace](https://platform.claude.com/docs/en/manage-claude/api-keys#select-a-workspace)). Anything else you change depends on the sample:

* **SDK and CLI samples, and cURL samples that send `x-api-key`:** Nothing else. They read `ANTHROPIC_API_KEY`.
* **cURL samples that use CLI sign-in:** These send `Authorization: Bearer $(ant auth print-credentials --access-token)`. Change it to `Authorization: Bearer $ANTHROPIC_API_KEY`.

## Select a workspace

Whether a request names a workspace depends on the key’s scope:

* **Scoped to one workspace:** Requests can leave out the `anthropic-workspace-id` header. If you send the header, it must name the key’s own workspace.
* **Scoped to the organization:** Each Claude API request must name a workspace in the `anthropic-workspace-id` header. Leave the header out of Admin API requests, which refuse it.

To find a workspace’s ID, use either of these:

* The **ID** column on the [Workspaces](https://platform.claude.com/settings/workspaces) page in the Claude Console. The page lists the default workspace too.
* [List Workspaces](https://platform.claude.com/docs/en/api/organization/workspaces/list) in the Admin API. It includes the default workspace only when you pass `include_default=true`.

The following samples set the header on one request. With the SDK, you can also set it once for every request from a client:

<CodeGroup>
  ```bash cURL
  # Required on every Claude API request for a key scoped to the organization.
  # Omit the anthropic-workspace-id header for a key scoped to one workspace.
  curl https://api.anthropic.com/v1/messages \
    -H "x-api-key: $ANTHROPIC_API_KEY" \
    -H "anthropic-version: 2026-10-21" \
    -H "anthropic-workspace-id: wrkspc_01AbCdEfGhJkLmNpQrStUvWx" \
    -H "content-type: application/json" \
    -d '{
      "model": "claude-opus-5-6",
      "max_tokens": 1024,
      "messages": [{"role": "user", "content": "Hello, Claude"}]
    }'
  ```

  ```bash CLI
  # Required on every Claude API request for a key scoped to the organization.
  # Omit --workspace-id for a key scoped to one workspace.
  ant messages create \
    --workspace-id wrkspc_01AbCdEfGhJkLmNpQrStUvWx \
    --model claude-opus-5-6 \
    --max-tokens 1024 \
    --message '{role: user, content: "Hello, Claude"}'
  ```

  ```python Python
  client = Anthropic()  # reads ANTHROPIC_API_KEY

  # Required on every Claude API request for a key scoped to the organization.
  # Omit extra_headers for a key scoped to one workspace.
  message = client.messages.create(
      model="claude-opus-5-6",
      max_tokens=1024,
      messages=[{"role": "user", "content": "Hello, Claude"}],
      extra_headers={"anthropic-workspace-id": "wrkspc_01AbCdEfGhJkLmNpQrStUvWx"},
  )
  print(message.content)

  # Or set it once for every request from this client:
  workspace_client = Anthropic(
      default_headers={"anthropic-workspace-id": "wrkspc_01AbCdEfGhJkLmNpQrStUvWx"},
  )
  ```

  ```typescript TypeScript
  const client = new Anthropic(); // reads ANTHROPIC_API_KEY

  // Required on every Claude API request for a key scoped to the organization.
  // Omit the second argument for a key scoped to one workspace.
  const message = await client.messages.create(
    {
      model: "claude-opus-5-6",
      max_tokens: 1024,
      messages: [{ role: "user", content: "Hello, Claude" }]
    },
    { headers: { "anthropic-workspace-id": "wrkspc_01AbCdEfGhJkLmNpQrStUvWx" } }
  );
  console.log(message.content);

  // Or set it once for every request from this client:
  const workspaceClient = new Anthropic({
    defaultHeaders: { "anthropic-workspace-id": "wrkspc_01AbCdEfGhJkLmNpQrStUvWx" }
  });
  ```

  ```csharp C#
  AnthropicClient client = new(); // reads ANTHROPIC_API_KEY

  MessageCreateParams parameters = new()
  {
      Model = Model.ClaudeOpus5_6,
      MaxTokens = 1024,
      Messages = [new UserMessageParam { Content = "Hello, Claude" }],
  };

  // Required on every Claude API request for a key scoped to the organization.
  // Call client.Messages.Create(parameters) directly for a key scoped to one workspace.
  var message = await client
      .WithOptions(options =>
          options with
          {
              ExtraHeaders = new Dictionary<string, string>
              {
                  ["anthropic-workspace-id"] = "wrkspc_01AbCdEfGhJkLmNpQrStUvWx",
              },
          }
      )
      .Messages.Create(parameters);
  Console.WriteLine(message);

  // Or set it once for every request from this client:
  AnthropicClient workspaceClient = new(new ClientOptions
  {
      ExtraHeaders = new Dictionary<string, string>
      {
          ["anthropic-workspace-id"] = "wrkspc_01AbCdEfGhJkLmNpQrStUvWx",
      },
  });
  ```

  ```go Go
  client := anthropic.NewClient() // reads ANTHROPIC_API_KEY

  // Required on every Claude API request for a key scoped to the organization.
  // Omit the option for a key scoped to one workspace.
  message, err := client.Messages.New(context.TODO(), anthropic.MessageNewParams{
  	Model:     anthropic.ModelClaudeOpus5_6,
  	MaxTokens: 1024,
  	Messages: []anthropic.MessageParam{
  		anthropic.NewUserMessage(anthropic.NewTextBlock("Hello, Claude")),
  	},
  }, option.WithHeader("anthropic-workspace-id", "wrkspc_01AbCdEfGhJkLmNpQrStUvWx"))
  if err != nil {
  	log.Fatal(err)
  }
  fmt.Println(message.Content)

  // Or set it once for every request from this client:
  workspaceClient := anthropic.NewClient(
  	option.WithHeader("anthropic-workspace-id", "wrkspc_01AbCdEfGhJkLmNpQrStUvWx"),
  )
  ```

  ```java Java
  AnthropicClient client = AnthropicOkHttpClient.fromEnv(); // reads ANTHROPIC_API_KEY

  // Required on every Claude API request for a key scoped to the organization.
  // Omit putAdditionalHeader for a key scoped to one workspace.
  Message message = client.messages().create(MessageCreateParams.builder()
      .model(Model.CLAUDE_OPUS_5_6)
      .maxTokens(1024)
      .addUserMessage("Hello, Claude")
      .putAdditionalHeader("anthropic-workspace-id", "wrkspc_01AbCdEfGhJkLmNpQrStUvWx")
      .build());

  IO.println(message.content());

  // Or set it once for every request from this client:
  AnthropicClient workspaceClient = AnthropicOkHttpClient.builder()
      .fromEnv()
      .putHeader("anthropic-workspace-id", "wrkspc_01AbCdEfGhJkLmNpQrStUvWx")
      .build();
  ```

  ```php PHP
  use Psr\Http\Message\RequestInterface;
  use Psr\Http\Message\ResponseInterface;

  $client = new Client(); // reads ANTHROPIC_API_KEY

  // Required on every Claude API request for a key scoped to the organization.
  // Omit workspaceID for a key scoped to one workspace.
  $message = $client->messages->create(
      model: Model::CLAUDE_OPUS_5_6,
      maxTokens: 1024,
      messages: [['role' => 'user', 'content' => 'Hello, Claude']],
      workspaceID: 'wrkspc_01AbCdEfGhJkLmNpQrStUvWx',
  );

  echo json_encode($message->content), PHP_EOL;

  // Or set it once for every request from this client:
  $workspaceMiddleware = function (RequestInterface $request, callable $next): ResponseInterface {
      if (!$request->hasHeader('anthropic-workspace-id')) {
          $request = $request->withHeader('anthropic-workspace-id', 'wrkspc_01AbCdEfGhJkLmNpQrStUvWx');
      }

      return $next($request);
  };

  $workspaceClient = new Client(requestOptions: ['middleware' => [$workspaceMiddleware]]);
  ```

  ```ruby Ruby
  client = Anthropic::Client.new # reads ANTHROPIC_API_KEY

  # Required on every Claude API request for a key scoped to the organization.
  # Omit workspace_id for a key scoped to one workspace.
  message = client.messages.create(
    model: Anthropic::Model::CLAUDE_OPUS_5_6,
    max_tokens: 1024,
    messages: [{ role: "user", content: "Hello, Claude" }],
    workspace_id: "wrkspc_01AbCdEfGhJkLmNpQrStUvWx"
  )

  puts message.content

  # Or set it once for every request from this client:
  workspace_middleware = lambda do |request, call_next|
    headers = { "anthropic-workspace-id" => "wrkspc_01AbCdEfGhJkLmNpQrStUvWx", **request.headers }
    call_next.call(request.with(headers:))
  end

  workspace_client = Anthropic::Client.new(middleware: [workspace_middleware])
  ```

  ```rust Rust
  let client = Client::from_env()?; // reads ANTHROPIC_API_KEY

  let question = MessageParam::user("Hello, Claude");
  let params = MessageCreateParams::builder()
      .model(Model::ClaudeOpus5_6)
      .max_tokens(1024)
      .messages([question])
      .build();

  // Required on every Claude API request for a key scoped to the organization.
  // Omit the header for a key scoped to one workspace.
  let message = client
      .messages()
      .create(params)
      .header("anthropic-workspace-id", "wrkspc_01AbCdEfGhJkLmNpQrStUvWx")
      .await?;
  println!("{:#?}", message.content);

  // Or set it once for every request from this client:
  let workspace_client = ClientBuilder::from_env()
      .default_header("anthropic-workspace-id", "wrkspc_01AbCdEfGhJkLmNpQrStUvWx")
      .build()?;
  ```
</CodeGroup>

If a request made with a key scoped to the organization leaves out the header, the API returns a 400 `invalid_request_error`:

```json JSON
{
  "type": "error",
  "error": {
    "type": "invalid_request_error",
    "message": "This API key is not scoped to a workspace, so this request must include the anthropic-workspace-id header with the ID of the workspace to use. Add the header, or use an API key that is scoped to a workspace."
  },
  "request_id": "req_011CSHoEeqs5C35K2UUqR7Fy"
}
```

The header itself can also cause an error:

* **A value that isn’t a valid workspace ID:** The API returns a 400 `invalid_request_error` with the message `anthropic-workspace-id header must be a valid workspace ID.`
* **A workspace outside the key’s reach:** The API returns a 404 `not_found_error` with the message ``Workspace `<uuid>` not found.``, which names the workspace by its UUID, not its `wrkspc_` ID. For example, the workspace doesn’t exist, or the key works only in another workspace. With a key scoped to the organization, the error can also mean that the key’s owner can’t access that workspace.
* **A workspace where the key’s owner has a role that doesn’t allow the request:** The API returns a 403 `permission_error` with a message such as `The account linked to this API key does not have permission for this endpoint.` For example, the Workspace User and Workspace Billing roles can’t send Messages requests.

## Keep a key safe

Store API keys in a secrets manager, rotate them on a schedule, and disable or delete any key you think has leaked. The [API keys](https://platform.claude.com/keys/api-keys) page in the Claude Console has two ways to stop a key:

* **Disable** can be undone: **Re-enable** turns the key back on. You can’t re-enable a key while **Allow creating new API keys** is turned off (see [Who can create which key](https://platform.claude.com/docs/en/manage-claude/api-keys#who-can-create-which-key)).
* **Delete** is permanent.

The Admin API reports a disabled key’s `status` as `"inactive"`, and a re-enabled key’s as `"active"`. A deleted key still appears in [List API Keys](https://platform.claude.com/docs/en/api/organization/api_keys/list) with `status: "archived"`.

To limit how long a key stays usable if it leaks, set a [key expiration](https://platform.claude.com/docs/en/manage-claude/api-keys#key-expiration) when you create it. To limit where a leaked key works, turn on [IP allowlisting](https://platform.claude.com/docs/en/manage-claude/ip-allowlist), which is in beta.

## Replace a workspace key

A workspace key keeps working after the people who set it up have left. Replacing it provides better security and observability.

What to replace a workspace key with depends on where the code runs:

* **A workload with an identity provider:** Use Workload Identity Federation, which needs no long-lived key. See [Migrate from API keys](https://platform.claude.com/docs/en/manage-claude/workload-identity-federation#migrate-from-api-keys) on the Workload Identity Federation page.
* **Code that you run on your own computer:** Use CLI sign-in. See the Authentication page’s [Sign in with the CLI](https://platform.claude.com/docs/en/manage-claude/authentication#sign-in-with-the-cli) section.
* **Other code:** Use a personal or service account key.

If you need a new service account, an organization admin creates it on the [Service accounts](https://platform.claude.com/keys/service-accounts) page in the Claude Console. The admin also adds it to the workspace.

To replace a workspace key with a personal or service account key:

1. **Decide the key type.** This page’s [Key types](https://platform.claude.com/docs/en/manage-claude/api-keys#key-types) section says which to use.
2. **Create the new key.** Scope it to the old key’s workspace unless the integration needs more than one workspace. For a service account key, ask an organization admin to create it.
3. **Deploy the new key.** Replace the old key wherever the integration reads it, usually the `ANTHROPIC_API_KEY` environment variable or a secrets manager entry. For a key scoped to the organization, also send the `anthropic-workspace-id` header (see [Select a workspace](https://platform.claude.com/docs/en/manage-claude/api-keys#select-a-workspace)).
4. **Retire the old key.** Disable the workspace key on the [API keys](https://platform.claude.com/keys/api-keys) page in the Claude Console. Confirm that requests still succeed, then delete it.

## Manage keys with the Admin API

Organization admins who automate key management can use the endpoints in the [Admin API reference](https://platform.claude.com/docs/en/api/organization), such as [List API Keys](https://platform.claude.com/docs/en/api/organization/api_keys/list) and [Retrieve API Key](https://platform.claude.com/docs/en/api/organization/api_keys/retrieve). For the credentials these endpoints accept, see [Admin API authentication](https://platform.claude.com/docs/en/manage-claude/admin-api#authentication). To get a Console Admin API key, see [Create a key for a Claude Console organization](https://platform.claude.com/docs/en/manage-claude/admin-api-keys#create-a-key-for-a-claude-console-organization).

These endpoints return a partly hidden hint of a key’s secret, never the secret itself. To get a key, create one on the [API keys](https://platform.claude.com/keys/api-keys) page in the Claude Console.

## Special cases

### If you use Claude Platform on AWS

Claude Platform on AWS uses its own keys, which you create in the AWS Console. To send one, see [API key authentication](https://platform.claude.com/docs/en/build-with-claude/claude-platform-on-aws#api-key-authentication) on the Claude Platform on AWS page.