---
title: Admin API keys and tokens
url: https://platform.claude.com/docs/en/manage-claude/admin-api-keys
description: "Get the credential a program uses to manage your Claude Console or Claude Enterprise organization: an Admin API key or a token with the org:admin scope."
---

**Is this the key you need?** Admin API keys and tokens manage an organization. To call Claude instead, for example to send a message, see [Authentication](https://platform.claude.com/docs/en/manage-claude/authentication).

A program that holds an Admin API key or token can manage your organization. Depending on the credential, it can manage members, invites, and workspaces through the [Admin API](https://platform.claude.com/docs/en/manage-claude/admin-api), read activity records through the [Compliance API](https://platform.claude.com/docs/en/manage-claude/compliance-api), or report usage and cost through the [Usage and Cost Analytics API](https://platform.claude.com/docs/en/manage-claude/usage-cost-analytics-api). This page helps you choose the credential and get it.

Which credential you use depends on where you manage your organization: in the Claude Console (`platform.claude.com`) or in Claude Enterprise (`claude.ai`).

| Organization | Use | What it reaches |
| ----- | ----- | ----- |
| A Claude Console organization | A Console Admin API key or a token with the `org:admin` scope | The whole organization |
| A Claude Enterprise organization | An Enterprise Admin API key | What its scopes allow |

On Claude Models on Google Cloud (Anthropic managed) or Claude Platform on AWS, use that platform’s credentials instead of an Admin API key. For the Admin API endpoints you can call on those platforms, see [Cloud platforms](https://platform.claude.com/docs/en/manage-claude/admin-api#cloud-platforms) on the Admin API page. For the Activity Feed on those platforms, see [Set up the Compliance API](https://platform.claude.com/docs/en/manage-claude/compliance-api-access#set-up-the-compliance-api).

There are two kinds of API key, each named for its main job:

| Key | What it works with |
| ----- | ----- |
| **Developer API key** | The APIs that call Claude, such as Messages, Files, and Managed Agents |
| **Admin API key** | The APIs that manage and report on an organization, such as the [Admin API](https://platform.claude.com/docs/en/manage-claude/admin-api) and the [Compliance API](https://platform.claude.com/docs/en/manage-claude/compliance-api) |

An Admin API key can’t call Claude. The Claude Console calls a Developer API key an “API key” and lists these keys on its **API keys** page.

## Claude Console organizations

An individual Console account can’t create an Admin API key. To use the Admin API, set up an organization, as the Admin API page’s [Admin API availability](https://platform.claude.com/docs/en/manage-claude/admin-api#availability) section describes. In an organization, use one of two credentials to manage the whole organization:

* **A Console Admin API key** fits either an automated job with no [identity provider](https://platform.claude.com/docs/en/manage-claude/authentication#workload-identity-federation) or a tool that takes only a key. The key is a stored secret that belongs to the organization, not to a person. See [Create a key for a Claude Console organization](https://platform.claude.com/docs/en/manage-claude/admin-api-keys#create-a-key-for-a-claude-console-organization).
* **A token with the `org:admin` scope** fits either a person at a terminal or an automated job whose platform has an identity provider. The token is short-lived and acts as a person or a service account. With only this scope, it can’t call Claude. See [Get an access token with the `org:admin` scope](https://platform.claude.com/docs/en/manage-claude/admin-api-keys#get-a-token-with-the-org-admin-scope).

The two differ in a few places:

* Only a Console Admin API key, not a token, reads the Compliance API’s Activity Feed. See [Query the Activity Feed](https://platform.claude.com/docs/en/manage-claude/compliance-activity-feed).
* Only a token with the `org:admin` scope manages service accounts and federation.
* By default, only a token can perform [sensitive actions](https://platform.claude.com/docs/en/manage-claude/sensitive-actions), such as inviting members.

## Create a key for a Claude Console organization

Before you start:

* You need the admin role in a Claude Console organization. See the Admin API page’s [Organization roles and permissions](https://platform.claude.com/docs/en/manage-claude/admin-api#organization-roles-and-permissions) section.
* If the key needs to read the Activity Feed, enable the Compliance API before you create the key, as [Set up the Compliance API](https://platform.claude.com/docs/en/manage-claude/compliance-api-access#set-up-the-compliance-api) describes. A key created before then can’t read the feed, so replace it with a new one.

<Steps>
  <Step title="Open Admin keys settings">
    Sign in to the Claude Console and go to the [Admin keys](https://platform.claude.com/keys/admin-keys) page (`platform.claude.com/keys/admin-keys`).
  </Step>

  <Step title="Create the key">
    <Warning>
      A key that you create while the [Safety Cases API](https://platform.claude.com/docs/en/manage-claude/enterprise-frontier-safeguards/safety-cases-api#get-access) is available to your organization can also read and respond to that organization’s Safety Cases. You can’t leave this access out, so limit who can create and hold a key.
    </Warning>

    Click **Create admin key**, name the key, select a [key expiration](https://platform.claude.com/docs/en/manage-claude/api-keys#key-expiration), and click **Add**.
  </Step>

  <Step title="Copy and store the secret">
    Copy the displayed secret, which starts with `sk-ant-admin01-`, and store it in your secrets manager. The full secret is shown only once.
  </Step>
</Steps>

### What a Console Admin API key works with

A Console Admin API key manages the Claude Console organization it was created in. The key has no scopes to choose, so a program that holds it can call these APIs:

| API | Use it to |
| ----- | ----- |
| [Admin API](https://platform.claude.com/docs/en/manage-claude/admin-api) | Manage members, invites, workspaces, and [Developer API keys](https://platform.claude.com/docs/en/manage-claude/api-keys) |
| [Usage and Cost Analytics API](https://platform.claude.com/docs/en/manage-claude/usage-cost-analytics-api) | Report token usage and cost |
| [Usage and Cost API](https://platform.claude.com/docs/en/manage-claude/usage-cost-api) (legacy) | Report usage and cost |
| [Rate Limits API](https://platform.claude.com/docs/en/manage-claude/rate-limits-api) | Read your organization’s rate limits and set workspace limits |
| [Claude Code Analytics API](https://platform.claude.com/docs/en/manage-claude/claude-code-analytics-api) | Report on Claude Code productivity |
| [Compliance API Activity Feed](https://platform.claude.com/docs/en/manage-claude/compliance-activity-feed) | Read organization-wide activity events |
| [Safety Cases API](https://platform.claude.com/docs/en/manage-claude/enterprise-frontier-safeguards/safety-cases-api#get-access) | Read and respond to Safety Cases if you create the key while that API is available |

A Console Admin API key can also read the IP allowlist through endpoints that are in beta. See [Manage the IP allowlist with the Admin API](https://platform.claude.com/docs/en/manage-claude/ip-allowlist-api).

## Get an access token with the `org:admin` scope

How you get the token depends on who makes the calls:

* **A person at a terminal:** Sign in with the `ant` CLI and the `org:admin` scope, as the following commands show.
* **An automated job whose platform has an identity provider:** Use [Workload Identity Federation](https://platform.claude.com/docs/en/manage-claude/workload-identity-federation). An admin creates a federation rule that grants the `org:admin` scope. See the Manage WIF with the Admin API page’s [Bootstrap a workload to manage WIF](https://platform.claude.com/docs/en/manage-claude/wif-admin-api#bootstrap-a-workload-to-manage-wif) section.

A person needs the admin role to sign in with the `org:admin` scope. For the role a service account needs, see [Permission boundaries](https://platform.claude.com/docs/en/manage-claude/wif-reference#permission-boundaries) on the WIF reference page.

You need the latest version of the `ant` CLI. To check yours, compare the output of `ant --version` with the newest release on the CLI’s [GitHub releases page](https://github.com/anthropics/anthropic-cli/releases). To install the latest version, use one of these methods:

<Tabs noDeepLinks>
  <Tab title="curl (macOS, Linux, WSL)">
    ```bash
    curl -fsSL https://platform.claude.com/install/ant.sh | sh
    ```
  </Tab>

  <Tab title="Homebrew (macOS)">
    ```bash
    brew install anthropics/tap/ant
    ```
  </Tab>

  <Tab title="go install">
    You can also install the CLI from source with `go install`, which requires Go 1.26.11 or later.

    ```bash
    go install github.com/anthropics/anthropic-cli/v2/cmd/ant@latest
    ```

    `go install` places the binary in `$(go env GOPATH)/bin`. Add that directory to your `PATH` if it isn’t already there:

    ```bash
    export PATH="$PATH:$(go env GOPATH)/bin"
    ```
  </Tab>
</Tabs>

On Windows, you can install the CLI inside [Windows Subsystem for Linux (WSL)](https://learn.microsoft.com/windows/wsl/install) with the curl command. If you sign in with the CLI inside WSL, also run your code there so that it finds your sign-in.

Unlike a usual sign-in, which works in one workspace, an admin sign-in can make changes across your organization.

The following commands change environment variables, so run them in a shell that you keep for administration. They list your profiles, unset `ANTHROPIC_API_KEY`, sign in under a separate profile with the `org:admin` scope, and export the token. The `--admin` flag in the `ant auth login` command adds the `org:admin` scope to the scopes that a sign-in already requests.

The sign-in also makes the `admin` profile the CLI’s active profile. Your other shells use it too. Until you switch back, clients in those shells that use the active profile, such as the `ant` CLI, can run as an admin.

```bash CLI
# List your profiles. An asterisk marks the active one.
# Note it, so that you can switch back later:
ant profile list

# Unset the API key variable.
# While that variable is set, the SDK and the CLI use the key and not the token:
unset ANTHROPIC_API_KEY

ant auth login --profile admin --admin
export ANTHROPIC_AUTH_TOKEN=$(ant auth print-credentials \
  --profile admin --access-token)
```

In this shell, the SDK and the `ant` CLI send the exported token on every call, whichever profile is active.

If the sign-in fails with `This organization doesn't allow signing in without an API key`, rerun the commands with `--scope "org:admin"` in place of `--admin`. The resulting token can manage your organization but can’t call Claude.

For organization webhooks, sign in another way, as the [Sign in for organization webhooks](https://platform.claude.com/docs/en/manage-claude/admin-api-keys#sign-in-for-organization-webhooks) section describes.

### Renew the access token and clean up

The token in `ANTHROPIC_AUTH_TOKEN` is short-lived, and nothing renews it there. When requests start to return 401, follow these steps:

1. Rerun the `export` command, which gets a new token if the old one has expired.
2. If requests still return 401, sign in again with the same `ant auth login` command that you used, and rerun the `export` command.

When you finish your admin work, undo what the sign-in commands changed. What to run for the active profile depends on whether you have a profile other than the one you signed in under:

* **You have another profile:** Switch back to the profile that was active before you signed in. If it was `default`, run `ant profile activate default`.
* **You have no other profile:** `ant auth logout --all` revokes the tokens on the server and removes every profile and credential. Run it so that the profile you signed in under doesn’t stay the active one.

If you switched back, the profile you signed in under keeps its credential on disk. If you won’t need that credential for your next admin session, run `ant auth logout --profile` with the profile’s name, such as `admin`. That revokes its tokens on the server and deletes the credential.

The `unset` and `export` commands changed environment variables only in the shell where you ran them. To undo them, do one of these:

* Close that shell.
* To keep using the shell, unset `ANTHROPIC_AUTH_TOKEN`, and set `ANTHROPIC_API_KEY` again if you use it.

### Sign in for organization webhooks

The [organization webhooks](https://platform.claude.com/docs/en/manage-claude/organization-webhooks) endpoints accept an `org:admin` token. The token must be scoped to the default workspace or to no workspace. See that page’s [Before you start](https://platform.claude.com/docs/en/manage-claude/organization-webhooks#before-you-begin) section. To get a token that isn’t scoped to a workspace, run the sign-in commands earlier on this page with two changes:

* In the `ant auth login` command, pass `--scope "org:admin"` in place of `--admin`.
* Use another profile name, such as `webhooks`, in both the `ant auth login` and `ant auth print-credentials` commands.

With only the `org:admin` scope, that profile can’t call Claude or run your usual commands.

## Claude Enterprise organizations

In a Claude Enterprise organization, the Admin API and the Compliance API take an Enterprise Admin API key. So does every other API listed on the [Enterprise Admin API key scopes](https://platform.claude.com/docs/en/manage-claude/enterprise-admin-api-key-scopes) page.

## Create a key for a Claude Enterprise organization

A key that holds only Compliance API scopes is also called a Compliance Access Key. A key that holds only `read:analytics` is also called an Analytics API key.

Before you start:

* You need the primary owner or organization owner role in a Claude Enterprise organization. See the User management page’s [Organization roles](https://platform.claude.com/docs/en/manage-claude/user-management#organization-roles) section.
* A primary owner can select any scope. An organization owner can select only Compliance API scopes and only on a key for their own organization. See [Who can select which scopes](https://platform.claude.com/docs/en/manage-claude/enterprise-admin-api-key-scopes#who-can-select-which-scopes) on the Enterprise Admin API key scopes page.
* If the key needs Compliance API scopes, first enable the Compliance API, as [Set up the Compliance API](https://platform.claude.com/docs/en/manage-claude/compliance-api-access#set-up-the-compliance-api) describes.
* If the key needs `read:analytics`, first get access to the Claude Enterprise Analytics API. See [Get access to the Claude Enterprise Analytics API](https://platform.claude.com/docs/en/manage-claude/analytics-api#get-access-to-the-claude-enterprise-analytics-api).

### Key access

A key that you create in claude.ai is for your organization only. For a key that works across all organizations under your parent organization, see [Keys under Centralized Management](https://platform.claude.com/docs/en/manage-claude/admin-api-keys#keys-under-centralized-management).

### Create the key in claude.ai

<Steps>
  <Step title="Choose the scopes">
    List every scope your program needs. For what a scope allows, see [Enterprise Admin API key scopes](https://platform.claude.com/docs/en/manage-claude/enterprise-admin-api-key-scopes). You can’t add a scope to the key later.
  </Step>

  <Step title="Open API settings">
    Sign in to claude.ai and open the [API settings](https://claude.ai/admin-settings/api-access) page (**API** under **Organization settings**). Find the **Keys** section.
  </Step>

  <Step title="Name the key and select its scopes">
    Click **Create key**, name the key, and select its scopes.
  </Step>

  <Step title="Create the key">
    Click **Create**. If the key has the `delete:compliance_user_data` scope, also click **Confirm and create key**.
  </Step>

  <Step title="Copy and store the secret">
    Copy the displayed secret, which starts with `sk-ant-api01-`, and store it in your secrets manager. The full secret is shown only once.
  </Step>
</Steps>

## Keys under Centralized Management

To create a key that works across all organizations under your parent organization, your parent organization must be enrolled in [Centralized Management](https://support.claude.com/en/articles/18232924-get-started-with-centralized-management) and include a Claude Enterprise organization. Otherwise, create a key in each organization. Existing keys from claude.ai or the Claude Console that work across all organizations keep that access.

Create and delete these keys on the [API keys page of admin.claude.com](https://admin.claude.com/api-keys), under **Identity and access**. The role you need depends on the key’s scopes:

* **Compliance API scopes:** parent organization owner
* **Group scopes only:** parent organization owner or admin

If the key replaces one with the `read:org_audit` scope, select `read:compliance_activities`, `read:compliance_user_data`, `read:compliance_org_data`, and `read:rbac_groups` instead. To read members, invites, or custom roles, also create a `read:members` key in each organization.

## Create a key for a parent organization

A `read:analytics` key at the parent organization level is only available with Centralized Management. The parent organization also needs at least one organization on the Claude Enterprise plan.

A parent organization owner or admin creates the key under **Identity and access** on the [API keys](https://admin.claude.com/api-keys) page of admin.claude.com. Click **Create key**, name the key, and select the `read:analytics` scope to [report usage and cost across the parent organization](https://platform.claude.com/docs/en/manage-claude/usage-cost-analytics-api#report-across-a-parent-organization).

## Use the key or access token

Send a key or a token in the `Authorization` header as `Bearer <credential>`. A key also works in the `x-api-key` header. Each API’s page has complete request examples.

If a key lacks a scope that an endpoint needs, the call fails with `403 Forbidden`. The error message names the scopes the endpoint accepts.

## Replace an Admin API key

An Enterprise Admin API key doesn’t expire. To replace a key of either kind, follow these steps:

1. **Create a new key.** Follow this page’s steps for your kind of organization. To replace a key that reads other organizations too, see [Keys under Centralized Management](https://platform.claude.com/docs/en/manage-claude/admin-api-keys#keys-under-centralized-management).

2. **Switch your program to the new key.** Check that its calls succeed.

3. **Delete the old key.** Where you delete it depends on its kind:

   * **Console Admin API key:** Delete it on the [Admin keys](https://platform.claude.com/keys/admin-keys) page in the Claude Console.
   * **Enterprise Admin API key:** Delete it on the [API settings](https://claude.ai/admin-settings/api-access) page in claude.ai (**API** under **Organization settings**).