---
title: Enterprise Admin API key scopes
url: https://platform.claude.com/docs/en/manage-claude/enterprise-admin-api-key-scopes
description: See what Enterprise Admin API key scopes allow, who can select them, and which organizations a key reaches.
---

This page lists scopes that an [Enterprise Admin API key](https://platform.claude.com/docs/en/manage-claude/admin-api-keys#create-a-key-for-a-claude-enterprise-organization) can hold, what each one allows, and who can select it.

## Who can select which scopes

* **[Primary owner](https://platform.claude.com/docs/en/manage-claude/user-management#organization-roles):** They can select any scope.
* **Organization owner:** They can select only Compliance API scopes and only on a key for their own organization. For anything else, they need to ask the primary owner.

## Scopes by API

### Admin API user management

* `read:members`: List and look up members and invites; read roles and their permissions.
* `write:members`: Change member roles, remove members, [sign members out everywhere](https://platform.claude.com/docs/en/manage-claude/user-management#sign-a-member-out-everywhere) (in beta), and create and withdraw invites.
* `read:rbac_groups`: Read groups and their members.
* `write:rbac_groups`: Create, rename, and delete groups; add and remove group members.

For the endpoints these scopes cover, see [User management](https://platform.claude.com/docs/en/manage-claude/user-management).

### Admin API project tags

* `read:project_tags`: Read your organization’s tags, each tag’s list of values, and the tags set on each project.
* `write:project_tags`: Add values to a tag’s list; set or remove the tags on each project.

Both scopes act on projects across your organization, private projects included.

The Admin API for project tags is in beta. The Claude Help Center’s [Track spend by cost code with project tags](https://support.claude.com/en/articles/18251257-track-spend-by-cost-code-with-project-tags) article says which organizations can use project tags.

For the endpoints these scopes cover, see [Classify Claude Enterprise usage and cost with project tags](https://platform.claude.com/docs/en/manage-claude/project-tags).

### Admin API IP allowlist

* `read:ip_allowlist`: Read your organization’s IP allowlist.
* `write:ip_allowlist`: Read and replace your organization’s IP allowlist.

The [IP allowlist endpoints](https://platform.claude.com/docs/en/manage-claude/ip-allowlist-api) are in beta.

### Admin API Claude Academy enrollments

With the `read:academy` scope, a key can [read Claude Academy enrollments](https://platform.claude.com/docs/en/manage-claude/academy-enrollments), including members’ email addresses.

### Plugins API

* `read:plugins`: Read plugins and their settings, and download plugin files.
* `write:plugins`: Upload plugins and versions, choose which version members are served, delete plugins (members’ personal plugins included), and change installation settings.

For more on what each scope allows and which organizations it reads, see [Plugins API scopes](https://platform.claude.com/docs/en/manage-claude/plugins-api#scopes).

### Connectors API

* `read:connectors`: Read your organization’s connectors, what each custom role allows on them, members’ connector requests, and blocks.
* `write:connector_requests`: Approve and deny connector requests; set and remove blocks.

The Connectors API is in beta. For what its read endpoints return, see [Read connectors and connector requests](https://platform.claude.com/docs/en/manage-claude/compliance-org-data#read-connectors-and-connector-requests).

### Claude Tag API

Claude Tag is Claude working as a teammate in Slack. A [Claude Tag Bundle](https://platform.claude.com/docs/en/manage-claude/claude-tag-api/bundles) is a named set of access, such as connectors and repositories, that Claude can use in a Slack channel or workspace.

* `read:claude_tag`: Read Claude Tag’s Slack settings and Bundles.
* `write:claude_tag`: Set up and remove channels; change settings; change Bundles’ instructions, repositories, plugins, credentials, and domains; and attach and detach Bundles.

For the endpoints these scopes cover, see [Claude Tag API](https://platform.claude.com/docs/en/manage-claude/claude-tag-api).

### Claude Code Managed Settings API

* `read:claude_code_managed_settings`: Read these settings:

  * Whether Claude Code managed settings apply organization-wide or by group, and the group order
  * Each group’s settings
  * The default settings for everyone else

* `write:claude_code_managed_settings`: Make these changes:

  * Change whether Claude Code managed settings apply organization-wide or by group, and change the group order
  * Create, replace, and delete each group’s settings
  * Set, replace, and clear the default settings

The [Claude Code Managed Settings API](https://platform.claude.com/docs/en/api/beta/organization/claude_code/managed_settings) is in beta. These scopes act only on the organization you create the key in.

### Spend Limits API

* `read:spend_limits`: Read the spend limit that applies to each member; read members’ increase requests.
* `write:spend_limits`: Set or clear per-user spend limits; approve or deny increase requests.

For the endpoints these scopes cover, see [Spend Limits API](https://platform.claude.com/docs/en/manage-claude/spend-limits-api).

### Analytics APIs

* `read:analytics`: Read reports through these APIs:

  * Engagement, adoption, cost, and usage reports through the [Claude Enterprise Analytics API](https://platform.claude.com/docs/en/manage-claude/analytics-api)
  * Token usage and cost reports through the [Usage and Cost Analytics API](https://platform.claude.com/docs/en/manage-claude/usage-cost-analytics-api)

### Compliance API

* `read:compliance_activities`: Read the [Activity Feed](https://platform.claude.com/docs/en/manage-claude/compliance-activity-feed).

* `read:compliance_user_data`: Read these records:

  * [Chats, files, projects, and artifacts](https://platform.claude.com/docs/en/manage-claude/compliance-content-data)
  * [Session transcripts](https://platform.claude.com/docs/en/manage-claude/compliance-sessions)
  * [Organization users](https://platform.claude.com/docs/en/manage-claude/compliance-org-data#list-organization-users)
  * [User preferences](https://platform.claude.com/docs/en/manage-claude/compliance-org-data#list-user-preferences) (in beta)
  * [Group members](https://platform.claude.com/docs/en/manage-claude/compliance-org-data#list-groups-and-members)

* `delete:compliance_user_data`: Delete chats, files, projects, project documents, and code artifacts, such as Claude Docs documents. Deleting a chat deletes its other artifacts, but not its code artifacts. See [Content that remains after a delete](https://platform.claude.com/docs/en/manage-claude/compliance-content-data#content-that-remains-after-a-delete) on the Retrieve and delete chats, files, and projects page.

* `read:compliance_org_data`: Read these records and call these endpoints:

  * [Organization metadata](https://platform.claude.com/docs/en/manage-claude/compliance-org-data): names, types, roles, and groups
  * Effective settings
  * [Security posture](https://platform.claude.com/docs/en/manage-claude/compliance-security-posture/results-reference)
  * Every Plugins API `GET` endpoint
  * Every [Connectors API](https://platform.claude.com/docs/en/manage-claude/compliance-org-data#read-connectors-and-connector-requests) `GET` endpoint (in beta)

For the endpoints these scopes cover, see [Compliance API](https://platform.claude.com/docs/en/manage-claude/compliance-api). These scopes work only while the Compliance API is on.

### Across several APIs

* `read:org_audit`: Call these endpoints:

  * Every read endpoint of Admin API user management
  * Every read endpoint of the Compliance API
  * Every Plugins API `GET` endpoint
  * Every [Connectors API](https://platform.claude.com/docs/en/manage-claude/compliance-org-data#read-connectors-and-connector-requests) `GET` endpoint (in beta)
  * The [IP allowlist](https://platform.claude.com/docs/en/manage-claude/ip-allowlist-api) read endpoint (in beta)

Where the Compliance API is enabled, this scope reads members’ chats, files, projects, artifacts, and session transcripts.

`read:org_audit` is read-only and meant for security audits. It doesn’t cover the other APIs on this page, such as the Spend Limits API or the analytics APIs.

## Scopes that work together or have limits

* **Scopes from several APIs:** One key can hold scopes from several APIs, such as `read:analytics` and `read:spend_limits`.
* **Write and delete scopes:** The write and delete scopes on this page don’t cover read endpoints, except `write:ip_allowlist`. To call those too, also select the read scope, such as `read:plugins` with `write:plugins`.
* **The `managed` role:** To assign the [`managed` role](https://platform.claude.com/docs/en/manage-claude/user-management#organization-roles) on a role change or an invite, select both `write:members` and `write:rbac_groups`. The same pair assigns groups on an invite.
* **Security posture attestations:** With `read:org_audit` or with both `read:compliance_user_data` and `read:compliance_org_data`, a key also reads who made a [Security posture attestation](https://platform.claude.com/docs/en/manage-claude/compliance-security-posture/results-reference#who-attested-and-comments) where the endpoint returns it for the organization.

## Which organizations a key reaches

Most scopes act only on the organization you create the key in. A Claude Enterprise organization normally belongs to a [parent organization](https://platform.claude.com/docs/en/manage-claude/administering-claude#which-organization-you-have), which can hold several linked organizations. Keys with Compliance API, group, or audit scopes can reach further:

* **Compliance API scopes:** On a new key, these reach all linked organizations only if you create it at admin.claude.com. See [Keys under Centralized Management](https://platform.claude.com/docs/en/manage-claude/admin-api-keys#keys-under-centralized-management).
* **Group scopes (`read:rbac_groups` and `write:rbac_groups`):** These scopes act on groups. Groups belong to the parent organization, and its linked organizations share them. For which keys can hold these scopes, see [Groups and roles](https://platform.claude.com/docs/en/manage-claude/user-management#groups-and-roles) on the User management page.
* **Audit scope (`read:org_audit`):** Only the primary owner can create a key with this scope. A new key reaches only the organization you create it in. A key that reaches all linked organizations can read the Compliance API of every linked organization and the Plugins API of any that has access to it. See [Reading another organization under the same parent](https://platform.claude.com/docs/en/manage-claude/plugins-api#reading-another-organization-under-the-same-parent) on the Plugins API page.