---
title: Sensitive actions in the Admin API
url: https://platform.claude.com/docs/en/manage-claude/sensitive-actions
description: Look up which Admin API requests need an access token by default, which credentials can manage admins, and what to do about the errors.
---

In a Claude Console organization, some [Admin API](https://platform.claude.com/docs/en/manage-claude/admin-api) requests are sensitive actions: they can change who has access, weaken your organization’s protections, or move its data. Send them with an [access token that has the `org:admin` scope](https://platform.claude.com/docs/en/manage-claude/admin-api-keys#get-a-token-with-the-org-admin-scope). It’s short-lived, which limits the harm if it leaks.

## Requests that are sensitive actions

To keep the lists short, each path starts after `https://api.anthropic.com/v1/organizations`. For example, `POST /invites` stands for `POST https://api.anthropic.com/v1/organizations/invites`. The one exception is the user profile request, whose path is shown in full because it isn’t under `/v1/organizations`.

### People and access

These requests change who has access:

* **Invite someone:** `POST /invites`
* **Change a member’s role:** `POST /users/{user_id}`
* **Remove a member:** `DELETE /users/{user_id}`
* **Add a workspace member:** `POST /workspaces/{workspace_id}/members`
* **Change a workspace member’s role:** `POST /workspaces/{workspace_id}/members/{user_id}`
* **Remove a workspace member:** `DELETE /workspaces/{workspace_id}/members/{user_id}`
* **Enable an API key:** `POST /api_keys/{api_key_id}/enable`, or `POST /api_keys/{api_key_id}` with `"status": "active"`

### Storage and encryption

These requests change where your data is stored or how it’s protected:

* **Create or change an [external key](https://platform.claude.com/docs/en/manage-claude/cmek-admin-api):** `POST /external_keys` or `POST /external_keys/{external_key_id}`
* **Set a workspace’s external key:** `POST /workspaces` or `POST /workspaces/{workspace_id}`, with `external_key_id`
* **Create, change, or activate [External Storage](https://platform.claude.com/docs/en/manage-claude/enterprise-frontier-safeguards/external-storage):** `POST /external_storage`, `POST /external_storage/{external_storage_id}`, or `POST /external_storage/{external_storage_id}/activate`
* **Set a workspace’s External Storage or [human review](https://platform.claude.com/docs/en/manage-claude/enterprise-frontier-safeguards/human-review-and-access-transparency):** `POST /workspaces` or `POST /workspaces/{workspace_id}`, with `inference_data_privacy`
* **Archive a workspace that has External Storage attached:** `POST /workspaces/{workspace_id}/archive`
* **Set the encryption keys or buckets for [Claude Models on Google Cloud (Google managed)](https://platform.claude.com/docs/en/manage-claude/enterprise-frontier-safeguards/setup-google-cloud-agent-platform):** `POST /providers/google/projects/{project_number}/data_controls`
* **Set them for one user profile:** `POST /v1/user_profiles/{user_profile_id}/providers/google/data_controls`. The token needs the `user:developer` or `workspace:developer` scope instead of `org:admin`.

### Security and monitoring

These requests affect how your organization is protected or monitored:

* **Replace the [IP allowlist](https://platform.claude.com/docs/en/manage-claude/ip-allowlist-api):** `POST /ip_allowlist`
* **Turn the [Compliance API](https://platform.claude.com/docs/en/manage-claude/compliance-api) on or off:** `POST /compliance_settings`
* **Add, change, or delete an [OpenTelemetry destination](https://platform.claude.com/docs/en/manage-claude/opentelemetry/api#admin-api-and-cli):** `POST /telemetry_destinations`, `POST /telemetry_destinations/{destination_id}`, or `DELETE /telemetry_destinations/{destination_id}`
* **Add or remove a workspace on an OpenTelemetry destination:** `POST /telemetry_destinations/{destination_id}/workspaces/{workspace_id}` or `DELETE /telemetry_destinations/{destination_id}/workspaces/{workspace_id}`
* **Test an OpenTelemetry destination:** `POST /telemetry_destinations/{destination_id}/test`

## Credentials for managing admins

Only some credentials can invite an admin, give a member the admin role, or change or remove an admin.

| Credential | Can it manage admins? |
| ----- | ----- |
| Access token that you get by signing in with the `ant` CLI | Yes, if you’re an admin. If [IP allowlisting](https://platform.claude.com/docs/en/manage-claude/ip-allowlist) is on, use the token from an address on the list. |
| Access token from a [federation rule](https://platform.claude.com/docs/en/manage-claude/workload-identity-federation) with the `org:admin` scope | No |
| API key | Only if an admin turns on the [exception for API keys](https://platform.claude.com/docs/en/manage-claude/sensitive-actions#allow-api-keys). For a personal key or service account key, the linked account must also be an admin. |

If one of these credentials gets a 400 error, see [Errors for sensitive actions](https://platform.claude.com/docs/en/manage-claude/sensitive-actions#errors).

<Warning>
  Some scripts copy members and their roles to your organization from another system, such as an identity provider or an HR system. If the script’s credential can manage admins, check how the script treats them. It can remove your admins or take away their admin role.
</Warning>

## Errors for sensitive actions

The code is in the response’s `error.details.error_code`.

* **403 with `api_key_sensitive_actions_disabled`:** You sent an API key. Send an access token instead and unset `ANTHROPIC_API_KEY`. When both are set, the SDK and the `ant` CLI send the key.
* **400 with `cannot_remove_last_rbac_role`:** The request would leave your organization without an admin. Make someone else an admin first.
* **400 with no code, on a request about an admin:** Check that your credential and the address that you send it from meet the conditions in [Credentials for managing admins](https://platform.claude.com/docs/en/manage-claude/sensitive-actions#manage-admins). If they do, your organization might not support managing admins through the API. Try the Claude Console instead.

## Exception for API keys

By default, no type of API key can perform sensitive actions. An admin can make an exception if a tool can’t send an access token or if an automated job has to manage admins.

<Warning>
  With the exception, someone who finds a leaked key can perform these actions too. For example, they could use a Console Admin API key to invite themselves as an admin, and deleting the key wouldn’t remove them.
</Warning>

To make the exception, turn on **Allow API keys to perform sensitive actions** on the [Security](https://platform.claude.com/settings/security) page in the Claude Console. In some organizations, Anthropic turned it on to keep existing scripts working, so check whether it’s on in yours. Turn it off once nothing needs it.

The Compliance API’s [Activity Feed](https://platform.claude.com/docs/en/manage-claude/compliance-activity-feed) records a change to this setting as an `api_key_sensitive_actions_enabled` update in `claude_organization_settings_updated`.

Even with the setting on, a Console Admin API key can’t do any of these, because it doesn’t belong to a user or service account:

* Set a workspace’s External Storage or human review
* Add, change, or delete an OpenTelemetry destination, or change which workspaces it covers
* Send the `data_controls` requests

For these, use an access token. If the tool takes only an API key, use a personal key or service account key that’s scoped to the organization. See [Key types](https://platform.claude.com/docs/en/manage-claude/api-keys#key-types).
