---
title: Admin API
url: https://platform.claude.com/docs/en/manage-claude/admin-api
description: Manage organization members, workspaces, invites, and API keys programmatically with the Admin API, using an Admin API key, an `org:admin` access token, or a personal or service account key.
---

The [Admin API](https://platform.claude.com/docs/en/api/organization) lets you manage your organization’s members, workspaces, invites, and API keys programmatically instead of by hand in the [Claude Console](https://platform.claude.com/).

The Admin API is for Claude Console and Claude Enterprise organizations. Most of this page applies only to Claude Console organizations. See [Admin API availability](https://platform.claude.com/docs/en/manage-claude/admin-api#availability).

## How the Admin API works

Authenticate with a credential from [Admin API authentication](https://platform.claude.com/docs/en/manage-claude/admin-api#authentication), then manage the following resources:

* Organization members and their roles
* Organization invites
* Workspaces and their members
* API keys
* Service accounts, federation issuers, and federation rules (`org:admin` access token only)

Common uses include automating onboarding and offboarding, managing workspace access, and auditing API keys.

## Organization roles and permissions

Claude Console organizations have five organization-level roles. For details, see [API Console roles and permissions](https://support.claude.com/en/articles/10186004-api-console-roles-and-permissions).

| Role | Permissions |
| ----- | ----- |
| `user` | Can use playground |
| `claude_code_user` | Can use playground and [Claude Code](https://code.claude.com/docs/en/overview) |
| `developer` | Can use playground and manage API keys |
| `billing` | Can use playground and manage billing details |
| `admin` | Can do all of the preceding, plus manage users |

Claude Enterprise organizations have a different set of roles, including owners and a primary owner. See [Organization roles](https://platform.claude.com/docs/en/manage-claude/user-management#organization-roles).

## Authentication

The Admin API accepts any of these three credentials:

* A **Console Admin API key** (starting with `sk-ant-admin...`) sent in the `x-api-key` header or the `authorization: Bearer` header. Only organization members with the admin role can provision one. See [Admin API keys and tokens](https://platform.claude.com/docs/en/manage-claude/admin-api-keys).
* An **access token** with the `org:admin` scope, sent in the `authorization: Bearer` header. A user needs the admin role to obtain one. See [Access token](https://platform.claude.com/docs/en/manage-claude/admin-api#oauth-bearer-token). For the role a service account needs, see [Permission boundaries](https://platform.claude.com/docs/en/manage-claude/wif-reference#permission-boundaries) on the Workload Identity Federation (WIF) reference page.
* A **personal key** or **service account key** scoped to the organization, sent in the `x-api-key` header or the `authorization: Bearer` header. The key has the permissions of its linked account. See [Key types](https://platform.claude.com/docs/en/manage-claude/api-keys#key-types) on the Developer API keys page.

The service-account, federation-issuer, and federation-rule endpoints accept only an `org:admin` access token. By default, so do [sensitive actions](https://platform.claude.com/docs/en/manage-claude/sensitive-actions) in a Claude Console organization, such as inviting a member. The following examples call the [organization info endpoint](https://platform.claude.com/docs/en/manage-claude/admin-api#accessing-organization-info) with an access token and with an Admin API key.

The SDK exposes the endpoints on this page under `client.organization` (csharp, go: `client.Organization`; java, rust: `client.organization()`; php: `$client->organization`), and the `ant` CLI under `ant organization`. The examples on this page use the default client, which reads an Admin API key from `ANTHROPIC_API_KEY` or an access token from `ANTHROPIC_AUTH_TOKEN`. The comments in each list example say whether it fetches more pages or reads only the first. For each endpoint’s parameters and responses, see the [Admin API reference](https://platform.claude.com/docs/en/api/organization).

### Access token

You need the latest version of the `ant` CLI. To install it, see [Installation](https://platform.claude.com/docs/en/cli-sdks-libraries/cli/quickstart#installation) in the CLI quickstart.

Unlike a usual sign-in, which works in one workspace, an admin sign-in can make changes across your organization.

The following commands change environment variables, so run them in a shell that you keep for administration. They list your profiles, unset `ANTHROPIC_API_KEY`, sign in under a separate profile with the `org:admin` scope, and export the token. The `--admin` flag in the `ant auth login` command adds the `org:admin` scope to the scopes that a sign-in already requests.

The sign-in also makes the `admin` profile the CLI’s active profile. Your other shells use it too. Until you switch back, clients in those shells that use the active profile, such as the `ant` CLI, can run as an admin.

```bash CLI
# List your profiles. An asterisk marks the active one.
# Note it, so that you can switch back later:
ant profile list

# Unset the API key variable.
# While that variable is set, the SDK and the CLI use the key and not the token:
unset ANTHROPIC_API_KEY

ant auth login --profile admin --admin
export ANTHROPIC_AUTH_TOKEN=$(ant auth print-credentials \
  --profile admin --access-token)
```

In this shell, the SDK and the `ant` CLI send the exported token on every call, whichever profile is active.

If the sign-in fails with `This organization doesn't allow signing in without an API key`, rerun the commands with `--scope "org:admin"` in place of `--admin`. The resulting token can manage your organization but can’t call Claude.

For organization webhooks, sign in another way, as the [Sign in for organization webhooks](https://platform.claude.com/docs/en/manage-claude/admin-api-keys#sign-in-for-organization-webhooks) section describes.

Call the Admin API with the exported token:

<CodeGroup>
  ```bash cURL
  curl --fail-with-body -sS "https://api.anthropic.com/v1/organizations/me" \
    -H "authorization: Bearer $ANTHROPIC_AUTH_TOKEN" \
    -H "anthropic-version: 2026-10-21"
  ```

  ```bash CLI
  ant organization retrieve
  ```

  ```python Python
  client = anthropic.Anthropic()

  organization = client.organization.retrieve()

  print(f"id: {organization.id}")
  print(f"name: {organization.name}")
  ```

  ```typescript TypeScript
  const client = new Anthropic();

  const organization = await client.organization.retrieve();

  console.log(`id: ${organization.id}`);
  console.log(`name: ${organization.name}`);
  ```

  ```csharp C#
  AnthropicClient client = new();

  var organization = await client.Organization.Retrieve();

  Console.WriteLine($"id: {organization.ID}");
  Console.WriteLine($"name: {organization.Name}");
  ```

  ```go Go
  client := anthropic.NewClient()

  organization, err := client.Organization.Get(context.Background())
  if err != nil {
  	log.Fatal(err)
  }

  fmt.Printf("id: %s\n", organization.ID)
  fmt.Printf("name: %s\n", organization.Name)
  ```

  ```java Java
  AnthropicClient client = AnthropicOkHttpClient.fromEnv();

  var organization = client.organization().retrieve();

  IO.println("id: " + organization.id());
  IO.println("name: " + organization.name());
  ```

  ```php PHP
  $client = new Client();

  $organization = $client->organization->retrieve();

  echo "id: {$organization->id}\n";
  echo "name: {$organization->name}\n";
  ```

  ```ruby Ruby
  client = Anthropic::Client.new

  organization = client.organization.retrieve

  puts "id: #{organization.id}"
  puts "name: #{organization.name}"
  ```

  ```rust Rust
  // cargo add anthropic --features admin
  let client = Client::from_env()?;

  let params = OrganizationRetrieveParams::new();
  let organization = client.organization().retrieve(params).await?;

  println!("id: {}", organization.id);
  println!("name: {}", organization.name);
  ```
</CodeGroup>

The token in `ANTHROPIC_AUTH_TOKEN` is short-lived, and nothing renews it there. When requests start to return 401, follow these steps:

1. Rerun the `export` command, which gets a new token if the old one has expired.
2. If requests still return 401, sign in again with the same `ant auth login` command that you used, and rerun the `export` command.

When you finish your admin work, undo what the sign-in commands changed. What to run for the active profile depends on whether you have a profile other than the one you signed in under:

* **You have another profile:** Switch back to the profile that was active before you signed in. If it was `default`, run `ant profile activate default`.
* **You have no other profile:** `ant auth logout --all` revokes the tokens on the server and removes every profile and credential. Run it so that the profile you signed in under doesn’t stay the active one.

If you switched back, the profile you signed in under keeps its credential on disk. If you won’t need that credential for your next admin session, run `ant auth logout --profile` with the profile’s name, such as `admin`. That revokes its tokens on the server and deletes the credential.

The `unset` and `export` commands changed environment variables only in the shell where you ran them. To undo them, do one of these:

* Close that shell.
* To keep using the shell, unset `ANTHROPIC_AUTH_TOKEN`, and set `ANTHROPIC_API_KEY` again if you use it.

For CI and other non-interactive workloads, mint the token with Workload Identity Federation instead of logging in interactively. See [Manage WIF with the Admin API](https://platform.claude.com/docs/en/manage-claude/wif-admin-api#workload-ci-and-automation).

### Admin API key

To create an Admin API key for your organization type, see [Admin API keys and tokens](https://platform.claude.com/docs/en/manage-claude/admin-api-keys).

<CodeGroup>
  ```bash cURL
  curl --fail-with-body -sS "https://api.anthropic.com/v1/organizations/me" \
    -H "x-api-key: $ANTHROPIC_API_KEY" \
    -H "anthropic-version: 2026-10-21"
  ```

  ```bash CLI
  ant organization retrieve
  ```

  ```python Python
  client = anthropic.Anthropic()

  organization = client.organization.retrieve()

  print(f"id: {organization.id}")
  print(f"name: {organization.name}")
  ```

  ```typescript TypeScript
  const client = new Anthropic();

  const organization = await client.organization.retrieve();

  console.log(`id: ${organization.id}`);
  console.log(`name: ${organization.name}`);
  ```

  ```csharp C#
  AnthropicClient client = new();

  var organization = await client.Organization.Retrieve();

  Console.WriteLine($"id: {organization.ID}");
  Console.WriteLine($"name: {organization.Name}");
  ```

  ```go Go
  client := anthropic.NewClient()

  organization, err := client.Organization.Get(context.Background())
  if err != nil {
  	log.Fatal(err)
  }

  fmt.Printf("id: %s\n", organization.ID)
  fmt.Printf("name: %s\n", organization.Name)
  ```

  ```java Java
  AnthropicClient client = AnthropicOkHttpClient.fromEnv();

  var organization = client.organization().retrieve();

  IO.println("id: " + organization.id());
  IO.println("name: " + organization.name());
  ```

  ```php PHP
  $client = new Client();

  $organization = $client->organization->retrieve();

  echo "id: {$organization->id}\n";
  echo "name: {$organization->name}\n";
  ```

  ```ruby Ruby
  client = Anthropic::Client.new

  organization = client.organization.retrieve

  puts "id: #{organization.id}"
  puts "name: #{organization.name}"
  ```

  ```rust Rust
  let client = Client::from_env()?;

  let params = OrganizationRetrieveParams::new();
  let organization = client.organization().retrieve(params).await?;

  println!("id: {}", organization.id);
  println!("name: {}", organization.name);
  ```
</CodeGroup>

## Key concepts

The examples that invite people or that add, change, or remove members send an [access token](https://platform.claude.com/docs/en/manage-claude/admin-api#oauth-bearer-token) from `ANTHROPIC_AUTH_TOKEN`. How you run them depends on your organization:

* **Claude Console:** Set `ANTHROPIC_AUTH_TOKEN` and unset `ANTHROPIC_API_KEY`. When both are set, the SDK and the `ant` CLI send the API key.
* **Claude Enterprise:** Use the samples on the [User management](https://platform.claude.com/docs/en/manage-claude/user-management) page instead.

### Organization members

List [organization members](https://platform.claude.com/docs/en/api/organization/users/retrieve), update their roles, and remove them.

List the members of your organization:

<CodeGroup>
  ```bash cURL
  # Returns one page.
  curl "https://api.anthropic.com/v1/organizations/users?limit=10" \
    -H "x-api-key: $ANTHROPIC_API_KEY" \
    -H "anthropic-version: 2026-10-21"
  ```

  ```bash CLI
  # At a terminal, the view fetches more pages as you scroll. When piped or with `--format json`, `--limit` caps the results.
  ant organization:users list --limit 10
  ```

  ```python Python
  client = anthropic.Anthropic()

  users = client.organization.users.list(limit=10)

  # Automatically fetches more pages as needed, so `limit` sets the page size, not the total.
  for user in users:
      print(f"{user.id}: {user.email} ({user.role})")
  ```

  ```typescript TypeScript
  const client = new Anthropic();

  const users = await client.organization.users.list({ limit: 10 });

  // Automatically fetches more pages as needed, so `limit` sets the page size, not the total.
  for await (const user of users) {
    console.log(`${user.id}: ${user.email} (${user.role})`);
  }
  ```

  ```csharp C#
  AnthropicClient client = new();

  var page = await client.Organization.Users.List(new() { Limit = 10 });

  // Automatically fetches more pages as needed, so `limit` sets the page size, not the total.
  await foreach (var user in page.Paginate())
  {
      Console.WriteLine($"{user.ID}: {user.Email} ({user.Role.Raw()})");
  }
  ```

  ```go Go
  client := anthropic.NewClient()

  users := client.Organization.Users.ListAutoPaging(context.Background(), anthropic.OrganizationUserListParams{
  	Limit: anthropic.Int(10),
  })

  // Automatically fetches more pages as needed, so `limit` sets the page size, not the total.
  for users.Next() {
  	user := users.Current()
  	fmt.Printf("%s: %s (%s)\n", user.ID, user.Email, user.Role)
  }
  if err := users.Err(); err != nil {
  	log.Fatal(err)
  }
  ```

  ```java Java
  import com.anthropic.models.organization.users.UserListParams;

  void main() {
      AnthropicClient client = AnthropicOkHttpClient.fromEnv();

      var params = UserListParams.builder()
          .limit(10)
          .build();
      var users = client.organization().users().list(params);

      // Automatically fetches more pages as needed, so `limit` sets the page size, not the total.
      for (var user : users.autoPager()) {
          IO.println(user.id() + ": " + user.email() + " (" + user.role().asString() + ")");
      }
  }
  ```

  ```php PHP
  $client = new Client();

  $users = $client->organization->users->list(limit: 10);

  // Reads only the first page.
  foreach ($users->getItems() as $user) {
      echo "{$user->id}: {$user->email} ({$user->role})\n";
  }
  ```

  ```ruby Ruby
  client = Anthropic::Client.new

  users = client.organization.users.list(limit: 10)

  # Reads only the first page.
  users.data.each do |user|
    puts "#{user.id}: #{user.email} (#{user.role})"
  end
  ```

  ```rust Rust
  let client = Client::from_env()?;

  let params = UserListParams::new().limit(10);
  let mut users = client.organization().users().list(params).auto_pager();

  // Automatically fetches more pages as needed, so `limit` sets the page size, not the total.
  while let Some(user) = users.try_next().await? {
      println!("{}: {} ({})", user.id, user.email, user.role);
  }
  ```
</CodeGroup>

Update a member’s role:

<CodeGroup>
  ```bash cURL
  curl "https://api.anthropic.com/v1/organizations/users/user_01WxYzAbCdEfGhJkMnPqRsTu" \
    -H "authorization: Bearer $ANTHROPIC_AUTH_TOKEN" \
    -H "anthropic-version: 2026-10-21" \
    -H "content-type: application/json" \
    -d '{"role": "developer"}'
  ```

  ```bash CLI
  ant organization:users update \
    --user-id user_01WxYzAbCdEfGhJkMnPqRsTu \
    --role developer
  ```

  ```python Python
  client = anthropic.Anthropic()

  user = client.organization.users.update(
      "user_01WxYzAbCdEfGhJkMnPqRsTu", role="developer"
  )

  print(f"id: {user.id}")
  print(f"role: {user.role}")
  ```

  ```typescript TypeScript
  const client = new Anthropic();

  const user = await client.organization.users.update("user_01WxYzAbCdEfGhJkMnPqRsTu", {
    role: "developer"
  });

  console.log(`id: ${user.id}`);
  console.log(`role: ${user.role}`);
  ```

  ```csharp C#
  using Anthropic.Models.Organization.Users;
  // ...

  AnthropicClient client = new();

  var user = await client.Organization.Users.Update(
      "user_01WxYzAbCdEfGhJkMnPqRsTu",
      new() { Role = Role.Developer }
  );

  Console.WriteLine($"id: {user.ID}");
  Console.WriteLine($"role: {user.Role.Raw()}");
  ```

  ```go Go
  client := anthropic.NewClient()

  user, err := client.Organization.Users.Update(
  	context.Background(),
  	"user_01WxYzAbCdEfGhJkMnPqRsTu",
  	anthropic.OrganizationUserUpdateParams{
  		Role: anthropic.OrganizationUserUpdateParamsRoleDeveloper,
  	},
  )
  if err != nil {
  	log.Fatal(err)
  }

  fmt.Printf("id: %s\n", user.ID)
  fmt.Printf("role: %s\n", user.Role)
  ```

  ```java Java
  import com.anthropic.models.organization.users.UserUpdateParams;

  void main() {
      AnthropicClient client = AnthropicOkHttpClient.fromEnv();

      var params = UserUpdateParams.builder()
          .role(UserUpdateParams.Role.DEVELOPER)
          .build();
      var user = client.organization().users()
          .update("user_01WxYzAbCdEfGhJkMnPqRsTu", params);

      IO.println("id: " + user.id());
      IO.println("role: " + user.role().asString());
  }
  ```

  ```php PHP
  use Anthropic\Organization\Users\UserUpdateParams\Role;
  // ...

  $client = new Client();

  $user = $client->organization->users->update(
      userID: 'user_01WxYzAbCdEfGhJkMnPqRsTu',
      role: Role::DEVELOPER,
  );

  echo "id: {$user->id}\n";
  echo "role: {$user->role}\n";
  ```

  ```ruby Ruby
  client = Anthropic::Client.new

  user_id = "user_01WxYzAbCdEfGhJkMnPqRsTu"
  user = client.organization.users.update(user_id, role: :developer)

  puts "id: #{user.id}"
  puts "role: #{user.role}"
  ```

  ```rust Rust
  use anthropic::{
      Client,
      types::organization::users::{UserUpdateParams, UserUpdateRole},
  };

  #[tokio::main]
  async fn main() -> anthropic::Result<()> {
      let client = Client::from_env()?;

      let params = UserUpdateParams::builder()
          .user_id("user_01WxYzAbCdEfGhJkMnPqRsTu")
          .role(UserUpdateRole::Developer)
          .build();
      let user = client.organization().users().update(params).await?;

      println!("id: {}", user.id);
      println!("role: {}", user.role);
      Ok(())
  }
  ```
</CodeGroup>

Remove a member from the organization:

<CodeGroup>
  ```bash cURL
  curl -X DELETE "https://api.anthropic.com/v1/organizations/users/user_01WxYzAbCdEfGhJkMnPqRsTu" \
    -H "authorization: Bearer $ANTHROPIC_AUTH_TOKEN" \
    -H "anthropic-version: 2026-10-21"
  ```

  ```bash CLI
  ant organization:users remove --user-id user_01WxYzAbCdEfGhJkMnPqRsTu
  ```

  ```python Python
  client = anthropic.Anthropic()

  removed_user = client.organization.users.remove("user_01WxYzAbCdEfGhJkMnPqRsTu")

  print(f"id: {removed_user.id}")
  ```

  ```typescript TypeScript
  const client = new Anthropic();

  const removedUser = await client.organization.users.remove("user_01WxYzAbCdEfGhJkMnPqRsTu");

  console.log(`id: ${removedUser.id}`);
  ```

  ```csharp C#
  AnthropicClient client = new();

  var removedUser = await client.Organization.Users.Remove("user_01WxYzAbCdEfGhJkMnPqRsTu");

  Console.WriteLine($"id: {removedUser.ID}");
  ```

  ```go Go
  client := anthropic.NewClient()

  removedUser, err := client.Organization.Users.Remove(context.Background(), "user_01WxYzAbCdEfGhJkMnPqRsTu")
  if err != nil {
  	log.Fatal(err)
  }

  fmt.Printf("id: %s\n", removedUser.ID)
  ```

  ```java Java
  AnthropicClient client = AnthropicOkHttpClient.fromEnv();

  var removedUser = client.organization().users()
      .remove("user_01WxYzAbCdEfGhJkMnPqRsTu");

  IO.println("id: " + removedUser.id());
  ```

  ```php PHP
  $client = new Client();

  $removedUser = $client->organization->users->remove(
      userID: 'user_01WxYzAbCdEfGhJkMnPqRsTu',
  );

  echo "id: {$removedUser->id}\n";
  ```

  ```ruby Ruby
  client = Anthropic::Client.new

  user_id = "user_01WxYzAbCdEfGhJkMnPqRsTu"
  removed_user = client.organization.users.remove(user_id)

  puts "id: #{removed_user.id}"
  ```

  ```rust Rust
  let client = Client::from_env()?;

  let removed_user = client
      .organization()
      .users()
      .remove("user_01WxYzAbCdEfGhJkMnPqRsTu")
      .await?;

  println!("id: {}", removed_user.user_id);
  ```
</CodeGroup>

### Organization invites

Invite users to your organization and manage pending [invites](https://platform.claude.com/docs/en/api/organization/invites/retrieve).

Invite a user to your organization:

<CodeGroup>
  ```bash cURL
  curl "https://api.anthropic.com/v1/organizations/invites" \
    -H "authorization: Bearer $ANTHROPIC_AUTH_TOKEN" \
    -H "anthropic-version: 2026-10-21" \
    -H "content-type: application/json" \
    -d '{
      "email": "user@example.com",
      "role": "developer"
    }'
  ```

  ```bash CLI
  ant organization:invites create --email user@example.com --role developer
  ```

  ```python Python
  client = anthropic.Anthropic()

  invite = client.organization.invites.create(email="user@example.com", role="developer")

  print(f"id: {invite.id}")
  print(f"email: {invite.email}")
  print(f"status: {invite.status}")
  print(f"expires_at: {invite.expires_at}")
  ```

  ```typescript TypeScript
  const client = new Anthropic();

  const invite = await client.organization.invites.create({
    email: "user@example.com",
    role: "developer"
  });

  console.log(`id: ${invite.id}`);
  console.log(`email: ${invite.email}`);
  console.log(`status: ${invite.status}`);
  console.log(`expires_at: ${invite.expires_at}`);
  ```

  ```csharp C#
  using Anthropic.Models.Organization.Invites;
  // ...

  AnthropicClient client = new();

  var invite = await client.Organization.Invites.Create(new()
  {
      Email = "user@example.com",
      Role = Role.Developer
  });

  Console.WriteLine($"id: {invite.ID}");
  Console.WriteLine($"email: {invite.Email}");
  Console.WriteLine($"status: {invite.Status.Raw()}");
  Console.WriteLine($"expires_at: {invite.ExpiresAt:O}");
  ```

  ```go Go
  client := anthropic.NewClient()

  invite, err := client.Organization.Invites.New(context.Background(), anthropic.OrganizationInviteNewParams{
  	Email: "user@example.com",
  	Role:  anthropic.OrganizationInviteNewParamsRoleDeveloper,
  })
  if err != nil {
  	log.Fatal(err)
  }

  fmt.Printf("id: %s\n", invite.ID)
  fmt.Printf("email: %s\n", invite.Email)
  fmt.Printf("status: %s\n", invite.Status)
  fmt.Printf("expires_at: %s\n", invite.ExpiresAt.Format(time.RFC3339))
  ```

  ```java Java
  import com.anthropic.models.organization.invites.InviteCreateParams;

  void main() {
      AnthropicClient client = AnthropicOkHttpClient.fromEnv();

      var params = InviteCreateParams.builder()
          .email("user@example.com")
          .role(InviteCreateParams.Role.DEVELOPER)
          .build();
      var invite = client.organization().invites().create(params);

      IO.println("id: " + invite.id());
      IO.println("email: " + invite.email());
      IO.println("status: " + invite.status().asString());
      IO.println("expires_at: " + invite.expiresAt());
  }
  ```

  ```php PHP
  use Anthropic\Organization\Invites\InviteCreateParams\Role;
  // ...

  $client = new Client();

  $invite = $client->organization->invites->create(
      email: 'user@example.com',
      role: Role::DEVELOPER,
  );

  echo "id: {$invite->id}\n";
  echo "email: {$invite->email}\n";
  echo "status: {$invite->status}\n";
  echo "expires_at: {$invite->expiresAt->format(DATE_ATOM)}\n";
  ```

  ```ruby Ruby
  client = Anthropic::Client.new

  invite = client.organization.invites.create(email: "user@example.com", role: :developer)

  puts "id: #{invite.id}"
  puts "email: #{invite.email}"
  puts "status: #{invite.status}"
  puts "expires_at: #{invite.expires_at.iso8601}"
  ```

  ```rust Rust
  use anthropic::{
      Client,
      types::organization::invites::{InviteCreateParams, InviteCreateRole},
  };

  #[tokio::main]
  async fn main() -> anthropic::Result<()> {
      let client = Client::from_env()?;

      let params = InviteCreateParams::builder()
          .email("user@example.com")
          .role(InviteCreateRole::Developer)
          .build();
      let invite = client.organization().invites().create(params).await?;

      println!("id: {}", invite.id);
      println!("email: {}", invite.email);
      println!("status: {}", invite.status);
      println!("expires_at: {}", invite.expires_at);
      Ok(())
  }
  ```
</CodeGroup>

List pending, accepted, and expired invites:

<CodeGroup>
  ```bash cURL
  # Returns one page.
  curl "https://api.anthropic.com/v1/organizations/invites?limit=10" \
    -H "x-api-key: $ANTHROPIC_API_KEY" \
    -H "anthropic-version: 2026-10-21"
  ```

  ```bash CLI
  # At a terminal, the view fetches more pages as you scroll. When piped or with `--format json`, `--limit` caps the results.
  ant organization:invites list --limit 10
  ```

  ```python Python
  client = anthropic.Anthropic()

  invites = client.organization.invites.list(limit=10)

  # Automatically fetches more pages as needed, so `limit` sets the page size, not the total.
  for invite in invites:
      print(f"{invite.id}: {invite.email} ({invite.status})")
  ```

  ```typescript TypeScript
  const client = new Anthropic();

  const invites = await client.organization.invites.list({ limit: 10 });

  // Automatically fetches more pages as needed, so `limit` sets the page size, not the total.
  for await (const invite of invites) {
    console.log(`${invite.id}: ${invite.email} (${invite.status})`);
  }
  ```

  ```csharp C#
  AnthropicClient client = new();

  var page = await client.Organization.Invites.List(new() { Limit = 10 });

  // Automatically fetches more pages as needed, so `limit` sets the page size, not the total.
  await foreach (var invite in page.Paginate())
  {
      Console.WriteLine($"{invite.ID}: {invite.Email} ({invite.Status.Raw()})");
  }
  ```

  ```go Go
  client := anthropic.NewClient()

  invites := client.Organization.Invites.ListAutoPaging(context.Background(), anthropic.OrganizationInviteListParams{
  	Limit: anthropic.Int(10),
  })

  // Automatically fetches more pages as needed, so `limit` sets the page size, not the total.
  for invites.Next() {
  	invite := invites.Current()
  	fmt.Printf("%s: %s (%s)\n", invite.ID, invite.Email, invite.Status)
  }
  if err := invites.Err(); err != nil {
  	log.Fatal(err)
  }
  ```

  ```java Java
  import com.anthropic.models.organization.invites.InviteListParams;

  void main() {
      AnthropicClient client = AnthropicOkHttpClient.fromEnv();

      var params = InviteListParams.builder()
          .limit(10)
          .build();
      var invites = client.organization().invites().list(params);

      // Automatically fetches more pages as needed, so `limit` sets the page size, not the total.
      for (var invite : invites.autoPager()) {
          IO.println(invite.id() + ": " + invite.email() + " (" + invite.status().asString() + ")");
      }
  }
  ```

  ```php PHP
  $client = new Client();

  $invites = $client->organization->invites->list(limit: 10);

  // Reads only the first page.
  foreach ($invites->getItems() as $invite) {
      echo "{$invite->id}: {$invite->email} ({$invite->status})\n";
  }
  ```

  ```ruby Ruby
  client = Anthropic::Client.new

  invites = client.organization.invites.list(limit: 10)

  # Reads only the first page.
  invites.data.each do |invite|
    puts "#{invite.id}: #{invite.email} (#{invite.status})"
  end
  ```

  ```rust Rust
  let client = Client::from_env()?;

  let params = InviteListParams::new().limit(10);
  let mut invites = client.organization().invites().list(params).auto_pager();

  // Automatically fetches more pages as needed, so `limit` sets the page size, not the total.
  while let Some(invite) = invites.try_next().await? {
      println!("{}: {} ({})", invite.id, invite.email, invite.status);
  }
  ```
</CodeGroup>

Delete an invite:

<CodeGroup>
  ```bash cURL
  curl -X DELETE "https://api.anthropic.com/v1/organizations/invites/invite_015gWxHNr6h6TdRPZTmuCGnn" \
    -H "x-api-key: $ANTHROPIC_API_KEY" \
    -H "anthropic-version: 2026-10-21"
  ```

  ```bash CLI
  ant organization:invites delete --invite-id invite_015gWxHNr6h6TdRPZTmuCGnn
  ```

  ```python Python
  client = anthropic.Anthropic()

  deleted_invite = client.organization.invites.delete("invite_015gWxHNr6h6TdRPZTmuCGnn")

  print(f"id: {deleted_invite.id}")
  ```

  ```typescript TypeScript
  const client = new Anthropic();

  const deletedInvite = await client.organization.invites.delete(
    "invite_015gWxHNr6h6TdRPZTmuCGnn"
  );

  console.log(`id: ${deletedInvite.id}`);
  ```

  ```csharp C#
  AnthropicClient client = new();

  var deletedInvite = await client.Organization.Invites.Delete(
      "invite_015gWxHNr6h6TdRPZTmuCGnn"
  );

  Console.WriteLine($"id: {deletedInvite.ID}");
  ```

  ```go Go
  client := anthropic.NewClient()

  deletedInvite, err := client.Organization.Invites.Delete(context.Background(), "invite_015gWxHNr6h6TdRPZTmuCGnn")
  if err != nil {
  	log.Fatal(err)
  }

  fmt.Printf("id: %s\n", deletedInvite.ID)
  ```

  ```java Java
  AnthropicClient client = AnthropicOkHttpClient.fromEnv();

  var deletedInvite = client.organization().invites()
      .delete("invite_015gWxHNr6h6TdRPZTmuCGnn");

  IO.println("id: " + deletedInvite.id());
  ```

  ```php PHP
  $client = new Client();

  $deletedInvite = $client->organization->invites->delete(
      inviteID: 'invite_015gWxHNr6h6TdRPZTmuCGnn',
  );

  echo "id: {$deletedInvite->id}\n";
  ```

  ```ruby Ruby
  client = Anthropic::Client.new

  invite_id = "invite_015gWxHNr6h6TdRPZTmuCGnn"
  deleted_invite = client.organization.invites.delete(invite_id)

  puts "id: #{deleted_invite.id}"
  ```

  ```rust Rust
  let client = Client::from_env()?;

  let deleted_invite = client
      .organization()
      .invites()
      .delete("invite_015gWxHNr6h6TdRPZTmuCGnn")
      .await?;

  println!("id: {}", deleted_invite.invite_id);
  ```
</CodeGroup>

### Workspaces

See [Workspaces](https://platform.claude.com/docs/en/manage-claude/workspaces) for Console and API examples.

### Workspace members

Manage [user access to specific workspaces](https://platform.claude.com/docs/en/api/organization/workspaces/members/retrieve).

Add a member to a workspace:

<CodeGroup>
  ```bash cURL
  curl "https://api.anthropic.com/v1/organizations/workspaces/wrkspc_01JwQvzr7rXLA5AGx3HKfFUJ/members" \
    -H "authorization: Bearer $ANTHROPIC_AUTH_TOKEN" \
    -H "anthropic-version: 2026-10-21" \
    -H "content-type: application/json" \
    -d '{
      "user_id": "user_01WxYzAbCdEfGhJkMnPqRsTu",
      "workspace_role": "workspace_developer"
    }'
  ```

  ```bash CLI
  ant organization:workspaces:members add \
    --workspace-id wrkspc_01JwQvzr7rXLA5AGx3HKfFUJ \
    --user-id user_01WxYzAbCdEfGhJkMnPqRsTu \
    --workspace-role workspace_developer
  ```

  ```python Python
  client = anthropic.Anthropic()

  member = client.organization.workspaces.members.add(
      "wrkspc_01JwQvzr7rXLA5AGx3HKfFUJ",
      user_id="user_01WxYzAbCdEfGhJkMnPqRsTu",
      workspace_role="workspace_developer",
  )

  print(f"user_id: {member.user_id}")
  print(f"workspace_role: {member.workspace_role}")
  ```

  ```typescript TypeScript
  const client = new Anthropic();

  const member = await client.organization.workspaces.members.add(
    "wrkspc_01JwQvzr7rXLA5AGx3HKfFUJ",
    {
      user_id: "user_01WxYzAbCdEfGhJkMnPqRsTu",
      workspace_role: "workspace_developer"
    }
  );

  console.log(`user_id: ${member.user_id}`);
  console.log(`workspace_role: ${member.workspace_role}`);
  ```

  ```csharp C#
  using Anthropic.Models.Organization.Workspaces;

  AnthropicClient client = new();

  var member = await client.Organization.Workspaces.Members.Add(
      "wrkspc_01JwQvzr7rXLA5AGx3HKfFUJ",
      new()
      {
          UserID = "user_01WxYzAbCdEfGhJkMnPqRsTu",
          WorkspaceRole = NoBillingWorkspaceRole.WorkspaceDeveloper
      }
  );

  Console.WriteLine($"user_id: {member.UserID}");
  Console.WriteLine($"workspace_role: {member.WorkspaceRole.Raw()}");
  ```

  ```go Go
  client := anthropic.NewClient()

  member, err := client.Organization.Workspaces.Members.Add(
  	context.Background(),
  	"wrkspc_01JwQvzr7rXLA5AGx3HKfFUJ",
  	anthropic.OrganizationWorkspaceMemberAddParams{
  		UserID:        "user_01WxYzAbCdEfGhJkMnPqRsTu",
  		WorkspaceRole: anthropic.NoBillingWorkspaceRoleWorkspaceDeveloper,
  	},
  )
  if err != nil {
  	log.Fatal(err)
  }

  fmt.Printf("user_id: %s\n", member.UserID)
  fmt.Printf("workspace_role: %s\n", member.WorkspaceRole)
  ```

  ```java Java
  import com.anthropic.models.organization.workspaces.NoBillingWorkspaceRole;
  import com.anthropic.models.organization.workspaces.members.MemberAddParams;

  void main() {
      AnthropicClient client = AnthropicOkHttpClient.fromEnv();

      var params = MemberAddParams.builder()
          .userId("user_01WxYzAbCdEfGhJkMnPqRsTu")
          .workspaceRole(NoBillingWorkspaceRole.WORKSPACE_DEVELOPER)
          .build();
      var member = client.organization().workspaces().members()
          .add("wrkspc_01JwQvzr7rXLA5AGx3HKfFUJ", params);

      IO.println("user_id: " + member.userId());
      IO.println("workspace_role: " + member.workspaceRole().asString());
  }
  ```

  ```php PHP
  use Anthropic\Organization\Workspaces\NoBillingWorkspaceRole;
  // ...

  $client = new Client();

  $member = $client->organization->workspaces->members->add(
      workspaceID: 'wrkspc_01JwQvzr7rXLA5AGx3HKfFUJ',
      userID: 'user_01WxYzAbCdEfGhJkMnPqRsTu',
      workspaceRole: NoBillingWorkspaceRole::WORKSPACE_DEVELOPER,
  );

  echo "user_id: {$member->userID}\n";
  echo "workspace_role: {$member->workspaceRole}\n";
  ```

  ```ruby Ruby
  client = Anthropic::Client.new

  workspace_id = "wrkspc_01JwQvzr7rXLA5AGx3HKfFUJ"
  member = client.organization.workspaces.members.add(
    workspace_id,
    user_id: "user_01WxYzAbCdEfGhJkMnPqRsTu",
    workspace_role: :workspace_developer
  )

  puts "user_id: #{member.user_id}"
  puts "workspace_role: #{member.workspace_role}"
  ```

  ```rust Rust
  use anthropic::{
      Client,
      types::organization::workspaces::{NoBillingWorkspaceRole, members::MemberAddParams},
  };

  #[tokio::main]
  async fn main() -> anthropic::Result<()> {
      let client = Client::from_env()?;

      let params = MemberAddParams::builder()
          .workspace_id("wrkspc_01JwQvzr7rXLA5AGx3HKfFUJ")
          .user_id("user_01WxYzAbCdEfGhJkMnPqRsTu")
          .workspace_role(NoBillingWorkspaceRole::WorkspaceDeveloper)
          .build();
      let member = client
          .organization()
          .workspaces()
          .members()
          .add(params)
          .await?;

      println!("user_id: {}", member.user_id);
      println!("workspace_role: {}", member.workspace_role);
      Ok(())
  }
  ```
</CodeGroup>

List the members of a workspace:

<CodeGroup>
  ```bash cURL
  # Returns one page.
  curl "https://api.anthropic.com/v1/organizations/workspaces/wrkspc_01JwQvzr7rXLA5AGx3HKfFUJ/members?limit=10" \
    -H "x-api-key: $ANTHROPIC_API_KEY" \
    -H "anthropic-version: 2026-10-21"
  ```

  ```bash CLI
  # At a terminal, the view fetches more pages as you scroll. When piped or with `--format json`, `--limit` caps the results.
  ant organization:workspaces:members list \
    --workspace-id wrkspc_01JwQvzr7rXLA5AGx3HKfFUJ \
    --limit 10
  ```

  ```python Python
  client = anthropic.Anthropic()

  members = client.organization.workspaces.members.list(
      "wrkspc_01JwQvzr7rXLA5AGx3HKfFUJ", limit=10
  )

  # Automatically fetches more pages as needed, so `limit` sets the page size, not the total.
  for member in members:
      print(f"{member.user_id}: {member.workspace_role}")
  ```

  ```typescript TypeScript
  const client = new Anthropic();

  const members = await client.organization.workspaces.members.list(
    "wrkspc_01JwQvzr7rXLA5AGx3HKfFUJ",
    { limit: 10 }
  );

  // Automatically fetches more pages as needed, so `limit` sets the page size, not the total.
  for await (const member of members) {
    console.log(`${member.user_id}: ${member.workspace_role}`);
  }
  ```

  ```csharp C#
  AnthropicClient client = new();

  var page = await client.Organization.Workspaces.Members.List(
      "wrkspc_01JwQvzr7rXLA5AGx3HKfFUJ",
      new() { Limit = 10 }
  );

  // Automatically fetches more pages as needed, so `limit` sets the page size, not the total.
  await foreach (var member in page.Paginate())
  {
      Console.WriteLine($"{member.UserID}: {member.WorkspaceRole.Raw()}");
  }
  ```

  ```go Go
  client := anthropic.NewClient()

  members := client.Organization.Workspaces.Members.ListAutoPaging(
  	context.Background(),
  	"wrkspc_01JwQvzr7rXLA5AGx3HKfFUJ",
  	anthropic.OrganizationWorkspaceMemberListParams{
  		Limit: anthropic.Int(10),
  	},
  )

  // Automatically fetches more pages as needed, so `limit` sets the page size, not the total.
  for members.Next() {
  	member := members.Current()
  	fmt.Printf("%s: %s\n", member.UserID, member.WorkspaceRole)
  }
  if err := members.Err(); err != nil {
  	log.Fatal(err)
  }
  ```

  ```java Java
  import com.anthropic.models.organization.workspaces.members.MemberListParams;

  void main() {
      AnthropicClient client = AnthropicOkHttpClient.fromEnv();

      var params = MemberListParams.builder()
          .limit(10)
          .build();
      var members = client.organization().workspaces().members()
          .list("wrkspc_01JwQvzr7rXLA5AGx3HKfFUJ", params);

      // Automatically fetches more pages as needed, so `limit` sets the page size, not the total.
      for (var member : members.autoPager()) {
          IO.println(member.userId() + ": " + member.workspaceRole().asString());
      }
  }
  ```

  ```php PHP
  $client = new Client();

  $members = $client->organization->workspaces->members->list(
      workspaceID: 'wrkspc_01JwQvzr7rXLA5AGx3HKfFUJ',
      limit: 10,
  );

  // Reads only the first page.
  foreach ($members->getItems() as $member) {
      echo "{$member->userID}: {$member->workspaceRole}\n";
  }
  ```

  ```ruby Ruby
  client = Anthropic::Client.new

  workspace_id = "wrkspc_01JwQvzr7rXLA5AGx3HKfFUJ"
  members = client.organization.workspaces.members.list(workspace_id, limit: 10)

  # Reads only the first page.
  members.data.each do |member|
    puts "#{member.user_id}: #{member.workspace_role}"
  end
  ```

  ```rust Rust
  let client = Client::from_env()?;

  let params = MemberListParams::new("wrkspc_01JwQvzr7rXLA5AGx3HKfFUJ").limit(10);
  let mut members = client
      .organization()
      .workspaces()
      .members()
      .list(params)
      .auto_pager();

  // Automatically fetches more pages as needed, so `limit` sets the page size, not the total.
  while let Some(member) = members.try_next().await? {
      println!("{}: {}", member.user_id, member.workspace_role);
  }
  ```
</CodeGroup>

Update a workspace member’s role:

<CodeGroup>
  ```bash cURL
  curl "https://api.anthropic.com/v1/organizations/workspaces/wrkspc_01JwQvzr7rXLA5AGx3HKfFUJ/members/user_01WxYzAbCdEfGhJkMnPqRsTu" \
    -H "authorization: Bearer $ANTHROPIC_AUTH_TOKEN" \
    -H "anthropic-version: 2026-10-21" \
    -H "content-type: application/json" \
    -d '{"workspace_role": "workspace_admin"}'
  ```

  ```bash CLI
  ant organization:workspaces:members update \
    --user-id user_01WxYzAbCdEfGhJkMnPqRsTu \
    --workspace-id wrkspc_01JwQvzr7rXLA5AGx3HKfFUJ \
    --workspace-role workspace_admin
  ```

  ```python Python
  client = anthropic.Anthropic()

  member = client.organization.workspaces.members.update(
      "user_01WxYzAbCdEfGhJkMnPqRsTu",
      workspace_id="wrkspc_01JwQvzr7rXLA5AGx3HKfFUJ",
      workspace_role="workspace_admin",
  )

  print(f"user_id: {member.user_id}")
  print(f"workspace_role: {member.workspace_role}")
  ```

  ```typescript TypeScript
  const client = new Anthropic();

  const member = await client.organization.workspaces.members.update(
    "user_01WxYzAbCdEfGhJkMnPqRsTu",
    {
      workspace_id: "wrkspc_01JwQvzr7rXLA5AGx3HKfFUJ",
      workspace_role: "workspace_admin"
    }
  );

  console.log(`user_id: ${member.user_id}`);
  console.log(`workspace_role: ${member.workspace_role}`);
  ```

  ```csharp C#
  using Anthropic.Models.Organization.Workspaces;

  AnthropicClient client = new();

  var member = await client.Organization.Workspaces.Members.Update(
      "user_01WxYzAbCdEfGhJkMnPqRsTu",
      new()
      {
          WorkspaceID = "wrkspc_01JwQvzr7rXLA5AGx3HKfFUJ",
          WorkspaceRole = WorkspaceRole.WorkspaceAdmin
      }
  );

  Console.WriteLine($"user_id: {member.UserID}");
  Console.WriteLine($"workspace_role: {member.WorkspaceRole.Raw()}");
  ```

  ```go Go
  client := anthropic.NewClient()

  member, err := client.Organization.Workspaces.Members.Update(
  	context.Background(),
  	"user_01WxYzAbCdEfGhJkMnPqRsTu",
  	anthropic.OrganizationWorkspaceMemberUpdateParams{
  		WorkspaceID:   "wrkspc_01JwQvzr7rXLA5AGx3HKfFUJ",
  		WorkspaceRole: anthropic.WorkspaceRoleWorkspaceAdmin,
  	},
  )
  if err != nil {
  	log.Fatal(err)
  }

  fmt.Printf("user_id: %s\n", member.UserID)
  fmt.Printf("workspace_role: %s\n", member.WorkspaceRole)
  ```

  ```java Java
  import com.anthropic.models.organization.workspaces.WorkspaceRole;
  import com.anthropic.models.organization.workspaces.members.MemberUpdateParams;

  void main() {
      AnthropicClient client = AnthropicOkHttpClient.fromEnv();

      var params = MemberUpdateParams.builder()
          .workspaceId("wrkspc_01JwQvzr7rXLA5AGx3HKfFUJ")
          .workspaceRole(WorkspaceRole.WORKSPACE_ADMIN)
          .build();
      var member = client.organization().workspaces().members()
          .update("user_01WxYzAbCdEfGhJkMnPqRsTu", params);

      IO.println("user_id: " + member.userId());
      IO.println("workspace_role: " + member.workspaceRole().asString());
  }
  ```

  ```php PHP
  use Anthropic\Organization\Workspaces\WorkspaceRole;
  // ...

  $client = new Client();

  $member = $client->organization->workspaces->members->update(
      userID: 'user_01WxYzAbCdEfGhJkMnPqRsTu',
      workspaceID: 'wrkspc_01JwQvzr7rXLA5AGx3HKfFUJ',
      workspaceRole: WorkspaceRole::WORKSPACE_ADMIN,
  );

  echo "user_id: {$member->userID}\n";
  echo "workspace_role: {$member->workspaceRole}\n";
  ```

  ```ruby Ruby
  client = Anthropic::Client.new

  user_id = "user_01WxYzAbCdEfGhJkMnPqRsTu"
  member = client.organization.workspaces.members.update(
    user_id,
    workspace_id: "wrkspc_01JwQvzr7rXLA5AGx3HKfFUJ",
    workspace_role: :workspace_admin
  )

  puts "user_id: #{member.user_id}"
  puts "workspace_role: #{member.workspace_role}"
  ```

  ```rust Rust
  use anthropic::{
      Client,
      types::organization::workspaces::{WorkspaceRole, members::MemberUpdateParams},
  };

  #[tokio::main]
  async fn main() -> anthropic::Result<()> {
      let client = Client::from_env()?;

      let params = MemberUpdateParams::builder()
          .workspace_id("wrkspc_01JwQvzr7rXLA5AGx3HKfFUJ")
          .user_id("user_01WxYzAbCdEfGhJkMnPqRsTu")
          .workspace_role(WorkspaceRole::WorkspaceAdmin)
          .build();
      let member = client
          .organization()
          .workspaces()
          .members()
          .update(params)
          .await?;

      println!("user_id: {}", member.user_id);
      println!("workspace_role: {}", member.workspace_role);
      Ok(())
  }
  ```
</CodeGroup>

Remove a member from a workspace:

<CodeGroup>
  ```bash cURL
  curl -X DELETE "https://api.anthropic.com/v1/organizations/workspaces/wrkspc_01JwQvzr7rXLA5AGx3HKfFUJ/members/user_01WxYzAbCdEfGhJkMnPqRsTu" \
    -H "authorization: Bearer $ANTHROPIC_AUTH_TOKEN" \
    -H "anthropic-version: 2026-10-21"
  ```

  ```bash CLI
  ant organization:workspaces:members remove \
    --user-id user_01WxYzAbCdEfGhJkMnPqRsTu \
    --workspace-id wrkspc_01JwQvzr7rXLA5AGx3HKfFUJ
  ```

  ```python Python
  client = anthropic.Anthropic()

  removed_member = client.organization.workspaces.members.remove(
      "user_01WxYzAbCdEfGhJkMnPqRsTu", workspace_id="wrkspc_01JwQvzr7rXLA5AGx3HKfFUJ"
  )

  print(f"user_id: {removed_member.user_id}")
  ```

  ```typescript TypeScript
  const client = new Anthropic();

  const removedMember = await client.organization.workspaces.members.remove(
    "user_01WxYzAbCdEfGhJkMnPqRsTu",
    { workspace_id: "wrkspc_01JwQvzr7rXLA5AGx3HKfFUJ" }
  );

  console.log(`user_id: ${removedMember.user_id}`);
  ```

  ```csharp C#
  AnthropicClient client = new();

  var removedMember = await client.Organization.Workspaces.Members.Remove(
      "user_01WxYzAbCdEfGhJkMnPqRsTu",
      new() { WorkspaceID = "wrkspc_01JwQvzr7rXLA5AGx3HKfFUJ" }
  );

  Console.WriteLine($"user_id: {removedMember.UserID}");
  ```

  ```go Go
  client := anthropic.NewClient()

  removedMember, err := client.Organization.Workspaces.Members.Remove(
  	context.Background(),
  	"user_01WxYzAbCdEfGhJkMnPqRsTu",
  	anthropic.OrganizationWorkspaceMemberRemoveParams{
  		WorkspaceID: "wrkspc_01JwQvzr7rXLA5AGx3HKfFUJ",
  	},
  )
  if err != nil {
  	log.Fatal(err)
  }

  fmt.Printf("user_id: %s\n", removedMember.UserID)
  ```

  ```java Java
  import com.anthropic.models.organization.workspaces.members.MemberRemoveParams;

  void main() {
      AnthropicClient client = AnthropicOkHttpClient.fromEnv();

      var params = MemberRemoveParams.builder()
          .workspaceId("wrkspc_01JwQvzr7rXLA5AGx3HKfFUJ")
          .build();
      var removedMember = client.organization().workspaces().members()
          .remove("user_01WxYzAbCdEfGhJkMnPqRsTu", params);

      IO.println("user_id: " + removedMember.userId());
  }
  ```

  ```php PHP
  $client = new Client();

  $removedMember = $client->organization->workspaces->members->remove(
      userID: 'user_01WxYzAbCdEfGhJkMnPqRsTu',
      workspaceID: 'wrkspc_01JwQvzr7rXLA5AGx3HKfFUJ',
  );

  echo "user_id: {$removedMember->userID}\n";
  ```

  ```ruby Ruby
  client = Anthropic::Client.new

  user_id = "user_01WxYzAbCdEfGhJkMnPqRsTu"
  removed_member = client.organization.workspaces.members.remove(
    user_id,
    workspace_id: "wrkspc_01JwQvzr7rXLA5AGx3HKfFUJ"
  )

  puts "user_id: #{removed_member.user_id}"
  ```

  ```rust Rust
  let client = Client::from_env()?;

  let params = MemberRemoveParams::builder()
      .workspace_id("wrkspc_01JwQvzr7rXLA5AGx3HKfFUJ")
      .user_id("user_01WxYzAbCdEfGhJkMnPqRsTu")
      .build();
  let removed_member = client
      .organization()
      .workspaces()
      .members()
      .remove(params)
      .await?;

  println!("user_id: {}", removed_member.user_id);
  ```
</CodeGroup>

### API keys

Monitor and manage [API keys](https://platform.claude.com/docs/en/api/organization/api_keys/list). Each key in the response includes these fields:

* `expires_at`: when the key expires. It’s `null` for a key without an expiration (see [Key expiration](https://platform.claude.com/docs/en/manage-claude/api-keys#key-expiration)).
* `principal`: the identity the key acts as (see [Key types](https://platform.claude.com/docs/en/manage-claude/api-keys#key-types)). It’s `{"type": "user_actor", "user_id": "user_..."}` for a personal key, `{"type": "service_account_actor", "service_account_id": "svac_..."}` for a service account key, and `null` for a workspace key.
* `scope`: where the key can work. It’s `{"type": "workspace", "workspace_id": "wrkspc_..."}` for a key scoped to one workspace, and `{"type": "organization"}` for a key scoped to the organization, which can work in several workspaces.

Filtering the list by `workspace_id` with the default workspace’s ID returns only keys scoped to the default workspace. A key scoped to the organization isn’t returned under any `workspace_id` filter. To list such keys, leave out `workspace_id`: the list then includes every Developer API key that your credential can list (see [Developer API keys](https://platform.claude.com/docs/en/manage-claude/api-keys)).

List the active API keys in a workspace:

<CodeGroup>
  ```bash cURL
  # Returns one page.
  curl "https://api.anthropic.com/v1/organizations/api_keys?limit=10&status=active&workspace_id=wrkspc_01JwQvzr7rXLA5AGx3HKfFUJ" \
    -H "x-api-key: $ANTHROPIC_API_KEY" \
    -H "anthropic-version: 2026-10-21"
  ```

  ```bash CLI
  # At a terminal, the view fetches more pages as you scroll. When piped or with `--format json`, `--limit` caps the results.
  ant organization:api-keys list \
    --limit 10 \
    --status active \
    --workspace-id wrkspc_01JwQvzr7rXLA5AGx3HKfFUJ
  ```

  ```python Python
  client = anthropic.Anthropic()

  api_keys = client.organization.api_keys.list(
      limit=10, status="active", workspace_id="wrkspc_01JwQvzr7rXLA5AGx3HKfFUJ"
  )

  # Automatically fetches more pages as needed, so `limit` sets the page size, not the total.
  for api_key in api_keys:
      print(f"{api_key.id}: {api_key.name} ({api_key.status})")
  ```

  ```typescript TypeScript
  const client = new Anthropic();

  const apiKeys = await client.organization.apiKeys.list({
    limit: 10,
    status: "active",
    workspace_id: "wrkspc_01JwQvzr7rXLA5AGx3HKfFUJ"
  });

  // Automatically fetches more pages as needed, so `limit` sets the page size, not the total.
  for await (const apiKey of apiKeys) {
    console.log(`${apiKey.id}: ${apiKey.name} (${apiKey.status})`);
  }
  ```

  ```csharp C#
  using Anthropic.Models.Organization.ApiKeys;

  AnthropicClient client = new();

  var page = await client.Organization.ApiKeys.List(new()
  {
      Limit = 10,
      Status = ApiKeyListParamsStatus.Active,
      WorkspaceID = "wrkspc_01JwQvzr7rXLA5AGx3HKfFUJ"
  });

  // Automatically fetches more pages as needed, so `limit` sets the page size, not the total.
  await foreach (var apiKey in page.Paginate())
  {
      Console.WriteLine($"{apiKey.ID}: {apiKey.Name} ({apiKey.Status.Raw()})");
  }
  ```

  ```go Go
  client := anthropic.NewClient()

  apiKeys := client.Organization.APIKeys.ListAutoPaging(context.Background(), anthropic.OrganizationAPIKeyListParams{
  	Limit:       anthropic.Int(10),
  	Status:      anthropic.OrganizationAPIKeyListParamsStatusActive,
  	WorkspaceID: anthropic.String("wrkspc_01JwQvzr7rXLA5AGx3HKfFUJ"),
  })

  // Automatically fetches more pages as needed, so `limit` sets the page size, not the total.
  for apiKeys.Next() {
  	apiKey := apiKeys.Current()
  	fmt.Printf("%s: %s (%s)\n", apiKey.ID, apiKey.Name, apiKey.Status)
  }
  if err := apiKeys.Err(); err != nil {
  	log.Fatal(err)
  }
  ```

  ```java Java
  import com.anthropic.models.organization.apikeys.ApiKeyListParams;

  void main() {
      AnthropicClient client = AnthropicOkHttpClient.fromEnv();

      var params = ApiKeyListParams.builder()
          .limit(10)
          .status(ApiKeyListParams.Status.ACTIVE)
          .workspaceId("wrkspc_01JwQvzr7rXLA5AGx3HKfFUJ")
          .build();
      var apiKeys = client.organization().apiKeys().list(params);

      // Automatically fetches more pages as needed, so `limit` sets the page size, not the total.
      for (var apiKey : apiKeys.autoPager()) {
          IO.println(apiKey.id() + ": " + apiKey.name() + " (" + apiKey.status().asString() + ")");
      }
  }
  ```

  ```php PHP
  use Anthropic\Organization\APIKeys\APIKeyListParams\Status;
  // ...

  $client = new Client();

  $apiKeys = $client->organization->apiKeys->list(
      limit: 10,
      status: Status::ACTIVE,
      workspaceID: 'wrkspc_01JwQvzr7rXLA5AGx3HKfFUJ',
  );

  // Reads only the first page.
  foreach ($apiKeys->getItems() as $apiKey) {
      echo "{$apiKey->id}: {$apiKey->name} ({$apiKey->status})\n";
  }
  ```

  ```ruby Ruby
  client = Anthropic::Client.new

  api_keys = client.organization.api_keys.list(
    limit: 10,
    status: :active,
    workspace_id: "wrkspc_01JwQvzr7rXLA5AGx3HKfFUJ"
  )

  # Reads only the first page.
  api_keys.data.each do |api_key|
    puts "#{api_key.id}: #{api_key.name} (#{api_key.status})"
  end
  ```

  ```rust Rust
  use anthropic::{
      Client,
      types::organization::api_keys::{ApiKeyListParams, ApiKeyListStatus},
  };

  #[tokio::main]
  async fn main() -> anthropic::Result<()> {
      let client = Client::from_env()?;

      let params = ApiKeyListParams::new()
          .limit(10)
          .status(ApiKeyListStatus::Active)
          .workspace_id("wrkspc_01JwQvzr7rXLA5AGx3HKfFUJ");
      let mut api_keys = client.organization().api_keys().list(params).auto_pager();

      // Automatically fetches more pages as needed, so `limit` sets the page size, not the total.
      while let Some(api_key) = api_keys.try_next().await? {
          println!("{}: {} ({})", api_key.id, api_key.name, api_key.status);
      }
      Ok(())
  }
  ```
</CodeGroup>

Rename or deactivate an API key:

<CodeGroup>
  ```bash cURL
  curl "https://api.anthropic.com/v1/organizations/api_keys/apikey_01Rj2N8SVvo6BePZj99NhmiT" \
    -H "x-api-key: $ANTHROPIC_API_KEY" \
    -H "anthropic-version: 2026-10-21" \
    -H "content-type: application/json" \
    -d '{
      "status": "inactive",
      "name": "New Key Name"
    }'
  ```

  ```bash CLI
  ant organization:api-keys update \
    --api-key-id apikey_01Rj2N8SVvo6BePZj99NhmiT \
    --status inactive \
    --name "New Key Name"
  ```

  ```python Python
  client = anthropic.Anthropic()

  api_key = client.organization.api_keys.update(
      "apikey_01Rj2N8SVvo6BePZj99NhmiT", status="inactive", name="New Key Name"
  )

  print(f"id: {api_key.id}")
  print(f"name: {api_key.name}")
  print(f"status: {api_key.status}")
  ```

  ```typescript TypeScript
  const client = new Anthropic();

  const apiKey = await client.organization.apiKeys.update("apikey_01Rj2N8SVvo6BePZj99NhmiT", {
    status: "inactive",
    name: "New Key Name"
  });

  console.log(`id: ${apiKey.id}`);
  console.log(`name: ${apiKey.name}`);
  console.log(`status: ${apiKey.status}`);
  ```

  ```csharp C#
  using Anthropic.Models.Organization.ApiKeys;

  AnthropicClient client = new();

  var apiKey = await client.Organization.ApiKeys.Update(
      "apikey_01Rj2N8SVvo6BePZj99NhmiT",
      new()
      {
          Status = Status.Inactive,
          Name = "New Key Name"
      }
  );

  Console.WriteLine($"id: {apiKey.ID}");
  Console.WriteLine($"name: {apiKey.Name}");
  Console.WriteLine($"status: {apiKey.Status.Raw()}");
  ```

  ```go Go
  client := anthropic.NewClient()

  apiKey, err := client.Organization.APIKeys.Update(
  	context.Background(),
  	"apikey_01Rj2N8SVvo6BePZj99NhmiT",
  	anthropic.OrganizationAPIKeyUpdateParams{
  		Status: anthropic.OrganizationAPIKeyUpdateParamsStatusInactive,
  		Name:   anthropic.String("New Key Name"),
  	},
  )
  if err != nil {
  	log.Fatal(err)
  }

  fmt.Printf("id: %s\n", apiKey.ID)
  fmt.Printf("name: %s\n", apiKey.Name)
  fmt.Printf("status: %s\n", apiKey.Status)
  ```

  ```java Java
  import com.anthropic.models.organization.apikeys.ApiKeyUpdateParams;

  void main() {
      AnthropicClient client = AnthropicOkHttpClient.fromEnv();

      var params = ApiKeyUpdateParams.builder()
          .status(ApiKeyUpdateParams.Status.INACTIVE)
          .name("New Key Name")
          .build();
      var apiKey = client.organization().apiKeys()
          .update("apikey_01Rj2N8SVvo6BePZj99NhmiT", params);

      IO.println("id: " + apiKey.id());
      IO.println("name: " + apiKey.name());
      IO.println("status: " + apiKey.status().asString());
  }
  ```

  ```php PHP
  use Anthropic\Organization\APIKeys\APIKeyUpdateParams\Status;
  // ...

  $client = new Client();

  $apiKey = $client->organization->apiKeys->update(
      apiKeyID: 'apikey_01Rj2N8SVvo6BePZj99NhmiT',
      status: Status::INACTIVE,
      name: 'New Key Name',
  );

  echo "id: {$apiKey->id}\n";
  echo "name: {$apiKey->name}\n";
  echo "status: {$apiKey->status}\n";
  ```

  ```ruby Ruby
  client = Anthropic::Client.new

  api_key_id = "apikey_01Rj2N8SVvo6BePZj99NhmiT"
  api_key = client.organization.api_keys.update(
    api_key_id,
    status: :inactive,
    name: "New Key Name"
  )

  puts "id: #{api_key.id}"
  puts "name: #{api_key.name}"
  puts "status: #{api_key.status}"
  ```

  ```rust Rust
  use anthropic::{
      Client,
      types::organization::api_keys::{ApiKeyUpdateParams, ApiKeyUpdateStatus},
  };

  #[tokio::main]
  async fn main() -> anthropic::Result<()> {
      let client = Client::from_env()?;

      let params = ApiKeyUpdateParams::new("apikey_01Rj2N8SVvo6BePZj99NhmiT")
          .status(ApiKeyUpdateStatus::Inactive)
          .name("New Key Name");
      let api_key = client.organization().api_keys().update(params).await?;

      println!("id: {}", api_key.id);
      println!("name: {}", api_key.name);
      println!("status: {}", api_key.status);
      Ok(())
  }
  ```
</CodeGroup>

### Service accounts

Create and manage service accounts (`svac_...`), the non-human identities that [service account keys](https://platform.claude.com/docs/en/manage-claude/api-keys#key-types) and [Workload Identity Federation](https://platform.claude.com/docs/en/manage-claude/workload-identity-federation) tokens act as. These endpoints, like the federation-issuer and federation-rule endpoints, require an `org:admin` access token. See [Service accounts in Manage WIF with the Admin API](https://platform.claude.com/docs/en/manage-claude/wif-admin-api#service-accounts).

### Federation issuers

Register the OIDC identity providers (`fdis_...`) whose tokens may assert workload identity for your organization. See [Federation issuers in Manage WIF with the Admin API](https://platform.claude.com/docs/en/manage-claude/wif-admin-api#federation-issuers).

### Federation rules

Manage the rules (`fdrl_...`) that map issuer tokens to service accounts and scopes. See [Federation rules in Manage WIF with the Admin API](https://platform.claude.com/docs/en/manage-claude/wif-admin-api#federation-rules).

## Accessing organization info

The `/v1/organizations/me` endpoint returns the organization that your credential belongs to:

<CodeGroup>
  ```bash cURL
  curl "https://api.anthropic.com/v1/organizations/me" \
    -H "x-api-key: $ANTHROPIC_API_KEY" \
    -H "anthropic-version: 2026-10-21"
  ```

  ```bash CLI
  ant organization retrieve
  ```

  ```python Python
  client = anthropic.Anthropic()

  organization = client.organization.retrieve()

  print(f"id: {organization.id}")
  print(f"name: {organization.name}")
  ```

  ```typescript TypeScript
  const client = new Anthropic();

  const organization = await client.organization.retrieve();

  console.log(`id: ${organization.id}`);
  console.log(`name: ${organization.name}`);
  ```

  ```csharp C#
  AnthropicClient client = new();

  var organization = await client.Organization.Retrieve();

  Console.WriteLine($"id: {organization.ID}");
  Console.WriteLine($"name: {organization.Name}");
  ```

  ```go Go
  client := anthropic.NewClient()

  organization, err := client.Organization.Get(context.Background())
  if err != nil {
  	log.Fatal(err)
  }

  fmt.Printf("id: %s\n", organization.ID)
  fmt.Printf("name: %s\n", organization.Name)
  ```

  ```java Java
  AnthropicClient client = AnthropicOkHttpClient.fromEnv();

  var organization = client.organization().retrieve();

  IO.println("id: " + organization.id());
  IO.println("name: " + organization.name());
  ```

  ```php PHP
  $client = new Client();

  $organization = $client->organization->retrieve();

  echo "id: {$organization->id}\n";
  echo "name: {$organization->name}\n";
  ```

  ```ruby Ruby
  client = Anthropic::Client.new

  organization = client.organization.retrieve

  puts "id: #{organization.id}"
  puts "name: #{organization.name}"
  ```

  ```rust Rust
  let client = Client::from_env()?;

  let params = OrganizationRetrieveParams::new();
  let organization = client.organization().retrieve(params).await?;

  println!("id: {}", organization.id);
  println!("name: {}", organization.name);
  ```
</CodeGroup>

```json
{
  "id": "12345678-1234-5678-1234-567812345678",
  "type": "organization",
  "name": "Organization Name"
}
```

For parameter details and response schemas, see the [Organization Info API reference](https://platform.claude.com/docs/en/api/organization/retrieve).

## Usage and cost reports

Track your organization’s usage and costs with the [Usage and Cost Analytics API](https://platform.claude.com/docs/en/manage-claude/usage-cost-analytics-api). The [Usage and Cost API](https://platform.claude.com/docs/en/manage-claude/usage-cost-api) is the legacy API for this data.

## Claude Code analytics

Monitor developer productivity and Claude Code adoption with the [Claude Code Analytics API](https://platform.claude.com/docs/en/manage-claude/claude-code-analytics-api).

## Rate limits

Read the rate limits configured for your organization and its workspaces, and set workspace rate limits, with the [Rate Limits API](https://platform.claude.com/docs/en/manage-claude/rate-limits-api).

## Compliance API

Retrieve audit and activity data for your organization with the [Compliance API](https://platform.claude.com/docs/en/manage-claude/compliance-api). A Console Admin API key reaches only part of that API. To compare the key types, see [Which key do you need?](https://platform.claude.com/docs/en/manage-claude/compliance-api-access#which-key-do-you-need) on the Compliance API setup page.

## Organization webhooks

Register webhook endpoints for events about enforcement actions on your organization’s user profiles with [organization webhooks](https://platform.claude.com/docs/en/manage-claude/organization-webhooks).

## Best practices

* Use meaningful names and descriptions for workspaces and API keys
* Check that each request that removes access succeeds, because a failed one leaves the access in place
* Regularly audit member roles and permissions
* Archive unused workspaces and delete pending invites you no longer need
* Monitor API key usage, audit each key’s `expires_at` (see [Key expiration](https://platform.claude.com/docs/en/manage-claude/api-keys#key-expiration)), and rotate keys periodically

## Availability

The Admin API is available to Claude Console and Claude Enterprise organizations.

<Tip>
  The Admin API isn’t available to organizations on the claude.ai Team plan, and an individual Claude Console account can’t create an Admin API key.
</Tip>

If your company has a Claude Console organization, you can use the Admin API with that organization; see the [Admin API keys and tokens](https://platform.claude.com/docs/en/manage-claude/admin-api-keys) page. An individual Console account must first set up an organization on the [Organization settings](https://platform.claude.com/settings/organization) page (`platform.claude.com/settings/organization`) in the Claude Console.

Claude Enterprise (claude.ai) organizations call the Admin API with an Enterprise Admin API key created in claude.ai. From this page, only the members, invites, and [organization info](https://platform.claude.com/docs/en/manage-claude/admin-api#accessing-organization-info) endpoints apply to them. Outside this page, they can also call the following APIs and endpoints:

* The [Usage and Cost Analytics API](https://platform.claude.com/docs/en/manage-claude/usage-cost-analytics-api), which is in beta and takes a key with the `read:analytics` scope.
* Enterprise-only endpoints: groups, custom-role reads, [Claude Academy enrollments](https://platform.claude.com/docs/en/manage-claude/academy-enrollments), the [Spend Limits API](https://platform.claude.com/docs/en/manage-claude/spend-limits-api), and the [Plugins API](https://platform.claude.com/docs/en/manage-claude/plugins-api).
* The [Claude Tag API](https://platform.claude.com/docs/en/manage-claude/claude-tag-api), the [project tag endpoints](https://platform.claude.com/docs/en/manage-claude/project-tags), and the [Claude Code Managed Settings API](https://platform.claude.com/docs/en/api/beta/organization/claude_code/managed_settings), which are Enterprise-only and in beta.
* The [IP allowlist endpoints](https://platform.claude.com/docs/en/manage-claude/ip-allowlist-api), which are in beta and are also available to Claude Console organizations.

For members, invites, groups, and custom roles, see [User management](https://platform.claude.com/docs/en/manage-claude/user-management).

[Cloud platforms](https://platform.claude.com/docs/en/manage-claude/admin-api#cloud-platforms) lists the endpoints you can call on Claude Models on Google Cloud (Anthropic managed) and Claude Platform on AWS.

## Cloud platforms

On the following cloud platforms, send requests to the platform’s base URL. Use the platform’s credentials instead of the ones under [Admin API authentication](https://platform.claude.com/docs/en/manage-claude/admin-api#authentication).

On [Claude Platform on AWS](https://platform.claude.com/docs/en/build-with-claude/claude-platform-on-aws), only these Admin API endpoints are available:

* The workspace endpoints: create, get, list, update, and archive on `/v1/organizations/workspaces`.
* The external key endpoints, for [customer-managed encryption keys (CMEK)](https://platform.claude.com/docs/en/manage-claude/cmek-claude-platform-on-aws): register, get, list, update, and delete on `/v1/organizations/external_keys`. Attaching a key to a workspace validates it.
* The [telemetry destination endpoints](https://platform.claude.com/docs/en/api/claude-platform-on-aws-iam-actions#telemetry-destinations).
* The compliance settings endpoints, to read and change the [Compliance API](https://platform.claude.com/docs/en/manage-claude/compliance-api) setting: get and update on `/v1/organizations/compliance_settings`.
* The [Usage and Cost Analytics API](https://platform.claude.com/docs/en/manage-claude/usage-cost-analytics-api) endpoints, which are in beta: `/v1/organizations/analytics/usage` and `/v1/organizations/analytics/cost`.

For the base URL and credentials, see [Making requests on Claude Platform on AWS](https://platform.claude.com/docs/en/build-with-claude/claude-platform-on-aws#making-requests).

On [Claude Models on Google Cloud (Anthropic managed)](https://platform.claude.com/docs/en/build-with-claude/claude-models-on-google-cloud/anthropic-managed), use the organization-level base URL that [Making requests on Claude Models on Google Cloud (Anthropic managed)](https://platform.claude.com/docs/en/build-with-claude/claude-models-on-google-cloud/anthropic-managed#making-requests) describes. You can call these Admin API endpoints:

* The workspace endpoints: create, get, list, update, and archive on `/v1/organizations/workspaces`.
* The [external key endpoints](https://platform.claude.com/docs/en/api/claude-models-on-google-cloud-anthropic-managed-iam-permissions#encryption-keys), for CMEK: create, get, list, update, and delete on `/v1/organizations/external_keys`. To verify and attach a key, follow [Set up CMEK with Google Cloud KMS](https://platform.claude.com/docs/en/manage-claude/cmek-google-cloud-kms#register-the-key-with-anthropic).
* The [Usage and Cost Analytics API](https://platform.claude.com/docs/en/manage-claude/usage-cost-analytics-api) endpoints, which are in beta: `/v1/organizations/analytics/usage` and `/v1/organizations/analytics/cost`.
* The usage endpoint of the legacy [Usage and Cost API](https://platform.claude.com/docs/en/manage-claude/usage-cost-api): `/v1/organizations/usage_report/messages`.
* The [Rate Limits API](https://platform.claude.com/docs/en/manage-claude/rate-limits-api) endpoints that read limits: `GET /v1/organizations/rate_limits` and `GET /v1/organizations/workspaces/{workspace_id}/rate_limits`.
* The endpoints of the [telemetry destinations API](https://platform.claude.com/docs/en/api/beta/organization/telemetry_destinations), to [send OpenTelemetry traces](https://platform.claude.com/docs/en/manage-claude/opentelemetry/api#admin-api-and-cli) to your observability platform.

## FAQ

<AccordionGroup>
  <Accordion title="What permissions are needed to use the Admin API?">
    In a Claude Console organization, you need the admin organization role to create a Console Admin API key or sign in with the `org:admin` scope. For every credential the Admin API accepts and how roles apply to each one, see the [Admin API authentication](https://platform.claude.com/docs/en/manage-claude/admin-api#authentication) section. A Claude Enterprise organization uses an Enterprise Admin API key instead. See the [Admin API keys and tokens](https://platform.claude.com/docs/en/manage-claude/admin-api-keys) page.
  </Accordion>

  <Accordion title="Can the Admin API create API keys?">
    No. You create API keys in the Claude Console. The Admin API can only read, rename, and change the status of existing keys.
  </Accordion>

  <Accordion title="What happens to API keys when removing a user?">
    Behavior depends on the [key type](https://platform.claude.com/docs/en/manage-claude/api-keys#key-types).

    Personal keys stop working when their user is removed from the organization. Service account keys stop working if their service account is archived, but continue to work even if the user that created them is removed. Workspace API keys continue to work. In the [Claude Code workspace](https://platform.claude.com/docs/en/manage-claude/workspaces#claude-code-workspace), each key is bound to the member who created it and stops working when that member is removed.
  </Accordion>

  <Accordion title="Can organization admins be removed through the API?">
    In a Claude Console organization, yes, with the right credential. In a few organizations, the request returns a 400 error with any credential. See [Credentials for managing admins](https://platform.claude.com/docs/en/manage-claude/sensitive-actions#manage-admins). In a Claude Enterprise organization, no. Remove them in [claude.ai organization settings](https://claude.ai/admin-settings).
  </Accordion>

  <Accordion title="How long do organization invites last?">
    Invites expire after 21 days. The expiration period isn’t configurable.
  </Accordion>
</AccordionGroup>

For workspace-specific questions, see the [Workspaces FAQ](https://platform.claude.com/docs/en/manage-claude/workspaces#faq).