---
title: Organization webhooks
url: https://platform.claude.com/docs/en/manage-claude/organization-webhooks
description: Register webhook endpoints for events about your organization's user profiles, customer-managed encryption keys, and customer-owned storage, and respond to each event.
featureMetadata:
  status: beta
  betaHeader: webhooks-2026-10-07
  supportedPlatforms:
    Claude API: beta
---

An organization webhook endpoint is a URL where Anthropic sends events about your organization, such as an encryption key that stops working. Use this page to choose the events you need, register an endpoint, respond to each event, and catch up when an event doesn’t arrive. You manage endpoints with the Admin API under `/v1/organizations/webhooks`, or [in the Claude Console](https://platform.claude.com/docs/en/manage-claude/organization-webhooks#manage-endpoints) for some event types.

<Note>
  Delivery of the two [user profile events](https://platform.claude.com/docs/en/manage-claude/organization-webhooks#user-profile-events) isn’t live: Anthropic doesn’t send them. You can register endpoints for them and build your handler from the event format on this page.
</Note>

## Before you start

You need the following:

* An organization on the Claude API that has organization webhooks turned on. Without them, [requests return a `404`](https://platform.claude.com/docs/en/manage-claude/organization-webhooks#errors). The first case that fits your organization applies:

  * It has [HIPAA readiness](https://platform.claude.com/docs/en/manage-claude/api-and-data-retention#hipaa-readiness) enabled: it can’t use organization webhooks.
  * It can use [customer-managed encryption keys](https://platform.claude.com/docs/en/manage-claude/cmek): it has organization webhooks.
  * Any other organization, including one that has only [customer-owned storage](https://platform.claude.com/docs/en/manage-claude/enterprise-frontier-safeguards/customer-owned-storage): contact your Anthropic account team to request access.

* One of these credentials:

  * An [Admin API key](https://platform.claude.com/docs/en/manage-claude/admin-api-keys).
  * An [access token](https://platform.claude.com/docs/en/manage-claude/admin-api#oauth-bearer-token) with the `org:admin` scope.
  * A [personal or service account key](https://platform.claude.com/docs/en/manage-claude/api-keys#key-types) scoped to the organization.

With an Admin API key, you can make every request in [Manage endpoints](https://platform.claude.com/docs/en/manage-claude/organization-webhooks#manage-endpoints). An `org:admin` token scoped to a workspace other than your organization’s [default workspace](https://platform.claude.com/docs/en/manage-claude/workspaces#how-workspaces-work) can’t make any of them. With any other `org:admin` token, a personal key, or a service account key, the requests you can make depend on the account’s [organization role](https://platform.claude.com/docs/en/manage-claude/admin-api#organization-roles-and-permissions):

* To list or get webhook endpoints: `developer` or `admin`
* To create, update, or delete webhook endpoints, or to replace a signing secret: `admin`

## Event types

An endpoint receives the event types that you list in its [`enabled_events`](https://platform.claude.com/docs/en/manage-claude/organization-webhooks#endpoint-fields) when you [create or update it](https://platform.claude.com/docs/en/manage-claude/organization-webhooks#manage-endpoints). This page covers these groups of event types:

* [User profile events](https://platform.claude.com/docs/en/manage-claude/organization-webhooks#user-profile-events): Anthropic restricts or bans one of your [user profiles](https://platform.claude.com/docs/en/manage-claude/user-profiles), or the restriction or ban ends.
* [Encryption key events](https://platform.claude.com/docs/en/manage-claude/organization-webhooks#encryption-key-events): your key management service (KMS) keeps refusing one of your customer-managed encryption keys, or the key works again.
* [Customer-owned storage events](https://platform.claude.com/docs/en/manage-claude/organization-webhooks#customer-owned-storage-events): one of your buckets fails Anthropic’s daily check, or passes it again.

For other event types, see `enabled_events` in the [API reference for creating an endpoint](https://platform.claude.com/docs/en/api/beta/organization/webhooks/create).

## User profile events

The following event types are about [enforcement actions](https://platform.claude.com/docs/en/manage-claude/user-profiles#check-whether-anthropic-has-restricted-or-banned-a-profile) on user profiles. Anthropic doesn’t send them.

| Event | Trigger |
| ----- | ----- |
| `user_profile.enforcement_action_opened` | Anthropic opens an enforcement action on a user profile. |
| `user_profile.enforcement_action_resolved` | An enforcement action ends. Anthropic resolves it, or its `expires_at` time passes. |

Deleting a profile ends its open actions without a `user_profile.enforcement_action_resolved` event.

### Before your first event

In any request whose `anthropic-beta` header has `user-profiles-2026-09-04` or an earlier user profiles beta, responses leave out the `enforcement_status` and `enforcement_actions` fields. In such a request, the `enforcement_status[]` list filter returns a `400`. To get the fields, remove that beta from your requests.

If an enforcement action opened before Anthropic turned on event delivery for your organization, or before you registered your endpoint, you don’t get a `user_profile.enforcement_action_opened` event for it. The action still appears on the profile. To find these actions, [list your profiles](https://platform.claude.com/docs/en/api/user_profiles/list) with `enforcement_status[]=restricted` and `enforcement_status[]=banned`. A response might return fewer profiles than `limit`, or none, before the list ends, so keep requesting pages until `next_page` is `null`.

### What an event contains

User profile events carry IDs, not the action or the profile. `data.id` is the profile’s ID, and `data.enforcement_action_id` is the action’s ID, which starts with `enac_`:

```json
{
  "type": "event",
  "id": "whe_4f2a9c1e7b3d5a8f0e6c2b9d1a7f3e5c",
  "created_at": "2026-10-15T17:02:41Z",
  "data": {
    "type": "user_profile.enforcement_action_opened",
    "id": "uprof_011CZkZCu8hGbp5mYRQgUmz9",
    "enforcement_action_id": "enac_011CZkZEq4TnWb7xLfRgPm2v",
    "organization_id": "org_011CZkZBj9RsYd3wNcHvKq6t"
  }
}
```

To see what changed, [retrieve the profile](https://platform.claude.com/docs/en/api/user_profiles/retrieve) with `GET /v1/user_profiles/{id}` (python, ruby: `client.user_profiles.retrieve()`; typescript: `client.userProfiles.retrieve()`; go: `client.UserProfiles.Get()`; java: `client.userProfiles().retrieve()`; csharp: `client.UserProfiles.Retrieve()`; php: `$client->userProfiles->retrieve()`; cli: `ant user-profiles retrieve`; rust: `client.user_profiles().retrieve()`), using `data.id`. Its `enforcement_actions` list shows its open actions. Each action has a `type` (`restriction` or `ban`), an `id`, a `reason`, an `opened_at` time, and an `expires_at` time or `null`. `enforcement_status` summarizes them: `banned` while a ban is open, `restricted` while any other action is open, and `unrestricted` when none is. Treat any other value as `restricted`.

Anthropic sends an event only after the profile shows the change, so the profile you retrieve shows that change or a later one. Events might arrive late or out of order, so use the profile’s current state, not the order events arrive in. After `user_profile.enforcement_action_resolved`, the resolved action is no longer in the list. A `404` means the profile was deleted.

## Encryption key events

These events are about your organization’s [customer-managed encryption keys](https://platform.claude.com/docs/en/manage-claude/cmek) (CMEK). The Admin API calls such a key an external key, so the event types start with `external_key`:

| Event | Trigger |
| ----- | ----- |
| `external_key.failed` | Your KMS keeps refusing Anthropic’s use of a key, for example because someone disabled the key or removed Anthropic’s access to it. |
| `external_key.recovered` | After Anthropic sends `external_key.failed`, the key works again when Anthropic uses it. |

Only a real refusal starts these events. There’s no test event.

When a key fails or recovers, Anthropic usually also emails the members of your organization who can manage encryption keys. The failure email names workspaces that your KMS recently refused, but it might not list all of them.

The event names the key in `data.id`, which starts with `ekey_`:

```json
{
  "type": "event",
  "id": "whe_8c1d5e2a9f4b7036d1e8a5c2f9b40d73",
  "created_at": "2026-11-20T09:14:07.482913Z",
  "data": {
    "type": "external_key.failed",
    "id": "ekey_011CZkZFr7KpXc4nMgSvQh3w",
    "organization_id": "org_011CZkZBj9RsYd3wNcHvKq6t"
  }
}
```

* **Time:** `created_at` is when Anthropic first tried to send the event, not when the key failed or recovered. It can include fractional seconds.
* **Workspaces:** The event doesn’t name a workspace, because several can use one key.

### Respond to an encryption key event

After you return `2xx` for either event, [validate the key](https://platform.claude.com/docs/en/api/organization/external_keys/validate) with `POST /v1/organizations/external_keys/{external_key_id}/validate`. Use `data.id` as the ID, and an Admin API key or an `org:admin` token. What you do next depends on the `status` in the response:

* **`failure`, and the `error` message says to try again:** Do what it says, and validate again.
* **`failure`, with any other message:** Find the fix in [Troubleshoot CMEK](https://platform.claude.com/docs/en/manage-claude/cmek-troubleshooting).
* **`success`:** Check each workspace that uses the key, because validation tests one at most. Your KMS might refuse others, as with an [AWS key policy that lists workspaces](https://platform.claude.com/docs/en/manage-claude/cmek-aws-kms-workspaces).

To check the workspaces:

1. [List your workspaces](https://platform.claude.com/docs/en/api/organization/workspaces/list) with `include_default=true`.
2. Find those with the key’s ID in `external_key_id`.
3. Send a Messages API request in each one, with an API key that can act in that workspace.

| Result of the request | What it means for the workspace |
| ----- | ----- |
| [`cmek_key_disabled`](https://platform.claude.com/docs/en/manage-claude/cmek-troubleshooting#cmek-key-disabled) or [`cmek_key_network_blocked`](https://platform.claude.com/docs/en/manage-claude/cmek-troubleshooting#cmek-key-network-blocked) error | Your KMS refuses Anthropic. |
| [`cmek_key_unreachable`](https://platform.claude.com/docs/en/manage-claude/cmek-troubleshooting#cmek-key-unreachable) error | Anthropic can’t reach your KMS. |
| Success | The key works, or it stopped working less than an hour ago. |

[Requests can succeed for up to 1 hour](https://platform.claude.com/docs/en/manage-claude/cmek-key-lifecycle#what-each-action-does) after a key stops working, so if a request succeeds, send it again an hour after `external_key.failed`. An error can last a few minutes after a fix.

After a fix, repeat these checks. Don’t wait for `external_key.recovered`, which might not arrive.

### When encryption key events arrive

If each workspace that uses the key gets about one Messages API request a minute, the events usually arrive at these times. With less traffic, they take longer:

* **`external_key.failed`:** Within 30 minutes of someone disabling the key or removing Anthropic’s access to it. Requests might still succeed when it arrives.
* **`external_key.recovered`:** About 30 minutes after the key works again.

### When an encryption key event might not arrive

Don’t make these events your only signal. Also, alert on the three `cmek_key` errors from the Messages API, and [catch up on missed events](https://platform.claude.com/docs/en/manage-claude/organization-webhooks#catch-up-on-missed-events) at a regular interval.

In these cases, you might miss one or both events:

| Case | What you might miss |
| ----- | ----- |
| No request uses the key | `external_key.failed`, because Anthropic sees a refusal only when a request uses the key |
| No request uses the key within about a day of the last refusal | `external_key.recovered`, because Anthropic stops waiting for a success |
| Your KMS has an outage or times out | Both events, because an outage isn’t a refusal |
| Keys at several organizations start to fail at about the same time | Both events and the emails, because the cause might be Anthropic or a cloud provider |
| [Your default workspace’s encryption key](https://platform.claude.com/docs/en/manage-claude/organization-webhooks#if-your-default-workspace-uses-an-encryption-key) fails, and it encrypts your endpoint’s name, description, or signing secret | Every event until the key works again, including its own `external_key.failed` |

Because you can miss either event, you might receive `external_key.failed` twice in a row, or `external_key.recovered` with no `external_key.failed` before it.

## Customer-owned storage events

These events are about the buckets that you use as [customer-owned storage](https://platform.claude.com/docs/en/manage-claude/enterprise-frontier-safeguards/customer-owned-storage). The Admin API calls such a bucket External Storage, so the event types start with `external_storage`:

| Event | Trigger |
| ----- | ----- |
| `external_storage.failed` | A bucket fails [Anthropic’s daily check](https://platform.claude.com/docs/en/manage-claude/enterprise-frontier-safeguards/external-storage-manage#bucket-health). |
| `external_storage.recovered` | After Anthropic sends `external_storage.failed`, the bucket passes a check again. |

The check covers each bucket that a workspace uses for [Sealed Safety Data](https://platform.claude.com/docs/en/manage-claude/enterprise-frontier-safeguards/customer-owned-storage#what-is-stored). It also covers each bucket in the [`draining` status](https://platform.claude.com/docs/en/manage-claude/enterprise-frontier-safeguards/external-storage-manage?method=api#api-check), which workspaces have stopped using. Don’t rely on these events for a bucket that receives only Transcripts and Safety Cases.

Only the daily check starts these events. There’s no test event.

When a bucket fails or recovers, Anthropic usually also emails the members of your organization whose role lets them manage encryption keys, such as `admin`. You don’t need a key to get these emails.

To receive the events, your organization needs organization webhooks, as [Before you start](https://platform.claude.com/docs/en/manage-claude/organization-webhooks#before-you-begin) describes.

The event names the bucket in `data.id`, which starts with `estrg_`:

```json
{
  "type": "event",
  "id": "whe_2b7e9d4c1a6f8035e2d9b6c3a0f51e84",
  "created_at": "2026-12-02T06:41:19.305127Z",
  "data": {
    "type": "external_storage.failed",
    "id": "estrg_01SDCCSbTxrXDpWc1phhtcfK",
    "organization_id": "org_011CZkZBj9RsYd3wNcHvKq6t"
  }
}
```

* **Time:** `created_at` is when Anthropic first tried to send the event, not when the check ran. It can include fractional seconds.
* **Cause and workspaces:** The event doesn’t say why the bucket failed or which workspaces use it.

### Respond to a storage event

After you return `2xx` for either event, [get the bucket](https://platform.claude.com/docs/en/manage-claude/enterprise-frontier-safeguards/external-storage-manage?method=api#api-check) with `GET /v1/organizations/external_storage/{external_storage_id}`. Use `data.id` as the ID, and an Admin API key or an `org:admin` token. The requests in this section need the `anthropic-beta: efs-2026-10-01` header. For a Google Cloud Storage bucket, the same request and its statuses are in [Check your bucket’s status](https://platform.claude.com/docs/en/manage-claude/enterprise-frontier-safeguards/external-storage?bucket=gcs\&method=api#gcs-api-check).

The response isn’t a live test. `status.healthy` says whether the bucket passed the latest check that reached a result, and `status.last_checked_at` says when that check ran.

If `status.healthy` is `false`:

1. Tell your Anthropic account team at once, one time for each failure. Sealed Safety Data that doesn’t reach your bucket might be lost.
2. Follow [If your bucket stops working](https://platform.claude.com/docs/en/manage-claude/enterprise-frontier-safeguards/external-storage-manage#if-your-bucket-stops-working).
3. Get the bucket again about a day after `status.last_checked_at`. If `status.healthy` is still `false`, repeat from step 2.

`status.healthy` usually stays `false` until the next check passes. Don’t wait for `external_storage.recovered`, which might not arrive. If writes still work, look for a changed setting, such as [an added lifecycle rule](https://platform.claude.com/docs/en/manage-claude/enterprise-frontier-safeguards/external-storage-manage#what-removes-data), which also fails the check.

If `status.healthy` is `true` after a failure, tell your Anthropic account team that the bucket works again. They can then confirm whether Anthropic needs to recover data from the time it failed.

To see which workspaces a failure affects:

1. [List your workspaces](https://platform.claude.com/docs/en/api/organization/workspaces/list) with `include_default=true`.
2. Look for the bucket’s ID in the `external_storage_id` fields under [`inference_data_privacy`](https://platform.claude.com/docs/en/manage-claude/enterprise-frontier-safeguards/external-storage?method=api#api-attach).

### When storage events arrive

The check runs once a day, so an event can arrive a day or more after the change in your bucket:

* **`external_storage.failed`:** Usually about 15 minutes after the check that fails. While the bucket keeps failing, later checks don’t send it again.
* **`external_storage.recovered`:** Usually within minutes of the next daily check that passes.

### When a storage event might not arrive

Don’t make these events your only signal. Also, [watch for objects arriving in your bucket](https://platform.claude.com/docs/en/manage-claude/enterprise-frontier-safeguards/external-storage-manage#if-your-bucket-stops-working) while you send requests, and [catch up on missed events](https://platform.claude.com/docs/en/manage-claude/organization-webhooks#catch-up-on-missed-events) at a regular interval.

In these cases, you might miss one or both events:

| Case | What you might miss | `status.healthy` |
| ----- | ----- | ----- |
| Writes fail and work again between two checks | Both events | Unchanged |
| Only the IAM roles for Transcripts and Safety Cases fail | Both events | Might not change |
| The check reaches no result | Both events, until a check reaches a result | Unchanged |
| The bucket failed before you added these events to an endpoint | `external_storage.failed` | `false` |
| Buckets at several organizations, yours included, start failing on the same day | Both events and the emails | Usually `false` |
| [Your default workspace’s encryption key](https://platform.claude.com/docs/en/manage-claude/organization-webhooks#if-your-default-workspace-uses-an-encryption-key) fails, and it encrypts your endpoint’s name, description, or signing secret | Every event until the key works again | Up to date |

Two of these cases need a check of your own:

* **The IAM roles for Transcripts and Safety Cases:** The daily check can pass while they fail, so watch for those objects in your bucket.
* **A check that reaches no result:** `status.last_checked_at` stops moving. A removed or changed IAM role can cause this, so check the roles that give Anthropic access.

Because you can miss either event, you might receive `external_storage.failed` twice in a row, or `external_storage.recovered` with no `external_storage.failed` before it.

## Endpoint fields

An organization webhook endpoint has these fields:

| Field | Type | Description |
| ----- | ----- | ----- |
| `id` | string | The endpoint’s ID, which starts with `wep_`. Set by Anthropic. |
| `url` | string | Where Anthropic sends events. Must be HTTPS on port 443, with a public domain name, not an IP address. Two enabled organization webhook endpoints in your organization can’t share a URL. |
| `enabled_events` | array of strings | The [event types](https://platform.claude.com/docs/en/manage-claude/organization-webhooks#event-types) this endpoint receives. A create request must list at least one. |
| `name` | string | An optional label for your own use. |
| `description` | string | An optional description for your own use. |
| `state` | string | `enabled` or `disabled`. |
| `disabled_reason` | string | Why Anthropic disabled the endpoint. Empty otherwise. |
| `created_at` | string | When the endpoint was created. Set by Anthropic. |
| `updated_at` | string | When the endpoint last changed. Set by Anthropic. |
| `signing_secret` | string | A `whsec_`-prefixed secret, created with the endpoint. Only the responses that create the endpoint or replace the secret include it, so store it securely. |

```json
{
  "id": "wep_011CZkZDf8HnUq2mTxRbVn4s",
  "url": "https://example.com/anthropic-webhooks",
  "name": "Enforcement actions",
  "description": "",
  "enabled_events": [
    "user_profile.enforcement_action_opened",
    "user_profile.enforcement_action_resolved"
  ],
  "state": "enabled",
  "disabled_reason": "",
  "created_at": "2026-10-20T19:00:00Z",
  "updated_at": "2026-10-20T19:00:00Z"
}
```

An organization can have up to 32 organization webhook endpoints. Disabled webhook endpoints still count toward this total.

## Deliveries

Deliveries follow the [Standard Webhooks](https://www.standardwebhooks.com/) specification. Each one carries the `webhook-id`, `webhook-timestamp`, and `webhook-signature` headers. Before you trust an event, verify its signature with the endpoint’s signing secret, using any Standard Webhooks library.

Return any `2xx` status within 5 seconds, and do slow work afterward. Any other response, or no response, counts as a failed attempt.

* **Duplicates:** An endpoint might receive the same event more than once, with the same event `id` (the same value as the `webhook-id` header). Deduplicate on it.

* **Retries:** If a delivery fails, Anthropic retries it a few times over the next few minutes. If every attempt fails, Anthropic drops the event, so even a short outage of your endpoint can lose events.

* **Automatic disabling:** Anthropic disables an endpoint when:

  * It returns a redirect (`3xx`).
  * Its URL resolves to a non-public IP address.
  * Its deliveries keep failing.

  Anthropic skips events for a disabled endpoint and doesn’t send them later.

### Catch up on missed events

Anthropic doesn’t tell you when it drops an event, disables an endpoint, or skips an event for a disabled endpoint. Catch up at a regular interval, such as once a day, and at these times:

* When you first add event types to an endpoint
* After an outage of your endpoint
* After you turn an endpoint back on

Each time, check that your endpoint’s `state` is `enabled`. Then, check the resources behind each group of events that you use:

* **User profiles:** List your profiles by enforcement status, as in [Before your first event](https://platform.claude.com/docs/en/manage-claude/organization-webhooks#before-your-first-event). A profile that’s missing from those lists has no open action.

* **Encryption keys:** [List your keys](https://platform.claude.com/docs/en/api/organization/external_keys/list), and [validate each one](https://platform.claude.com/docs/en/manage-claude/organization-webhooks#respond-to-an-encryption-key-event). If you received no event for the key, a `success` needs no more checks unless Messages API requests fail.

* **Customer-owned storage:** [List your buckets](https://platform.claude.com/docs/en/manage-claude/enterprise-frontier-safeguards/external-storage-manage?method=api#api-check), and look at each bucket that the daily check covers:

  * If `status.healthy` is `false`, follow [Respond to a storage event](https://platform.claude.com/docs/en/manage-claude/organization-webhooks#respond-to-a-storage-event).
  * If `status.last_checked_at` is more than 2 days old, tell your Anthropic account team.

## Manage endpoints

With the Admin API, you can make these requests:

| Task | Request |
| ----- | ----- |
| List your organization’s endpoints | [`GET /v1/organizations/webhooks`](https://platform.claude.com/docs/en/api/beta/organization/webhooks/list) |
| Create an endpoint | [`POST /v1/organizations/webhooks`](https://platform.claude.com/docs/en/api/beta/organization/webhooks/create) |
| Get one endpoint | [`GET /v1/organizations/webhooks/{webhook_endpoint_id}`](https://platform.claude.com/docs/en/api/beta/organization/webhooks/retrieve) |
| Update an endpoint’s `url`, `name`, `description`, `enabled_events`, or `state` | [`POST /v1/organizations/webhooks/{webhook_endpoint_id}`](https://platform.claude.com/docs/en/api/beta/organization/webhooks/update) |
| Delete an endpoint | [`DELETE /v1/organizations/webhooks/{webhook_endpoint_id}`](https://platform.claude.com/docs/en/api/beta/organization/webhooks/delete) |
| Replace the signing secret | [`POST /v1/organizations/webhooks/{webhook_endpoint_id}/regenerate_signing_secret`](https://platform.claude.com/docs/en/api/beta/organization/webhooks/regenerate_signing_secret) |

In an update, `enabled_events` replaces the endpoint’s whole list of event types. An empty list doesn’t clear the list: the endpoint keeps the event types it had. To stop deliveries, send `"state": "disabled"` or delete the endpoint.

To turn an endpoint back on, including after Anthropic disabled it, send `"state": "enabled"` in an update request.

When you replace the signing secret, the old secret stops working at once. Deliveries from then on, including retries of earlier events, are signed with the new secret, so update your receiver right away.

Send the `anthropic-beta: webhooks-2026-10-07` header with every request. The SDK and the CLI send it for you. This example lists your organization’s endpoints, using an Admin API key from `ANTHROPIC_API_KEY`.

<CodeGroup>
  ```bash cURL
  curl "https://api.anthropic.com/v1/organizations/webhooks" \
    -H "x-api-key: $ANTHROPIC_API_KEY" \
    -H "anthropic-version: 2026-10-21" \
    -H "anthropic-beta: webhooks-2026-10-07"
  ```

  ```bash CLI
  ant beta:organization:webhooks list
  ```

  ```python Python
  client = anthropic.Anthropic()

  endpoints = client.beta.organization.webhooks.list()

  for endpoint in endpoints:
      print(f"{endpoint.id}: {endpoint.url} ({endpoint.state})")
  ```

  ```typescript TypeScript
  const client = new Anthropic();

  const endpoints = await client.beta.organization.webhooks.list();

  for await (const endpoint of endpoints) {
    console.log(`${endpoint.id}: ${endpoint.url} (${endpoint.state})`);
  }
  ```

  ```csharp C#
  AnthropicClient client = new();

  var page = await client.Beta.Organization.Webhooks.List();

  await foreach (var endpoint in page.Paginate())
  {
      Console.WriteLine($"{endpoint.ID}: {endpoint.Url} ({endpoint.State.Raw()})");
  }
  ```

  ```go Go
  client := anthropic.NewClient()

  endpoints := client.Beta.Organization.Webhooks.ListAutoPaging(context.Background(), anthropic.BetaOrganizationWebhookListParams{})

  for endpoints.Next() {
  	endpoint := endpoints.Current()
  	fmt.Printf("%s: %s (%s)\n", endpoint.ID, endpoint.URL, endpoint.State)
  }
  if err := endpoints.Err(); err != nil {
  	log.Fatal(err)
  }
  ```

  ```java Java
  AnthropicClient client = AnthropicOkHttpClient.fromEnv();

  var endpoints = client.beta().organization().webhooks().list();

  for (var endpoint : endpoints.autoPager()) {
      IO.println(endpoint.id() + ": " + endpoint.url() + " (" + endpoint.state().asString() + ")");
  }
  ```

  ```php PHP
  $client = new Client();

  $endpoints = $client->beta->organization->webhooks->list();

  foreach ($endpoints->pagingEachItem() as $endpoint) {
      echo "{$endpoint->id}: {$endpoint->url} ({$endpoint->state})\n";
  }
  ```

  ```ruby Ruby
  client = Anthropic::Client.new

  endpoints = client.beta.organization.webhooks.list

  endpoints.auto_paging_each do |endpoint|
    puts "#{endpoint.id}: #{endpoint.url} (#{endpoint.state})"
  end
  ```

  ```rust Rust
  // cargo add anthropic --features admin
  let client = Client::from_env()?;

  let webhooks = client.beta().organization().webhooks();
  let params = WebhookListParams::new();
  let mut endpoints = webhooks.list(params).auto_pager();

  while let Some(endpoint) = endpoints.try_next().await? {
      println!("{}: {} ({})", endpoint.id, endpoint.url, endpoint.state);
  }
  ```
</CodeGroup>

With no endpoints, the API returns an empty list:

```json
{
  "data": [],
  "has_more": false
}
```

A list returns up to 20 endpoints by default. Set `limit` to get up to 100. If `has_more` is `true`, pass the response’s `last_id` as `after_id` to get the next page.

This example creates an endpoint for the two user profile events, which Anthropic doesn’t send. To receive other events, such as `external_key.failed` and `external_key.recovered`, list their types in `enabled_events` instead:

<CodeGroup>
  ```bash cURL
  curl "https://api.anthropic.com/v1/organizations/webhooks" \
    -H "x-api-key: $ANTHROPIC_API_KEY" \
    -H "anthropic-version: 2026-10-21" \
    -H "anthropic-beta: webhooks-2026-10-07" \
    -H "content-type: application/json" \
    -d '{
      "url": "https://example.com/anthropic-webhooks",
      "name": "Enforcement actions",
      "enabled_events": [
        "user_profile.enforcement_action_opened",
        "user_profile.enforcement_action_resolved"
      ]
    }'
  ```

  ```bash CLI
  ant beta:organization:webhooks create \
    --url https://example.com/anthropic-webhooks \
    --name "Enforcement actions" \
    --enabled-event user_profile.enforcement_action_opened \
    --enabled-event user_profile.enforcement_action_resolved
  ```

  ```python Python
  client = anthropic.Anthropic()

  endpoint = client.beta.organization.webhooks.create(
      url="https://example.com/anthropic-webhooks",
      name="Enforcement actions",
      enabled_events=[
          "user_profile.enforcement_action_opened",
          "user_profile.enforcement_action_resolved",
      ],
  )

  print(endpoint.id)
  ```

  ```typescript TypeScript
  const client = new Anthropic();

  const endpoint = await client.beta.organization.webhooks.create({
    url: "https://example.com/anthropic-webhooks",
    name: "Enforcement actions",
    enabled_events: [
      "user_profile.enforcement_action_opened",
      "user_profile.enforcement_action_resolved"
    ]
  });

  console.log(endpoint.id);
  ```

  ```csharp C#
  using Anthropic.Models.Beta.Organization.Webhooks;

  AnthropicClient client = new();

  var endpoint = await client.Beta.Organization.Webhooks.Create(new WebhookCreateParams
  {
      UrlValue = "https://example.com/anthropic-webhooks",
      Name = "Enforcement actions",
      EnabledEvents =
      [
          EnabledEvent.UserProfileEnforcementActionOpened,
          EnabledEvent.UserProfileEnforcementActionResolved,
      ],
  });

  Console.WriteLine(endpoint.ID);
  ```

  ```go Go
  client := anthropic.NewClient()

  endpoint, err := client.Beta.Organization.Webhooks.New(context.Background(), anthropic.BetaOrganizationWebhookNewParams{
  	URL:  "https://example.com/anthropic-webhooks",
  	Name: anthropic.String("Enforcement actions"),
  	EnabledEvents: []string{
  		"user_profile.enforcement_action_opened",
  		"user_profile.enforcement_action_resolved",
  	},
  })
  if err != nil {
  	log.Fatal(err)
  }

  fmt.Println(endpoint.ID)
  ```

  ```java Java
  import com.anthropic.models.beta.organization.webhooks.WebhookCreateParams;

  void main() {
      AnthropicClient client = AnthropicOkHttpClient.fromEnv();

      var params = WebhookCreateParams.builder()
          .url("https://example.com/anthropic-webhooks")
          .name("Enforcement actions")
          .addEnabledEvent(WebhookCreateParams.EnabledEvent.USER_PROFILE_ENFORCEMENT_ACTION_OPENED)
          .addEnabledEvent(WebhookCreateParams.EnabledEvent.USER_PROFILE_ENFORCEMENT_ACTION_RESOLVED)
          .build();

      var endpoint = client.beta().organization().webhooks().create(params);

      IO.println(endpoint.id());
  }
  ```

  ```php PHP
  $client = new Client();

  $endpoint = $client->beta->organization->webhooks->create(
      url: 'https://example.com/anthropic-webhooks',
      name: 'Enforcement actions',
      enabledEvents: [
          'user_profile.enforcement_action_opened',
          'user_profile.enforcement_action_resolved',
      ],
  );

  echo $endpoint->id, "\n";
  ```

  ```ruby Ruby
  client = Anthropic::Client.new

  endpoint = client.beta.organization.webhooks.create(
    url: "https://example.com/anthropic-webhooks",
    name: "Enforcement actions",
    enabled_events: [
      "user_profile.enforcement_action_opened",
      "user_profile.enforcement_action_resolved"
    ]
  )

  puts endpoint.id
  ```

  ```rust Rust
  use anthropic::{
      Client,
      types::beta::organization::webhooks::{WebhookCreateEnabledEvent, WebhookCreateParams},
  };

  #[tokio::main]
  async fn main() -> anthropic::Result<()> {
      let client = Client::from_env()?;

      let params = WebhookCreateParams::builder()
          .url("https://example.com/anthropic-webhooks")
          .name("Enforcement actions")
          .enabled_events([
              WebhookCreateEnabledEvent::UserProfileEnforcementActionOpened,
              WebhookCreateEnabledEvent::UserProfileEnforcementActionResolved,
          ])
          .build();
      let webhooks = client.beta().organization().webhooks();
      let endpoint = webhooks.create(params).await?;

      println!("{}", endpoint.id);
      Ok(())
  }
  ```
</CodeGroup>

The response is the new endpoint, as shown in [Endpoint fields](https://platform.claude.com/docs/en/manage-claude/organization-webhooks#endpoint-fields), plus its `signing_secret`.

If you have the `admin` organization role, you can instead manage endpoints for encryption key events and customer-owned storage events in the Claude Console. Use the **Organization** tab of the [Webhooks](https://platform.claude.com/settings/webhooks) page, which shows the signing secret once, when you create an endpoint or replace its secret.

## If your default workspace uses an encryption key

Anthropic stores your organization’s endpoints in your [default workspace](https://platform.claude.com/docs/en/manage-claude/workspaces#how-workspaces-work). If that workspace uses a [customer-managed encryption key](https://platform.claude.com/docs/en/manage-claude/cmek), Anthropic encrypts these values with the key:

| Value | Requests that encrypt it |
| ----- | ----- |
| `name` and `description` | Create the endpoint, or send any update to it |
| Signing secret | Create the endpoint, or replace the secret |

Anthropic doesn’t encrypt other fields, such as `url`, with your key.

On an endpoint created before [your key takes effect](https://platform.claude.com/docs/en/manage-claude/cmek-how-it-works#when-your-key-takes-effect), each value stays under Anthropic’s key until one of those requests encrypts it. No field shows which key protects a value. To move an endpoint’s values under your key, update the endpoint and replace its secret.

Once your key encrypts any value of an endpoint, the endpoint depends on the key. While Anthropic can’t use the key, deliveries and requests that need it fail. Requests usually return a `500` error:

| What fails | For which endpoints |
| ----- | ----- |
| Deliveries of every event type | Those that depend on the key |
| Get and delete requests | Those that depend on the key |
| List requests | All, if any endpoint depends on the key |
| Create, update, and replace-secret requests | Usually all |

Anthropic drops the events that it can’t deliver, and doesn’t send them later. The endpoints stay enabled, and deliveries resume once Anthropic can use the key. Then, [catch up on missed events](https://platform.claude.com/docs/en/manage-claude/organization-webhooks#catch-up-on-missed-events).

If you delete the key in your KMS, all of these failures are permanent, and you can’t create another endpoint. For what else stops Anthropic from using a key, see [What happens when you rotate, disable, or delete your encryption key](https://platform.claude.com/docs/en/manage-claude/cmek-key-lifecycle).

## Errors

A request returns a `400` if:

* Its `url` doesn’t meet the rules in [Endpoint fields](https://platform.claude.com/docs/en/manage-claude/organization-webhooks#endpoint-fields), or a create request lists no event types. The error message says what’s wrong.
* Your organization has no default workspace.
* It would give your organization more than 32 organization webhook endpoints.
* Its `enabled_events` includes an event type that organization webhook endpoints don’t accept. The error message lists the accepted types.

A request returns a `403` if your account’s role doesn’t include the permission the request needs. The error names that permission.

A request returns a `404` if:

* It doesn’t send the `anthropic-beta: webhooks-2026-10-07` header.
* Anthropic hasn’t turned on organization webhooks for your organization.
* Your organization has HIPAA readiness enabled.
* It uses a kind of credential these requests don’t accept.
* Its `webhook_endpoint_id` doesn’t match an endpoint in your organization.

A request returns a `409` if:

* It would make two enabled organization webhook endpoints share a URL.
* Another request changed your organization’s endpoints at the same time. Retry the request.