---
title: User management
url: https://platform.claude.com/docs/en/manage-claude/user-management
description: "Manage the people in your Claude Enterprise organization with the Admin API: list members and change roles, send and withdraw invites, manage groups, and read custom roles."
---

This page covers managing the people in your **Claude Enterprise** (claude.ai) organization programmatically, using the [Admin API endpoints](https://platform.claude.com/docs/en/api/beta/organization):

* List members and look them up by email address
* Change a member’s role
* Remove members or sign them out everywhere without removing them (in beta)
* Send and withdraw invites
* Manage your enterprise’s groups and their membership
* Read your organization’s custom roles

For Claude Console (Claude Platform) organizations, see the [Admin API](https://platform.claude.com/docs/en/manage-claude/admin-api) page.

## Which endpoints can your organization use?

The Admin API is a single set of endpoints under `https://api.anthropic.com/v1/organizations/`. Claude Console and Claude Enterprise organizations authenticate with different [Admin API keys](https://platform.claude.com/docs/en/manage-claude/admin-api-keys) and each have access to a different subset of the endpoints:

| Endpoints | Claude Console (Claude Platform) | Claude Enterprise (claude.ai) |
| ----- | ----- | ----- |
| [Members](https://platform.claude.com/docs/en/manage-claude/user-management#members) and [invites](https://platform.claude.com/docs/en/manage-claude/user-management#invites) | Available (see the [Admin API](https://platform.claude.com/docs/en/manage-claude/admin-api) page) | Available (this page) |
| [Groups](https://platform.claude.com/docs/en/manage-claude/user-management#groups) | Not available | Available (this page) |
| [Custom roles](https://platform.claude.com/docs/en/manage-claude/user-management#custom-roles) | Not available | Available, read-only (this page) |
| [Plugins](https://platform.claude.com/docs/en/manage-claude/plugins-api), [project tags](https://platform.claude.com/docs/en/manage-claude/project-tags), and [Claude Tag](https://platform.claude.com/docs/en/manage-claude/claude-tag-api) | Not available | Available. Project tags and Claude Tag are in beta. |
| [Claude Academy enrollments](https://platform.claude.com/docs/en/manage-claude/academy-enrollments) | Not available | Available, except to organizations with HIPAA readiness enabled |
| [IP allowlist](https://platform.claude.com/docs/en/manage-claude/ip-allowlist-api) | Available in beta | Available in beta |
| [Spend limits](https://platform.claude.com/docs/en/manage-claude/spend-limits-api) | Not available | Available |
| Usage and cost reports | Available through the [Usage and Cost Analytics API](https://platform.claude.com/docs/en/manage-claude/usage-cost-analytics-api) | Available through the [Usage and Cost Analytics API](https://platform.claude.com/docs/en/manage-claude/usage-cost-analytics-api) and the [Claude Enterprise Analytics API](https://platform.claude.com/docs/en/manage-claude/analytics-api#get-access-to-the-claude-enterprise-analytics-api) |
| [Workspaces](https://platform.claude.com/docs/en/manage-claude/workspaces), [API keys](https://platform.claude.com/docs/en/manage-claude/admin-api#api-keys), [rate limits](https://platform.claude.com/docs/en/manage-claude/rate-limits-api), and the other endpoints on the [Admin API](https://platform.claude.com/docs/en/manage-claude/admin-api) page | Available | Not available |

Members and invites are the same endpoints for both organization types; this page documents their Claude Enterprise behavior, including the Claude Enterprise [organization roles](https://platform.claude.com/docs/en/manage-claude/user-management#organization-roles). The group and custom-role endpoints exist only for Claude Enterprise.

<Check>
  **Enterprise Admin API key required**

  For a Claude Enterprise organization, these endpoints require an Enterprise Admin API key with the scope that matches the request.
</Check>

The scope depends on the endpoint:

* Member and invite `GET` endpoints need `read:members`, and custom-role endpoints accept it.
* Member and invite `POST` and `DELETE` endpoints need `write:members`.
* Group `GET` endpoints need `read:rbac_groups`.
* Group `POST` and `DELETE` endpoints need `write:rbac_groups`.

A key with the read-only `read:org_audit` scope can also call every `GET` endpoint on this page. See [Across several APIs](https://platform.claude.com/docs/en/manage-claude/enterprise-admin-api-key-scopes#across-several-apis) on the Enterprise Admin API key scopes page.

For where to create the key, see [Create a key for a Claude Enterprise organization](https://platform.claude.com/docs/en/manage-claude/admin-api-keys#create-a-key-for-a-claude-enterprise-organization) on the Admin API keys and tokens page. For what each scope allows, see [Enterprise Admin API key scopes](https://platform.claude.com/docs/en/manage-claude/enterprise-admin-api-key-scopes#admin-api-user-management). In a cURL request, pass the key in the `x-api-key` header, together with the `anthropic-version` header ([API versions](https://platform.claude.com/docs/en/api/versioning)).

## Overview

This page covers five resources:

| Resource | Endpoints | Use for |
| ----- | ----- | ----- |
| **Members** | `GET /v1/organizations/users`<br />`GET /v1/organizations/users/{user_id}`<br />`POST /v1/organizations/users/{user_id}`<br />`DELETE /v1/organizations/users/{user_id}`<br />`POST /v1/organizations/users/{user_id}/sign_out` (beta) | List the organization’s members or look one up by email; change a member’s role; remove a member; sign a member out everywhere. |
| **Invites** | `POST /v1/organizations/invites`<br />`GET /v1/organizations/invites`<br />`GET /v1/organizations/invites/{invite_id}`<br />`DELETE /v1/organizations/invites/{invite_id}` | Invite a person to the organization, track the invitation’s status, and withdraw it before it is accepted. |
| **Groups** | `GET /v1/organizations/rbac_groups`<br />`GET /v1/organizations/rbac_groups/{rbac_group_id}`<br />`POST /v1/organizations/rbac_groups`<br />`POST /v1/organizations/rbac_groups/{rbac_group_id}`<br />`DELETE /v1/organizations/rbac_groups/{rbac_group_id}` | Read your enterprise’s groups and the custom roles attached to each; create, rename, and delete groups. |
| **Group members** | `GET /v1/organizations/rbac_groups/{rbac_group_id}/members`<br />`POST /v1/organizations/rbac_groups/{rbac_group_id}/members`<br />`DELETE /v1/organizations/rbac_groups/{rbac_group_id}/members/{user_id}` | Read a group’s members; add and remove members. |
| **Custom roles** | `GET /v1/organizations/rbac_roles`<br />`GET /v1/organizations/rbac_roles/{rbac_role_id}`<br />`GET /v1/organizations/rbac_roles/{rbac_role_id}/permissions` | Read your organization’s custom roles and the permissions each role grants. |

Custom roles and their group attachments are managed in [claude.ai organization settings](https://claude.ai/admin-settings); the API reads them but cannot change them.

## Quick start

Set the `ANTHROPIC_API_KEY` environment variable to your Admin API key. The examples on this page read the key from it. The SDK and the [`ant` CLI](https://platform.claude.com/docs/en/cli-sdks-libraries/cli/quickstart) send the key and the `anthropic-version` header for you.

List the organization’s members, newest first:

<CodeGroup>
  ```bash cURL
  curl "https://api.anthropic.com/v1/organizations/users?limit=20" \
    -H "x-api-key: $ANTHROPIC_API_KEY" \
    -H "anthropic-version: 2026-10-21"
  ```

  ```bash CLI
  ant organization:users list --limit 20
  ```

  ```python Python
  client = anthropic.Anthropic()

  users = client.organization.users.list(limit=20)

  for user in users:
      print(f"{user.id}: {user.email} ({user.role})")
  ```

  ```typescript TypeScript
  const client = new Anthropic();

  const users = await client.organization.users.list({ limit: 20 });

  for await (const user of users) {
    console.log(`${user.id}: ${user.email} (${user.role})`);
  }
  ```

  ```csharp C#
  AnthropicClient client = new();

  var page = await client.Organization.Users.List(new() { Limit = 20 });

  await foreach (var user in page.Paginate())
  {
      Console.WriteLine($"{user.ID}: {user.Email} ({user.Role.Raw()})");
  }
  ```

  ```go Go
  client := anthropic.NewClient()

  users := client.Organization.Users.ListAutoPaging(context.Background(), anthropic.OrganizationUserListParams{
  	Limit: anthropic.Int(20),
  })

  for users.Next() {
  	user := users.Current()
  	fmt.Printf("%s: %s (%s)\n", user.ID, user.Email, user.Role)
  }
  if err := users.Err(); err != nil {
  	log.Fatal(err)
  }
  ```

  ```java Java
  import com.anthropic.models.organization.users.UserListParams;

  void main() {
      AnthropicClient client = AnthropicOkHttpClient.fromEnv();

      var params = UserListParams.builder()
          .limit(20)
          .build();
      var users = client.organization().users().list(params);

      for (var user : users.autoPager()) {
          IO.println(user.id() + ": " + user.email() + " (" + user.role().asString() + ")");
      }
  }
  ```

  ```php PHP
  $client = new Client();

  $users = $client->organization->users->list(limit: 20);

  foreach ($users->pagingEachItem() as $user) {
      echo "{$user->id}: {$user->email} ({$user->role})\n";
  }
  ```

  ```ruby Ruby
  client = Anthropic::Client.new

  users = client.organization.users.list(limit: 20)

  users.auto_paging_each do |user|
    puts "#{user.id}: #{user.email} (#{user.role})"
  end
  ```

  ```rust Rust
  // cargo add anthropic --features admin
  let client = Client::from_env()?;

  let params = UserListParams::new().limit(20);
  let mut users = client.organization().users().list(params).auto_pager();

  while let Some(user) = users.try_next().await? {
      println!("{}: {} ({})", user.id, user.email, user.role);
  }
  ```
</CodeGroup>

```json
{
  "data": [
    {
      "type": "user",
      "id": "user_01AbCdEfGhIjKlMnOpQrSt",
      "email": "jane@example.com",
      "name": "Jane Smith",
      "role": "user",
      "added_at": "2026-06-12T09:14:03Z"
    }
  ],
  "has_more": false,
  "first_id": "user_01AbCdEfGhIjKlMnOpQrSt",
  "last_id": "user_01AbCdEfGhIjKlMnOpQrSt"
}
```

## Key concepts

### Organization roles

Every member has exactly one organization role. Reads return the member’s role as one of five values:

| Role | Meaning |
| ----- | ----- |
| `user` | A standard member. |
| `managed` | A member whose permissions are granted through the custom roles attached to their groups. |
| `owner` | An organization owner. |
| `membership_admin` | A member who can manage the organization’s members. |
| `primary_owner` | The organization’s primary owner. There is exactly one. |

The API can assign only the `user` and `managed` roles, on invite creation and on role updates. Assigning `managed` requires the `write:rbac_groups` scope in addition to `write:members`, because a managed member’s permissions come from the custom roles attached to their groups. The administrative roles (`owner`, `membership_admin`, and `primary_owner`) are assigned in claude.ai organization settings, and members holding them cannot be modified or removed through this API.

### Members and invites

A person becomes a member by accepting an invite (or through your organization’s single sign-on, where configured). Creating an invite sends an invitation email; the invite then reads as `pending` until the recipient accepts (`accepted`) or its server-assigned `expires_at` passes (`expired`). Only a `pending` invite can be withdrawn. To change a pending invitation’s email address or role, withdraw it and create a new one.

If your organization’s plan draws members from a finite pool of purchased seats, a pending invite consumes a seat. The create-invite endpoint does not take a seat or tier parameter: the seat is assigned automatically from the lowest tier that has availability. Creating an invite when no seat is free fails with a 400 error rather than purchasing a seat. Withdrawing the invite, letting it expire, or removing the member later returns the seat to the pool.

### Groups and roles

Groups connect members to custom roles (role-based access control, the `rbac` in the endpoint paths and scope names). Groups belong to your parent organization and every organization under it, not to a single organization. A key for one organization can hold the group scopes (`read:rbac_groups` and `write:rbac_groups`) and reaches the groups available to that organization. A key that works across all organizations reaches every group. Each group carries a `source_type`: `direct` for groups created in claude.ai, `scim` for groups provisioned by your identity provider. A group’s `role_ids` field lists the IDs of the custom roles attached to it. Resolve them to names and permissions with the [custom role endpoints](https://platform.claude.com/docs/en/manage-claude/user-management#custom-roles). Each organization has its own role catalog, but groups are shared across your parent organization. So fetching a role that belongs to a different organization under your parent organization returns 404 for your key. The `role_ids` field is `null` (rather than `[]`) when role data was temporarily unavailable, so retry to distinguish a degraded read from a group with no roles.

## Versioning

Send the `anthropic-version` header on every request; see [API versions](https://platform.claude.com/docs/en/api/versioning) for the available versions.

## Rate limits

Admin API endpoints share one limit of **100 requests per minute** for each organization; invite creation has its own limit of **1,200 requests per hour** instead. Requests over a limit return **429 Too Many Requests**.

## Pagination

Member and invite lists use ID-based pagination: pass `limit` (default 20, maximum 1,000) plus at most one of `before_id` or `after_id`, and page using the `first_id` and `last_id` fields of each response until `has_more` is `false`. Group and custom-role lists use an **opaque cursor** instead: pass the response’s `next_page` value unchanged as the `page` parameter on the next request, until `next_page` is `null`.

When you iterate over the results, the SDK fetches more pages for you, so `limit` sets the page size, not the total. In the CLI, `--limit` sets the total number of results for member and invite lists. For group and role lists, it sets the page size.

## Error responses

Error responses follow the standard shape documented in [Claude API errors](https://platform.claude.com/docs/en/api/errors).

## Members

### List members

`GET /v1/organizations/users` returns the organization’s members, most recently added first. Filter by `email` to look up a specific member; the match is case-insensitive and tolerates common variants of the same address (for example, `jane+hiring@example.com` matches `jane@example.com`). Requires the `read:members` scope.

For complete parameter details and response schemas, see [List users](https://platform.claude.com/docs/en/api/organization/users/list) in the API reference.

<CodeGroup>
  ```bash cURL
  curl "https://api.anthropic.com/v1/organizations/users?email=jane@example.com" \
    -H "x-api-key: $ANTHROPIC_API_KEY" \
    -H "anthropic-version: 2026-10-21"
  ```

  ```bash CLI
  ant organization:users list --email jane@example.com
  ```

  ```python Python
  client = anthropic.Anthropic()

  users = client.organization.users.list(email="jane@example.com")

  for user in users:
      print(f"{user.id}: {user.email} ({user.role})")
  ```

  ```typescript TypeScript
  const client = new Anthropic();

  const users = await client.organization.users.list({ email: "jane@example.com" });

  for await (const user of users) {
    console.log(`${user.id}: ${user.email} (${user.role})`);
  }
  ```

  ```csharp C#
  AnthropicClient client = new();

  var page = await client.Organization.Users.List(new() { Email = "jane@example.com" });

  await foreach (var user in page.Paginate())
  {
      Console.WriteLine($"{user.ID}: {user.Email} ({user.Role.Raw()})");
  }
  ```

  ```go Go
  client := anthropic.NewClient()

  users := client.Organization.Users.ListAutoPaging(context.Background(), anthropic.OrganizationUserListParams{
  	Email: anthropic.String("jane@example.com"),
  })

  for users.Next() {
  	user := users.Current()
  	fmt.Printf("%s: %s (%s)\n", user.ID, user.Email, user.Role)
  }
  if err := users.Err(); err != nil {
  	log.Fatal(err)
  }
  ```

  ```java Java
  import com.anthropic.models.organization.users.UserListParams;

  void main() {
      AnthropicClient client = AnthropicOkHttpClient.fromEnv();

      var params = UserListParams.builder()
          .email("jane@example.com")
          .build();
      var users = client.organization().users().list(params);

      for (var user : users.autoPager()) {
          IO.println(user.id() + ": " + user.email() + " (" + user.role().asString() + ")");
      }
  }
  ```

  ```php PHP
  $client = new Client();

  $users = $client->organization->users->list(email: 'jane@example.com');

  foreach ($users->pagingEachItem() as $user) {
      echo "{$user->id}: {$user->email} ({$user->role})\n";
  }
  ```

  ```ruby Ruby
  client = Anthropic::Client.new

  users = client.organization.users.list(email: "jane@example.com")

  users.auto_paging_each do |user|
    puts "#{user.id}: #{user.email} (#{user.role})"
  end
  ```

  ```rust Rust
  let client = Client::from_env()?;

  let params = UserListParams::new().email("jane@example.com");
  let mut users = client.organization().users().list(params).auto_pager();

  while let Some(user) = users.try_next().await? {
      println!("{}: {} ({})", user.id, user.email, user.role);
  }
  ```
</CodeGroup>

### Get a member

`GET /v1/organizations/users/{user_id}` returns one member by ID. Requires the `read:members` scope.

For complete parameter details and response schemas, see [Get user](https://platform.claude.com/docs/en/api/organization/users/retrieve) in the API reference.

<CodeGroup>
  ```bash cURL
  curl "https://api.anthropic.com/v1/organizations/users/user_01AbCdEfGhIjKlMnOpQrSt" \
    -H "x-api-key: $ANTHROPIC_API_KEY" \
    -H "anthropic-version: 2026-10-21"
  ```

  ```bash CLI
  ant organization:users retrieve --user-id user_01AbCdEfGhIjKlMnOpQrSt
  ```

  ```python Python
  client = anthropic.Anthropic()

  user = client.organization.users.retrieve("user_01AbCdEfGhIjKlMnOpQrSt")

  print(f"id: {user.id}")
  print(f"email: {user.email}")
  print(f"role: {user.role}")
  ```

  ```typescript TypeScript
  const client = new Anthropic();

  const user = await client.organization.users.retrieve("user_01AbCdEfGhIjKlMnOpQrSt");

  console.log(`id: ${user.id}`);
  console.log(`email: ${user.email}`);
  console.log(`role: ${user.role}`);
  ```

  ```csharp C#
  AnthropicClient client = new();

  var user = await client.Organization.Users.Retrieve("user_01AbCdEfGhIjKlMnOpQrSt");

  Console.WriteLine($"id: {user.ID}");
  Console.WriteLine($"email: {user.Email}");
  Console.WriteLine($"role: {user.Role.Raw()}");
  ```

  ```go Go
  client := anthropic.NewClient()

  user, err := client.Organization.Users.Get(context.Background(), "user_01AbCdEfGhIjKlMnOpQrSt")
  if err != nil {
  	log.Fatal(err)
  }

  fmt.Printf("id: %s\n", user.ID)
  fmt.Printf("email: %s\n", user.Email)
  fmt.Printf("role: %s\n", user.Role)
  ```

  ```java Java
  AnthropicClient client = AnthropicOkHttpClient.fromEnv();

  var user = client.organization().users()
      .retrieve("user_01AbCdEfGhIjKlMnOpQrSt");

  IO.println("id: " + user.id());
  IO.println("email: " + user.email());
  IO.println("role: " + user.role().asString());
  ```

  ```php PHP
  $client = new Client();

  $user = $client->organization->users->retrieve(
      userID: 'user_01AbCdEfGhIjKlMnOpQrSt',
  );

  echo "id: {$user->id}\n";
  echo "email: {$user->email}\n";
  echo "role: {$user->role}\n";
  ```

  ```ruby Ruby
  client = Anthropic::Client.new

  user = client.organization.users.retrieve("user_01AbCdEfGhIjKlMnOpQrSt")

  puts "id: #{user.id}"
  puts "email: #{user.email}"
  puts "role: #{user.role}"
  ```

  ```rust Rust
  let client = Client::from_env()?;

  let user = client
      .organization()
      .users()
      .retrieve("user_01AbCdEfGhIjKlMnOpQrSt")
      .await?;

  println!("id: {}", user.id);
  println!("email: {}", user.email);
  println!("role: {}", user.role);
  ```
</CodeGroup>

### Change a member’s role

`POST /v1/organizations/users/{user_id}` sets the member’s role to `user` or `managed`. Members holding an administrative role (`owner`, `membership_admin`, or `primary_owner`) cannot be changed through this endpoint, and administrative roles cannot be assigned; both return 400 and are managed in claude.ai organization settings. If your organization’s identity provider manages roles (advanced SSO or advanced SCIM provisioning), role updates return 400. Requires the `write:members` scope, plus `write:rbac_groups` when changing the role to `managed`.

For complete parameter details and response schemas, see [Update user](https://platform.claude.com/docs/en/api/organization/users/update) in the API reference.

<CodeGroup>
  ```bash cURL
  curl -X POST "https://api.anthropic.com/v1/organizations/users/user_01AbCdEfGhIjKlMnOpQrSt" \
    -H "content-type: application/json" \
    -H "x-api-key: $ANTHROPIC_API_KEY" \
    -H "anthropic-version: 2026-10-21" \
    -d '{"role": "managed"}'
  ```

  ```bash CLI
  ant organization:users update \
    --user-id user_01AbCdEfGhIjKlMnOpQrSt \
    --role managed
  ```

  ```python Python
  client = anthropic.Anthropic()

  user = client.organization.users.update("user_01AbCdEfGhIjKlMnOpQrSt", role="managed")

  print(f"id: {user.id}")
  print(f"role: {user.role}")
  ```

  ```typescript TypeScript
  const client = new Anthropic();

  const user = await client.organization.users.update("user_01AbCdEfGhIjKlMnOpQrSt", {
    role: "managed"
  });

  console.log(`id: ${user.id}`);
  console.log(`role: ${user.role}`);
  ```

  ```csharp C#
  using Anthropic.Models.Organization.Users;
  // ...

  AnthropicClient client = new();

  var user = await client.Organization.Users.Update(
      "user_01AbCdEfGhIjKlMnOpQrSt",
      new() { Role = Role.Managed }
  );

  Console.WriteLine($"id: {user.ID}");
  Console.WriteLine($"role: {user.Role.Raw()}");
  ```

  ```go Go
  client := anthropic.NewClient()

  user, err := client.Organization.Users.Update(
  	context.Background(),
  	"user_01AbCdEfGhIjKlMnOpQrSt",
  	anthropic.OrganizationUserUpdateParams{
  		Role: anthropic.OrganizationUserUpdateParamsRoleManaged,
  	},
  )
  if err != nil {
  	log.Fatal(err)
  }

  fmt.Printf("id: %s\n", user.ID)
  fmt.Printf("role: %s\n", user.Role)
  ```

  ```java Java
  import com.anthropic.models.organization.users.UserUpdateParams;

  void main() {
      AnthropicClient client = AnthropicOkHttpClient.fromEnv();

      var params = UserUpdateParams.builder()
          .role(UserUpdateParams.Role.MANAGED)
          .build();
      var user = client.organization().users()
          .update("user_01AbCdEfGhIjKlMnOpQrSt", params);

      IO.println("id: " + user.id());
      IO.println("role: " + user.role().asString());
  }
  ```

  ```php PHP
  use Anthropic\Organization\Users\UserUpdateParams\Role;
  // ...

  $client = new Client();

  $user = $client->organization->users->update(
      userID: 'user_01AbCdEfGhIjKlMnOpQrSt',
      role: Role::MANAGED,
  );

  echo "id: {$user->id}\n";
  echo "role: {$user->role}\n";
  ```

  ```ruby Ruby
  client = Anthropic::Client.new

  user_id = "user_01AbCdEfGhIjKlMnOpQrSt"
  user = client.organization.users.update(user_id, role: :managed)

  puts "id: #{user.id}"
  puts "role: #{user.role}"
  ```

  ```rust Rust
  use anthropic::{
      Client,
      types::organization::users::{UserUpdateParams, UserUpdateRole},
  };

  #[tokio::main]
  async fn main() -> anthropic::Result<()> {
      let client = Client::from_env()?;

      let params = UserUpdateParams::builder()
          .user_id("user_01AbCdEfGhIjKlMnOpQrSt")
          .role(UserUpdateRole::Managed)
          .build();
      let user = client.organization().users().update(params).await?;

      println!("id: {}", user.id);
      println!("role: {}", user.role);
      Ok(())
  }
  ```
</CodeGroup>

### Remove a member

`DELETE /v1/organizations/users/{user_id}` removes the member from the organization, returning any purchased seat they occupied to the organization’s pool. Members holding an administrative role cannot be removed through this endpoint, and if your identity provider manages membership (SCIM), removals return 400. Requires the `write:members` scope.

For complete parameter details and response schemas, see [Remove user](https://platform.claude.com/docs/en/api/organization/users/remove) in the API reference.

<CodeGroup>
  ```bash cURL
  curl -X DELETE "https://api.anthropic.com/v1/organizations/users/user_01AbCdEfGhIjKlMnOpQrSt" \
    -H "x-api-key: $ANTHROPIC_API_KEY" \
    -H "anthropic-version: 2026-10-21"
  ```

  ```bash CLI
  ant organization:users remove --user-id user_01AbCdEfGhIjKlMnOpQrSt
  ```

  ```python Python
  client = anthropic.Anthropic()

  removed_user = client.organization.users.remove("user_01AbCdEfGhIjKlMnOpQrSt")

  print(f"id: {removed_user.id}")
  ```

  ```typescript TypeScript
  const client = new Anthropic();

  const removedUser = await client.organization.users.remove("user_01AbCdEfGhIjKlMnOpQrSt");

  console.log(`id: ${removedUser.id}`);
  ```

  ```csharp C#
  AnthropicClient client = new();

  var removedUser = await client.Organization.Users.Remove("user_01AbCdEfGhIjKlMnOpQrSt");

  Console.WriteLine($"id: {removedUser.ID}");
  ```

  ```go Go
  client := anthropic.NewClient()

  removedUser, err := client.Organization.Users.Remove(context.Background(), "user_01AbCdEfGhIjKlMnOpQrSt")
  if err != nil {
  	log.Fatal(err)
  }

  fmt.Printf("id: %s\n", removedUser.ID)
  ```

  ```java Java
  AnthropicClient client = AnthropicOkHttpClient.fromEnv();

  var removedUser = client.organization().users()
      .remove("user_01AbCdEfGhIjKlMnOpQrSt");

  IO.println("id: " + removedUser.id());
  ```

  ```php PHP
  $client = new Client();

  $removedUser = $client->organization->users->remove(
      userID: 'user_01AbCdEfGhIjKlMnOpQrSt',
  );

  echo "id: {$removedUser->id}\n";
  ```

  ```ruby Ruby
  client = Anthropic::Client.new

  user_id = "user_01AbCdEfGhIjKlMnOpQrSt"
  removed_user = client.organization.users.remove(user_id)

  puts "id: #{removed_user.id}"
  ```

  ```rust Rust
  let client = Client::from_env()?;

  let removed_user = client
      .organization()
      .users()
      .remove("user_01AbCdEfGhIjKlMnOpQrSt")
      .await?;

  println!("id: {}", removed_user.user_id);
  ```
</CodeGroup>

```json
{
  "type": "user_deleted",
  "id": "user_01AbCdEfGhIjKlMnOpQrSt"
}
```

### Sign a member out everywhere

`POST /v1/organizations/users/{user_id}/sign_out` signs a member out of Claude on every browser and device, without removing them from the organization. Use it when a member’s device is lost or stolen, during a security incident, or while you investigate an account before you decide whether to remove the member. Requires the `write:members` scope.

<Note>
  This endpoint is in **beta** for Claude Enterprise organizations.

  Every request must include the [beta header](https://platform.claude.com/docs/en/api/beta-headers) `anthropic-beta: admin-user-sign-out-2026-10-08`. A request without it returns 400, with a message that names the value. The SDK and the CLI send it for you.

  If your version of the SDK or the `ant` CLI doesn’t have this endpoint, send the request over HTTP with this header.
</Note>

The sign-out reaches the person’s whole Claude account, including their sessions in other organizations and on an individual plan. The member keeps their seat and role and can sign in again right away. To keep someone out, [remove them](https://platform.claude.com/docs/en/manage-claude/user-management#remove-a-member) or, if your organization requires single sign-on, disable their account in your identity provider. Disabling stops new sign-ins but leaves them in your member list. If you remove someone and leave their identity provider account active, automatic provisioning can add them back at their next sign-in. If your identity provider manages membership, you can remove the member only there.

Create the key before you need it. See [Create a key for a Claude Enterprise organization](https://platform.claude.com/docs/en/manage-claude/admin-api-keys#create-a-key-for-a-claude-enterprise-organization). A `write:members` key works only in the organization it was created in, so each linked organization needs its own key. That organization’s primary owner creates it. To look members up by email address with the same key, also select the `read:members` scope.

The request has no body. Pass the member’s `id`, which [List members](https://platform.claude.com/docs/en/manage-claude/user-management#list-members) returns:

<CodeGroup>
  ```bash cURL
  curl -X POST "https://api.anthropic.com/v1/organizations/users/user_01AbCdEfGhIjKlMnOpQrSt/sign_out" \
    -H "x-api-key: $ANTHROPIC_API_KEY" \
    -H "anthropic-version: 2026-10-21" \
    -H "anthropic-beta: admin-user-sign-out-2026-10-08"
  ```

  ```bash CLI
  ant beta:organization:users sign-out --user-id user_01AbCdEfGhIjKlMnOpQrSt
  ```

  ```python Python
  client = anthropic.Anthropic()

  user = client.beta.organization.users.sign_out("user_01AbCdEfGhIjKlMnOpQrSt")

  print(f"id: {user.id}")
  ```

  ```typescript TypeScript
  const client = new Anthropic();

  const user = await client.beta.organization.users.signOut("user_01AbCdEfGhIjKlMnOpQrSt");

  console.log(`id: ${user.id}`);
  ```

  ```csharp C#
  AnthropicClient client = new();

  var user = await client.Beta.Organization.Users.SignOut("user_01AbCdEfGhIjKlMnOpQrSt");

  Console.WriteLine($"id: {user.ID}");
  ```

  ```go Go
  client := anthropic.NewClient()

  user, err := client.Beta.Organization.Users.SignOut(context.Background(), "user_01AbCdEfGhIjKlMnOpQrSt", anthropic.BetaOrganizationUserSignOutParams{})
  if err != nil {
  	log.Fatal(err)
  }

  fmt.Printf("id: %s\n", user.ID)
  ```

  ```java Java
  AnthropicClient client = AnthropicOkHttpClient.fromEnv();

  var user = client.beta().organization().users()
      .signOut("user_01AbCdEfGhIjKlMnOpQrSt");

  IO.println("id: " + user.id());
  ```

  ```php PHP
  $client = new Client();

  $user = $client->beta->organization->users->signOut(
      userID: 'user_01AbCdEfGhIjKlMnOpQrSt',
  );

  echo "id: {$user->id}\n";
  ```

  ```ruby Ruby
  client = Anthropic::Client.new

  user = client.beta.organization.users.sign_out("user_01AbCdEfGhIjKlMnOpQrSt")

  puts "id: #{user.id}"
  ```

  ```rust Rust
  let client = Client::from_env()?;

  let user = client
      .beta()
      .organization()
      .users()
      .sign_out("user_01AbCdEfGhIjKlMnOpQrSt")
      .await?;

  println!("id: {}", user.id);
  ```
</CodeGroup>

A successful request returns 200 with the member, whose role and other fields are unchanged:

```json
{
  "type": "user",
  "id": "user_01AbCdEfGhIjKlMnOpQrSt",
  "email": "jane@example.com",
  "name": "Jane Smith",
  "role": "user",
  "added_at": "2026-06-12T09:14:03Z"
}
```

If you have no key yet, an owner can use the **Sign out everywhere** action on the Members page of [claude.ai organization settings](https://claude.ai/admin-settings) instead. It ends the same sessions, trusted devices, and OAuth tokens, and removes the same push-notification registrations. An owner can’t use it on their own account: they sign out their own sessions from their account settings in claude.ai.

#### What the request ends

The request ends all of the following for the member:

* **Sign-in sessions:** All of them for the person’s account, on every browser and device.
* **Trusted devices:** Every browser, computer, or phone that the person registered as trusted for sensitive actions. The person must register each device again.
* **OAuth tokens issued for this organization:** Whichever app holds them, such as Claude Code or a third-party app. Those apps must sign in again. A token almost always stops working at once, and within an hour at most.

The request also clears the record of browsers on which the person chose to skip Claude’s two-step verification, so that the next sign-in there asks for the second step again. It also removes the push-notification registrations that Claude holds for the person’s phones, desktop apps, and browsers, so that Claude stops sending notifications to them. This removal runs asynchronously: it usually completes within a minute, but in rare cases can take longer. A 200 doesn’t confirm either of these two steps.

Only the OAuth tokens are limited to this organization. Sessions, trusted devices, and push-notification registrations belong to the person’s account, so the sign-out also reaches their other organizations and any individual plan.

The request doesn’t delete anything that is already stored on a device.

#### What the request doesn’t end

The request doesn’t end any of the following:

* **API keys:** They keep working, including Admin API keys that the person created. To stop an Enterprise Admin API key, delete it in the **Keys** section of the [API settings](https://claude.ai/admin-settings/api-access) page in claude.ai (**API** under **Organization settings**). If the key isn’t listed there, delete it on the [API keys page of admin.claude.com](https://admin.claude.com/api-keys).
* **OAuth tokens for other organizations:** To end them, send the request in each organization with that organization’s key. The person has the same `id` in every organization. OAuth tokens issued to the person’s account and not to an organization also keep working, and this request can’t end them.
* **Claude Code cloud sessions and routines:** Sessions that run on Anthropic’s infrastructure or in one of your [self-hosted environments](https://code.claude.com/docs/en/self-hosted-environments) keep running. Work that’s in progress when you send the request or that starts soon after can fail, but the session continues. The person’s [routines](https://code.claude.com/docs/en/routines) that run on a schedule or on GitHub events keep starting new sessions. The **Sign out everywhere** action leaves these running too.
* **Computers linked to Cowork:** They stay linked.
* **A sign-in that is in progress:** One that’s already under way can finish during the request, or up to 5 minutes after it. If the [audit log export](https://platform.claude.com/docs/en/manage-claude/compliance-api#export-audit-logs) or [Activity Feed](https://platform.claude.com/docs/en/manage-claude/compliance-activity-feed) shows the person signing in after the request, send it again. Sign-ins to apps such as Claude Code aren’t recorded there, so if the person was signing in to one, send it again after 5 minutes.

#### Who you can’t sign out

The request can’t sign out the organization’s primary owner: it returns 400 with the error code `cannot_sign_out_primary_owner`. No one in your organization can sign out the primary owner, on the Members page either. The primary owner signs out their own sessions from their account settings in claude.ai.

A key with the `write:members` scope can sign out everyone else. That includes owners, members whose custom roles include the permission to manage owners, and members with the `membership_admin` role. Owners and the primary owner can do the same with the **Sign out everywhere** action on the Members page. Only the member’s role in this organization counts, so you can sign out someone who is the primary owner of a different organization.

The key keeps working after the person who created it changes role or leaves the organization. See [What happens to an Admin API key when the person who created it leaves?](https://platform.claude.com/docs/en/manage-claude/user-management#what-happens-to-an-admin-api-key-when-the-person-who-created-it-leaves).

#### Responses

| Status | Meaning |
| ----- | ----- |
| 200 | The sign-out completed. It’s safe to retry: a request that finds nothing left to end also returns 200, and a second request ends any session, trusted device, or OAuth token that the person has gained since the first. |
| 400 `cannot_sign_out_primary_owner` | The member is the primary owner, who can’t be signed out. See [Who you can’t sign out](https://platform.claude.com/docs/en/manage-claude/user-management#who-you-cant-sign-out). |
| 400 `organization_not_enrolled_in_beta` | The endpoint isn’t available to your organization. |
| 400 | The request omits the `anthropic-beta` value, which the message names, or the `id` in the path doesn’t start with `user_`. |
| 401 | The key is missing, invalid, or deleted, or it was created for a parent organization and isn’t bound to one organization. |
| 403 | The key lacks the `write:members` scope. |
| 404 | No member with that ID is in your organization. |
| 429 | The organization is over the [rate limit](https://platform.claude.com/docs/en/manage-claude/user-management#rate-limits) that Admin API endpoints share. The `retry-after` header says when to retry. Sign-out has no separate limit. |
| 503 | A service that the request needs is temporarily unavailable. What the request already ended stays ended. Send the request again to end the rest. |

Error responses follow the standard shape documented in [Claude API errors](https://platform.claude.com/docs/en/api/errors), with the error code in `error.details.error_code`:

```json
{
  "type": "error",
  "error": {
    "type": "invalid_request_error",
    "message": "...",
    "details": {
      "error_code": "cannot_sign_out_primary_owner"
    }
  },
  "request_id": "req_018EeWyXxfu5pfWkrYcMdjWG"
}
```

#### Where the sign-out is recorded

Each sign-out that completes is recorded as `org_user_trusted_devices_revoked`, the same event that the **Sign out everywhere** action records. It appears in the [audit log export](https://platform.claude.com/docs/en/manage-claude/compliance-api#export-audit-logs) that owners download in claude.ai. If your organization has the Compliance API, it also appears in the [Activity Feed](https://platform.claude.com/docs/en/manage-claude/compliance-activity-feed), with counts of the trusted devices and sessions that the request ended. A request that stops partway appears in the Activity Feed too, with `completed` set to `false`, and not in the audit log.

## Invites

### Create an invite

`POST /v1/organizations/invites` sends an invitation email and returns the invite with a server-assigned `expires_at`. `role` must be `user` or `managed`. If a pending invite already exists for the email address, or the address already belongs to a member, the request returns 400 naming the existing resource. Organizations whose identity provider provisions users automatically (JIT or SCIM) cannot create invites through the API. Requires the `write:members` scope, plus `write:rbac_groups` when `role` is `managed`.

On plans that draw members from a finite seat pool, the invite automatically takes a seat from the lowest tier that has availability. The API does not take a tier parameter. If no seat is free, the request fails with a 400 error rather than purchasing a seat. Add seats through the organization’s plan management and retry.

The optional `rbac_group_ids` field lists groups (by `rbac_group_`-prefixed ID) to assign to the member when they accept. Passing a non-empty `rbac_group_ids` additionally requires the key to carry the `write:rbac_groups` scope, because group assignment can grant the permissions attached to the group’s roles.

For complete parameter details and response schemas, see [Create invite](https://platform.claude.com/docs/en/api/organization/invites/create) in the API reference.

<CodeGroup>
  ```bash cURL
  curl -X POST "https://api.anthropic.com/v1/organizations/invites" \
    -H "content-type: application/json" \
    -H "x-api-key: $ANTHROPIC_API_KEY" \
    -H "anthropic-version: 2026-10-21" \
    -d '{
      "email": "newhire@example.com",
      "role": "managed",
      "rbac_group_ids": ["rbac_group_01UvWxYzAbCdEfGhIjKlMn"]
    }'
  ```

  ```bash CLI
  ant organization:invites create \
    --email newhire@example.com \
    --role managed \
    --rbac-group-id rbac_group_01UvWxYzAbCdEfGhIjKlMn
  ```

  ```python Python
  client = anthropic.Anthropic()

  invite = client.organization.invites.create(
      email="newhire@example.com",
      role="managed",
      rbac_group_ids=["rbac_group_01UvWxYzAbCdEfGhIjKlMn"],
  )

  print(f"id: {invite.id}")
  print(f"email: {invite.email}")
  print(f"status: {invite.status}")
  print(f"expires_at: {invite.expires_at}")
  ```

  ```typescript TypeScript
  const client = new Anthropic();

  const invite = await client.organization.invites.create({
    email: "newhire@example.com",
    role: "managed",
    rbac_group_ids: ["rbac_group_01UvWxYzAbCdEfGhIjKlMn"]
  });

  console.log(`id: ${invite.id}`);
  console.log(`email: ${invite.email}`);
  console.log(`status: ${invite.status}`);
  console.log(`expires_at: ${invite.expires_at}`);
  ```

  ```csharp C#
  using Anthropic.Models.Organization.Invites;
  // ...

  AnthropicClient client = new();

  var invite = await client.Organization.Invites.Create(new()
  {
      Email = "newhire@example.com",
      Role = Role.Managed,
      RbacGroupIds = ["rbac_group_01UvWxYzAbCdEfGhIjKlMn"]
  });

  Console.WriteLine($"id: {invite.ID}");
  Console.WriteLine($"email: {invite.Email}");
  Console.WriteLine($"status: {invite.Status.Raw()}");
  Console.WriteLine($"expires_at: {invite.ExpiresAt:O}");
  ```

  ```go Go
  client := anthropic.NewClient()

  invite, err := client.Organization.Invites.New(context.Background(), anthropic.OrganizationInviteNewParams{
  	Email:        "newhire@example.com",
  	Role:         anthropic.OrganizationInviteNewParamsRoleManaged,
  	RBACGroupIDs: []string{"rbac_group_01UvWxYzAbCdEfGhIjKlMn"},
  })
  if err != nil {
  	log.Fatal(err)
  }

  fmt.Printf("id: %s\n", invite.ID)
  fmt.Printf("email: %s\n", invite.Email)
  fmt.Printf("status: %s\n", invite.Status)
  fmt.Printf("expires_at: %s\n", invite.ExpiresAt.Format(time.RFC3339))
  ```

  ```java Java
  import com.anthropic.models.organization.invites.InviteCreateParams;

  void main() {
      AnthropicClient client = AnthropicOkHttpClient.fromEnv();

      var params = InviteCreateParams.builder()
          .email("newhire@example.com")
          .role(InviteCreateParams.Role.MANAGED)
          .addRbacGroupId("rbac_group_01UvWxYzAbCdEfGhIjKlMn")
          .build();
      var invite = client.organization().invites().create(params);

      IO.println("id: " + invite.id());
      IO.println("email: " + invite.email());
      IO.println("status: " + invite.status().asString());
      IO.println("expires_at: " + invite.expiresAt());
  }
  ```

  ```php PHP
  use Anthropic\Organization\Invites\InviteCreateParams\Role;
  // ...

  $client = new Client();

  $invite = $client->organization->invites->create(
      email: 'newhire@example.com',
      role: Role::MANAGED,
      rbacGroupIDs: ['rbac_group_01UvWxYzAbCdEfGhIjKlMn'],
  );

  echo "id: {$invite->id}\n";
  echo "email: {$invite->email}\n";
  echo "status: {$invite->status}\n";
  echo "expires_at: {$invite->expiresAt->format(DATE_ATOM)}\n";
  ```

  ```ruby Ruby
  client = Anthropic::Client.new

  invite = client.organization.invites.create(
    email: "newhire@example.com",
    role: :managed,
    rbac_group_ids: ["rbac_group_01UvWxYzAbCdEfGhIjKlMn"]
  )

  puts "id: #{invite.id}"
  puts "email: #{invite.email}"
  puts "status: #{invite.status}"
  puts "expires_at: #{invite.expires_at.iso8601}"
  ```

  ```rust Rust
  use anthropic::{
      Client,
      types::organization::invites::{InviteCreateParams, InviteCreateRole},
  };

  #[tokio::main]
  async fn main() -> anthropic::Result<()> {
      let client = Client::from_env()?;

      let params = InviteCreateParams::builder()
          .email("newhire@example.com")
          .role(InviteCreateRole::Managed)
          .rbac_group_ids(["rbac_group_01UvWxYzAbCdEfGhIjKlMn"])
          .build();
      let invite = client.organization().invites().create(params).await?;

      println!("id: {}", invite.id);
      println!("email: {}", invite.email);
      println!("status: {}", invite.status);
      println!("expires_at: {}", invite.expires_at);
      Ok(())
  }
  ```
</CodeGroup>

```json
{
  "type": "invite",
  "id": "invite_01QrStUvWxYzAbCdEfGhIj",
  "email": "newhire@example.com",
  "role": "managed",
  "invited_at": "2026-07-06T16:20:11Z",
  "expires_at": "2026-07-27T16:20:11Z",
  "accepted_at": null,
  "status": "pending",
  "rbac_group_ids": ["rbac_group_01UvWxYzAbCdEfGhIjKlMn"]
}
```

### List invites

`GET /v1/organizations/invites` returns the organization’s invites, most recent first, across the `pending`, `accepted`, and `expired` states. To list only invites in certain states, pass `statuses[]` once for each state, for example `statuses[]=pending`. Requires the `read:members` scope.

For complete parameter details and response schemas, see [List invites](https://platform.claude.com/docs/en/api/organization/invites/list) in the API reference.

<CodeGroup>
  ```bash cURL
  curl "https://api.anthropic.com/v1/organizations/invites?limit=20" \
    -H "x-api-key: $ANTHROPIC_API_KEY" \
    -H "anthropic-version: 2026-10-21"
  ```

  ```bash CLI
  ant organization:invites list --limit 20
  ```

  ```python Python
  client = anthropic.Anthropic()

  invites = client.organization.invites.list(limit=20)

  for invite in invites:
      print(f"{invite.id}: {invite.email} ({invite.status})")
  ```

  ```typescript TypeScript
  const client = new Anthropic();

  const invites = await client.organization.invites.list({ limit: 20 });

  for await (const invite of invites) {
    console.log(`${invite.id}: ${invite.email} (${invite.status})`);
  }
  ```

  ```csharp C#
  AnthropicClient client = new();

  var page = await client.Organization.Invites.List(new() { Limit = 20 });

  await foreach (var invite in page.Paginate())
  {
      Console.WriteLine($"{invite.ID}: {invite.Email} ({invite.Status.Raw()})");
  }
  ```

  ```go Go
  client := anthropic.NewClient()

  invites := client.Organization.Invites.ListAutoPaging(context.Background(), anthropic.OrganizationInviteListParams{
  	Limit: anthropic.Int(20),
  })

  for invites.Next() {
  	invite := invites.Current()
  	fmt.Printf("%s: %s (%s)\n", invite.ID, invite.Email, invite.Status)
  }
  if err := invites.Err(); err != nil {
  	log.Fatal(err)
  }
  ```

  ```java Java
  import com.anthropic.models.organization.invites.InviteListParams;

  void main() {
      AnthropicClient client = AnthropicOkHttpClient.fromEnv();

      var params = InviteListParams.builder()
          .limit(20)
          .build();
      var invites = client.organization().invites().list(params);

      for (var invite : invites.autoPager()) {
          IO.println(invite.id() + ": " + invite.email() + " (" + invite.status().asString() + ")");
      }
  }
  ```

  ```php PHP
  $client = new Client();

  $invites = $client->organization->invites->list(limit: 20);

  foreach ($invites->pagingEachItem() as $invite) {
      echo "{$invite->id}: {$invite->email} ({$invite->status})\n";
  }
  ```

  ```ruby Ruby
  client = Anthropic::Client.new

  invites = client.organization.invites.list(limit: 20)

  invites.auto_paging_each do |invite|
    puts "#{invite.id}: #{invite.email} (#{invite.status})"
  end
  ```

  ```rust Rust
  let client = Client::from_env()?;

  let params = InviteListParams::new().limit(20);
  let mut invites = client.organization().invites().list(params).auto_pager();

  while let Some(invite) = invites.try_next().await? {
      println!("{}: {} ({})", invite.id, invite.email, invite.status);
  }
  ```
</CodeGroup>

### Get an invite

`GET /v1/organizations/invites/{invite_id}` returns one invite by ID. Requires the `read:members` scope.

For complete parameter details and response schemas, see [Get invite](https://platform.claude.com/docs/en/api/organization/invites/retrieve) in the API reference.

<CodeGroup>
  ```bash cURL
  curl "https://api.anthropic.com/v1/organizations/invites/invite_01QrStUvWxYzAbCdEfGhIj" \
    -H "x-api-key: $ANTHROPIC_API_KEY" \
    -H "anthropic-version: 2026-10-21"
  ```

  ```bash CLI
  ant organization:invites retrieve --invite-id invite_01QrStUvWxYzAbCdEfGhIj
  ```

  ```python Python
  client = anthropic.Anthropic()

  invite = client.organization.invites.retrieve("invite_01QrStUvWxYzAbCdEfGhIj")

  print(f"id: {invite.id}")
  print(f"email: {invite.email}")
  print(f"status: {invite.status}")
  ```

  ```typescript TypeScript
  const client = new Anthropic();

  const invite = await client.organization.invites.retrieve("invite_01QrStUvWxYzAbCdEfGhIj");

  console.log(`id: ${invite.id}`);
  console.log(`email: ${invite.email}`);
  console.log(`status: ${invite.status}`);
  ```

  ```csharp C#
  AnthropicClient client = new();

  var invite = await client.Organization.Invites.Retrieve("invite_01QrStUvWxYzAbCdEfGhIj");

  Console.WriteLine($"id: {invite.ID}");
  Console.WriteLine($"email: {invite.Email}");
  Console.WriteLine($"status: {invite.Status.Raw()}");
  ```

  ```go Go
  client := anthropic.NewClient()

  invite, err := client.Organization.Invites.Get(context.Background(), "invite_01QrStUvWxYzAbCdEfGhIj")
  if err != nil {
  	log.Fatal(err)
  }

  fmt.Printf("id: %s\n", invite.ID)
  fmt.Printf("email: %s\n", invite.Email)
  fmt.Printf("status: %s\n", invite.Status)
  ```

  ```java Java
  AnthropicClient client = AnthropicOkHttpClient.fromEnv();

  var invite = client.organization().invites()
      .retrieve("invite_01QrStUvWxYzAbCdEfGhIj");

  IO.println("id: " + invite.id());
  IO.println("email: " + invite.email());
  IO.println("status: " + invite.status().asString());
  ```

  ```php PHP
  $client = new Client();

  $invite = $client->organization->invites->retrieve(
      inviteID: 'invite_01QrStUvWxYzAbCdEfGhIj',
  );

  echo "id: {$invite->id}\n";
  echo "email: {$invite->email}\n";
  echo "status: {$invite->status}\n";
  ```

  ```ruby Ruby
  client = Anthropic::Client.new

  invite = client.organization.invites.retrieve("invite_01QrStUvWxYzAbCdEfGhIj")

  puts "id: #{invite.id}"
  puts "email: #{invite.email}"
  puts "status: #{invite.status}"
  ```

  ```rust Rust
  let client = Client::from_env()?;

  let invite = client
      .organization()
      .invites()
      .retrieve("invite_01QrStUvWxYzAbCdEfGhIj")
      .await?;

  println!("id: {}", invite.id);
  println!("email: {}", invite.email);
  println!("status: {}", invite.status);
  ```
</CodeGroup>

### Withdraw an invite

`DELETE /v1/organizations/invites/{invite_id}` withdraws a `pending` invite, deactivating the link in the invitation email. Withdrawing an `accepted` invite returns 400 (remove the member instead); withdrawing an `expired` invite returns 400. Requires the `write:members` scope.

For complete parameter details and response schemas, see [Delete invite](https://platform.claude.com/docs/en/api/organization/invites/delete) in the API reference.

<CodeGroup>
  ```bash cURL
  curl -X DELETE "https://api.anthropic.com/v1/organizations/invites/invite_01QrStUvWxYzAbCdEfGhIj" \
    -H "x-api-key: $ANTHROPIC_API_KEY" \
    -H "anthropic-version: 2026-10-21"
  ```

  ```bash CLI
  ant organization:invites delete --invite-id invite_01QrStUvWxYzAbCdEfGhIj
  ```

  ```python Python
  client = anthropic.Anthropic()

  deleted_invite = client.organization.invites.delete("invite_01QrStUvWxYzAbCdEfGhIj")

  print(f"id: {deleted_invite.id}")
  ```

  ```typescript TypeScript
  const client = new Anthropic();

  const deletedInvite = await client.organization.invites.delete(
    "invite_01QrStUvWxYzAbCdEfGhIj"
  );

  console.log(`id: ${deletedInvite.id}`);
  ```

  ```csharp C#
  AnthropicClient client = new();

  var deletedInvite = await client.Organization.Invites.Delete("invite_01QrStUvWxYzAbCdEfGhIj");

  Console.WriteLine($"id: {deletedInvite.ID}");
  ```

  ```go Go
  client := anthropic.NewClient()

  deletedInvite, err := client.Organization.Invites.Delete(context.Background(), "invite_01QrStUvWxYzAbCdEfGhIj")
  if err != nil {
  	log.Fatal(err)
  }

  fmt.Printf("id: %s\n", deletedInvite.ID)
  ```

  ```java Java
  AnthropicClient client = AnthropicOkHttpClient.fromEnv();

  var deletedInvite = client.organization().invites()
      .delete("invite_01QrStUvWxYzAbCdEfGhIj");

  IO.println("id: " + deletedInvite.id());
  ```

  ```php PHP
  $client = new Client();

  $deletedInvite = $client->organization->invites->delete(
      inviteID: 'invite_01QrStUvWxYzAbCdEfGhIj',
  );

  echo "id: {$deletedInvite->id}\n";
  ```

  ```ruby Ruby
  client = Anthropic::Client.new

  invite_id = "invite_01QrStUvWxYzAbCdEfGhIj"
  deleted_invite = client.organization.invites.delete(invite_id)

  puts "id: #{deleted_invite.id}"
  ```

  ```rust Rust
  let client = Client::from_env()?;

  let deleted_invite = client
      .organization()
      .invites()
      .delete("invite_01QrStUvWxYzAbCdEfGhIj")
      .await?;

  println!("id: {}", deleted_invite.invite_id);
  ```
</CodeGroup>

## Groups

Groups your enterprise creates directly, in [claude.ai organization settings](https://claude.ai/admin-settings) or through this API (`source_type: "direct"`), support every endpoint in this section. Groups provisioned by your identity provider (`source_type: "scim"`) can be read but not modified: renaming or deleting a SCIM group, or changing its membership, returns 400, because your identity provider owns it.

### List groups

`GET /v1/organizations/rbac_groups` returns your enterprise’s groups, including identity-provider-managed (`scim`) groups. Requires the `read:rbac_groups` scope.

For complete parameter details and response schemas, see [List groups](https://platform.claude.com/docs/en/api/beta/organization/rbac_groups/list) in the API reference.

<CodeGroup>
  ```bash cURL
  curl "https://api.anthropic.com/v1/organizations/rbac_groups?limit=20" \
    -H "x-api-key: $ANTHROPIC_API_KEY" \
    -H "anthropic-version: 2026-10-21"
  ```

  ```bash CLI
  ant beta:organization:rbac-groups list --limit 20
  ```

  ```python Python
  client = anthropic.Anthropic()

  groups = client.beta.organization.rbac_groups.list(limit=20)

  for group in groups:
      print(f"{group.id}: {group.name} ({group.source_type})")
  ```

  ```typescript TypeScript
  const client = new Anthropic();

  const groups = await client.beta.organization.rbacGroups.list({ limit: 20 });

  for await (const group of groups) {
    console.log(`${group.id}: ${group.name} (${group.source_type})`);
  }
  ```

  ```csharp C#
  AnthropicClient client = new();

  var page = await client.Beta.Organization.RbacGroups.List(new() { Limit = 20 });

  await foreach (var group in page.Paginate())
  {
      Console.WriteLine($"{group.ID}: {group.Name} ({group.SourceType.Raw()})");
  }
  ```

  ```go Go
  client := anthropic.NewClient()

  groups := client.Beta.Organization.RBACGroups.ListAutoPaging(context.Background(), anthropic.BetaOrganizationRBACGroupListParams{
  	Limit: anthropic.Int(20),
  })

  for groups.Next() {
  	group := groups.Current()
  	fmt.Printf("%s: %s (%s)\n", group.ID, group.Name, group.SourceType)
  }
  if err := groups.Err(); err != nil {
  	log.Fatal(err)
  }
  ```

  ```java Java
  import com.anthropic.models.beta.organization.rbacgroups.RbacGroupListParams;

  void main() {
      AnthropicClient client = AnthropicOkHttpClient.fromEnv();

      var params = RbacGroupListParams.builder()
          .limit(20)
          .build();
      var groups = client.beta().organization().rbacGroups().list(params);

      for (var group : groups.autoPager()) {
          IO.println(group.id() + ": " + group.name() + " (" + group.sourceType().asString() + ")");
      }
  }
  ```

  ```php PHP
  $client = new Client();

  $groups = $client->beta->organization->rbacGroups->list(limit: 20);

  foreach ($groups->pagingEachItem() as $group) {
      echo "{$group->id}: {$group->name} ({$group->sourceType})\n";
  }
  ```

  ```ruby Ruby
  client = Anthropic::Client.new

  groups = client.beta.organization.rbac_groups.list(limit: 20)

  groups.auto_paging_each do |group|
    puts "#{group.id}: #{group.name} (#{group.source_type})"
  end
  ```

  ```rust Rust
  let client = Client::from_env()?;

  let params = RbacGroupListParams::new().limit(20);
  let mut groups = client
      .beta()
      .organization()
      .rbac_groups()
      .list(params)
      .auto_pager();

  while let Some(group) = groups.try_next().await? {
      println!("{}: {} ({})", group.id, group.name, group.source_type);
  }
  ```
</CodeGroup>

```json
{
  "data": [
    {
      "type": "rbac_group",
      "id": "rbac_group_01UvWxYzAbCdEfGhIjKlMn",
      "name": "Engineering",
      "source_type": "direct",
      "role_ids": ["rbac_role_01CdEfGhIjKlMnOpQrStUv"],
      "created_at": "2026-03-18T10:01:42Z",
      "updated_at": "2026-05-02T08:55:09Z"
    }
  ],
  "has_more": false,
  "next_page": null
}
```

### Get a group

`GET /v1/organizations/rbac_groups/{rbac_group_id}` returns one group by ID. Requires the `read:rbac_groups` scope.

For complete parameter details and response schemas, see [Get group](https://platform.claude.com/docs/en/api/beta/organization/rbac_groups/retrieve) in the API reference.

<CodeGroup>
  ```bash cURL
  curl "https://api.anthropic.com/v1/organizations/rbac_groups/rbac_group_01UvWxYzAbCdEfGhIjKlMn" \
    -H "x-api-key: $ANTHROPIC_API_KEY" \
    -H "anthropic-version: 2026-10-21"
  ```

  ```bash CLI
  ant beta:organization:rbac-groups retrieve \
    --rbac-group-id rbac_group_01UvWxYzAbCdEfGhIjKlMn
  ```

  ```python Python
  client = anthropic.Anthropic()

  group = client.beta.organization.rbac_groups.retrieve(
      "rbac_group_01UvWxYzAbCdEfGhIjKlMn"
  )

  print(f"id: {group.id}")
  print(f"name: {group.name}")
  print(f"source_type: {group.source_type}")
  ```

  ```typescript TypeScript
  const client = new Anthropic();

  const group = await client.beta.organization.rbacGroups.retrieve(
    "rbac_group_01UvWxYzAbCdEfGhIjKlMn"
  );

  console.log(`id: ${group.id}`);
  console.log(`name: ${group.name}`);
  console.log(`source_type: ${group.source_type}`);
  ```

  ```csharp C#
  AnthropicClient client = new();

  var group = await client.Beta.Organization.RbacGroups.Retrieve("rbac_group_01UvWxYzAbCdEfGhIjKlMn");

  Console.WriteLine($"id: {group.ID}");
  Console.WriteLine($"name: {group.Name}");
  Console.WriteLine($"source_type: {group.SourceType.Raw()}");
  ```

  ```go Go
  client := anthropic.NewClient()

  group, err := client.Beta.Organization.RBACGroups.Get(context.Background(), "rbac_group_01UvWxYzAbCdEfGhIjKlMn")
  if err != nil {
  	log.Fatal(err)
  }

  fmt.Printf("id: %s\n", group.ID)
  fmt.Printf("name: %s\n", group.Name)
  fmt.Printf("source_type: %s\n", group.SourceType)
  ```

  ```java Java
  AnthropicClient client = AnthropicOkHttpClient.fromEnv();

  var group = client.beta().organization().rbacGroups()
      .retrieve("rbac_group_01UvWxYzAbCdEfGhIjKlMn");

  IO.println("id: " + group.id());
  IO.println("name: " + group.name());
  IO.println("source_type: " + group.sourceType().asString());
  ```

  ```php PHP
  $client = new Client();

  $group = $client->beta->organization->rbacGroups->retrieve(
      rbacGroupID: 'rbac_group_01UvWxYzAbCdEfGhIjKlMn',
  );

  echo "id: {$group->id}\n";
  echo "name: {$group->name}\n";
  echo "source_type: {$group->sourceType}\n";
  ```

  ```ruby Ruby
  client = Anthropic::Client.new

  rbac_group_id = "rbac_group_01UvWxYzAbCdEfGhIjKlMn"
  group = client.beta.organization.rbac_groups.retrieve(rbac_group_id)

  puts "id: #{group.id}"
  puts "name: #{group.name}"
  puts "source_type: #{group.source_type}"
  ```

  ```rust Rust
  let client = Client::from_env()?;

  let group = client
      .beta()
      .organization()
      .rbac_groups()
      .retrieve("rbac_group_01UvWxYzAbCdEfGhIjKlMn")
      .await?;

  println!("id: {}", group.id);
  println!("name: {}", group.name);
  println!("source_type: {}", group.source_type);
  ```
</CodeGroup>

### Create a group

`POST /v1/organizations/rbac_groups` creates a group with the given `name` (1–255 characters) and no roles or members. Requires the `write:rbac_groups` scope.

For complete parameter details and response schemas, see [Create group](https://platform.claude.com/docs/en/api/beta/organization/rbac_groups/create) in the API reference.

<CodeGroup>
  ```bash cURL
  curl -X POST "https://api.anthropic.com/v1/organizations/rbac_groups" \
    -H "content-type: application/json" \
    -H "x-api-key: $ANTHROPIC_API_KEY" \
    -H "anthropic-version: 2026-10-21" \
    -d '{"name": "Engineering"}'
  ```

  ```bash CLI
  ant beta:organization:rbac-groups create --name Engineering
  ```

  ```python Python
  client = anthropic.Anthropic()

  group = client.beta.organization.rbac_groups.create(name="Engineering")

  print(f"id: {group.id}")
  print(f"name: {group.name}")
  ```

  ```typescript TypeScript
  const client = new Anthropic();

  const group = await client.beta.organization.rbacGroups.create({ name: "Engineering" });

  console.log(`id: ${group.id}`);
  console.log(`name: ${group.name}`);
  ```

  ```csharp C#
  AnthropicClient client = new();

  var group = await client.Beta.Organization.RbacGroups.Create(new()
  {
      Name = "Engineering"
  });

  Console.WriteLine($"id: {group.ID}");
  Console.WriteLine($"name: {group.Name}");
  ```

  ```go Go
  client := anthropic.NewClient()

  group, err := client.Beta.Organization.RBACGroups.New(context.Background(), anthropic.BetaOrganizationRBACGroupNewParams{
  	Name: "Engineering",
  })
  if err != nil {
  	log.Fatal(err)
  }

  fmt.Printf("id: %s\n", group.ID)
  fmt.Printf("name: %s\n", group.Name)
  ```

  ```java Java
  import com.anthropic.models.beta.organization.rbacgroups.RbacGroupCreateParams;

  void main() {
      AnthropicClient client = AnthropicOkHttpClient.fromEnv();

      var params = RbacGroupCreateParams.builder()
          .name("Engineering")
          .build();
      var group = client.beta().organization().rbacGroups().create(params);

      IO.println("id: " + group.id());
      IO.println("name: " + group.name());
  }
  ```

  ```php PHP
  $client = new Client();

  $group = $client->beta->organization->rbacGroups->create(
      name: 'Engineering',
  );

  echo "id: {$group->id}\n";
  echo "name: {$group->name}\n";
  ```

  ```ruby Ruby
  client = Anthropic::Client.new

  group = client.beta.organization.rbac_groups.create(name: "Engineering")

  puts "id: #{group.id}"
  puts "name: #{group.name}"
  ```

  ```rust Rust
  let client = Client::from_env()?;

  let params = RbacGroupCreateParams::new("Engineering");
  let group = client
      .beta()
      .organization()
      .rbac_groups()
      .create(params)
      .await?;

  println!("id: {}", group.id);
  println!("name: {}", group.name);
  ```
</CodeGroup>

```json
{
  "type": "rbac_group",
  "id": "rbac_group_01UvWxYzAbCdEfGhIjKlMn",
  "name": "Engineering",
  "source_type": "direct",
  "role_ids": [],
  "created_at": "2026-07-09T18:00:00Z",
  "updated_at": "2026-07-09T18:00:00Z"
}
```

### Rename a group

`POST /v1/organizations/rbac_groups/{rbac_group_id}` updates the group. `name` is the only field this endpoint can change. Requires the `write:rbac_groups` scope.

For complete parameter details and response schemas, see [Update group](https://platform.claude.com/docs/en/api/beta/organization/rbac_groups/update) in the API reference.

<CodeGroup>
  ```bash cURL
  curl -X POST "https://api.anthropic.com/v1/organizations/rbac_groups/rbac_group_01UvWxYzAbCdEfGhIjKlMn" \
    -H "content-type: application/json" \
    -H "x-api-key: $ANTHROPIC_API_KEY" \
    -H "anthropic-version: 2026-10-21" \
    -d '{"name": "Platform Engineering"}'
  ```

  ```bash CLI
  ant beta:organization:rbac-groups update \
    --rbac-group-id rbac_group_01UvWxYzAbCdEfGhIjKlMn \
    --name "Platform Engineering"
  ```

  ```python Python
  client = anthropic.Anthropic()

  group = client.beta.organization.rbac_groups.update(
      "rbac_group_01UvWxYzAbCdEfGhIjKlMn", name="Platform Engineering"
  )

  print(f"id: {group.id}")
  print(f"name: {group.name}")
  ```

  ```typescript TypeScript
  const client = new Anthropic();

  const group = await client.beta.organization.rbacGroups.update(
    "rbac_group_01UvWxYzAbCdEfGhIjKlMn",
    { name: "Platform Engineering" }
  );

  console.log(`id: ${group.id}`);
  console.log(`name: ${group.name}`);
  ```

  ```csharp C#
  AnthropicClient client = new();

  var group = await client.Beta.Organization.RbacGroups.Update(
      "rbac_group_01UvWxYzAbCdEfGhIjKlMn",
      new() { Name = "Platform Engineering" }
  );

  Console.WriteLine($"id: {group.ID}");
  Console.WriteLine($"name: {group.Name}");
  ```

  ```go Go
  client := anthropic.NewClient()

  group, err := client.Beta.Organization.RBACGroups.Update(
  	context.Background(),
  	"rbac_group_01UvWxYzAbCdEfGhIjKlMn",
  	anthropic.BetaOrganizationRBACGroupUpdateParams{
  		Name: anthropic.String("Platform Engineering"),
  	},
  )
  if err != nil {
  	log.Fatal(err)
  }

  fmt.Printf("id: %s\n", group.ID)
  fmt.Printf("name: %s\n", group.Name)
  ```

  ```java Java
  import com.anthropic.models.beta.organization.rbacgroups.RbacGroupUpdateParams;

  void main() {
      AnthropicClient client = AnthropicOkHttpClient.fromEnv();

      var params = RbacGroupUpdateParams.builder()
          .name("Platform Engineering")
          .build();
      var group = client.beta().organization().rbacGroups()
          .update("rbac_group_01UvWxYzAbCdEfGhIjKlMn", params);

      IO.println("id: " + group.id());
      IO.println("name: " + group.name());
  }
  ```

  ```php PHP
  $client = new Client();

  $group = $client->beta->organization->rbacGroups->update(
      rbacGroupID: 'rbac_group_01UvWxYzAbCdEfGhIjKlMn',
      name: 'Platform Engineering',
  );

  echo "id: {$group->id}\n";
  echo "name: {$group->name}\n";
  ```

  ```ruby Ruby
  client = Anthropic::Client.new

  rbac_group_id = "rbac_group_01UvWxYzAbCdEfGhIjKlMn"
  group = client.beta.organization.rbac_groups.update(rbac_group_id, name: "Platform Engineering")

  puts "id: #{group.id}"
  puts "name: #{group.name}"
  ```

  ```rust Rust
  let client = Client::from_env()?;

  let params = RbacGroupUpdateParams::new("rbac_group_01UvWxYzAbCdEfGhIjKlMn")
      .name("Platform Engineering");
  let group = client
      .beta()
      .organization()
      .rbac_groups()
      .update(params)
      .await?;

  println!("id: {}", group.id);
  println!("name: {}", group.name);
  ```
</CodeGroup>

### Delete a group

`DELETE /v1/organizations/rbac_groups/{rbac_group_id}` deletes the group. Its members remain members of their organizations, but they lose the permissions of its attached roles, and a group [spend limit](https://platform.claude.com/docs/en/manage-claude/spend-limits-api), if one existed, stops applying to them. Requires the `write:rbac_groups` scope.

For complete parameter details and response schemas, see [Delete group](https://platform.claude.com/docs/en/api/beta/organization/rbac_groups/delete) in the API reference.

<CodeGroup>
  ```bash cURL
  curl -X DELETE "https://api.anthropic.com/v1/organizations/rbac_groups/rbac_group_01UvWxYzAbCdEfGhIjKlMn" \
    -H "x-api-key: $ANTHROPIC_API_KEY" \
    -H "anthropic-version: 2026-10-21"
  ```

  ```bash CLI
  ant beta:organization:rbac-groups delete \
    --rbac-group-id rbac_group_01UvWxYzAbCdEfGhIjKlMn
  ```

  ```python Python
  client = anthropic.Anthropic()

  deleted_group = client.beta.organization.rbac_groups.delete(
      "rbac_group_01UvWxYzAbCdEfGhIjKlMn"
  )

  print(f"id: {deleted_group.id}")
  ```

  ```typescript TypeScript
  const client = new Anthropic();

  const deletedGroup = await client.beta.organization.rbacGroups.delete(
    "rbac_group_01UvWxYzAbCdEfGhIjKlMn"
  );

  console.log(`id: ${deletedGroup.id}`);
  ```

  ```csharp C#
  AnthropicClient client = new();

  var deletedGroup = await client.Beta.Organization.RbacGroups.Delete(
      "rbac_group_01UvWxYzAbCdEfGhIjKlMn"
  );

  Console.WriteLine($"id: {deletedGroup.ID}");
  ```

  ```go Go
  client := anthropic.NewClient()

  deletedGroup, err := client.Beta.Organization.RBACGroups.Delete(context.Background(), "rbac_group_01UvWxYzAbCdEfGhIjKlMn")
  if err != nil {
  	log.Fatal(err)
  }

  fmt.Printf("id: %s\n", deletedGroup.ID)
  ```

  ```java Java
  AnthropicClient client = AnthropicOkHttpClient.fromEnv();

  var deletedGroup = client.beta().organization().rbacGroups()
      .delete("rbac_group_01UvWxYzAbCdEfGhIjKlMn");

  IO.println("id: " + deletedGroup.id());
  ```

  ```php PHP
  $client = new Client();

  $deletedGroup = $client->beta->organization->rbacGroups->delete(
      rbacGroupID: 'rbac_group_01UvWxYzAbCdEfGhIjKlMn',
  );

  echo "id: {$deletedGroup->id}\n";
  ```

  ```ruby Ruby
  client = Anthropic::Client.new

  rbac_group_id = "rbac_group_01UvWxYzAbCdEfGhIjKlMn"
  deleted_group = client.beta.organization.rbac_groups.delete(rbac_group_id)

  puts "id: #{deleted_group.id}"
  ```

  ```rust Rust
  let client = Client::from_env()?;

  let deleted_group = client
      .beta()
      .organization()
      .rbac_groups()
      .delete("rbac_group_01UvWxYzAbCdEfGhIjKlMn")
      .await?;

  println!("id: {}", deleted_group.rbac_group_id);
  ```
</CodeGroup>

```json
{
  "id": "rbac_group_01UvWxYzAbCdEfGhIjKlMn",
  "type": "rbac_group_deleted"
}
```

### List a group’s members

`GET /v1/organizations/rbac_groups/{rbac_group_id}/members` returns the group’s members (each with their `user_id` and email), oldest first. Only current members of your enterprise’s organizations are returned, so a page might contain fewer than `limit` entries while `has_more` is `true`. Requires the `read:rbac_groups` scope.

For complete parameter details and response schemas, see [List group members](https://platform.claude.com/docs/en/api/beta/organization/rbac_groups/members/list) in the API reference.

<CodeGroup>
  ```bash cURL
  curl "https://api.anthropic.com/v1/organizations/rbac_groups/rbac_group_01UvWxYzAbCdEfGhIjKlMn/members?limit=100" \
    -H "x-api-key: $ANTHROPIC_API_KEY" \
    -H "anthropic-version: 2026-10-21"
  ```

  ```bash CLI
  ant beta:organization:rbac-groups:members list \
    --rbac-group-id rbac_group_01UvWxYzAbCdEfGhIjKlMn \
    --limit 100
  ```

  ```python Python
  client = anthropic.Anthropic()

  members = client.beta.organization.rbac_groups.members.list(
      "rbac_group_01UvWxYzAbCdEfGhIjKlMn", limit=100
  )

  for member in members:
      print(f"{member.user_id}: {member.email}")
  ```

  ```typescript TypeScript
  const client = new Anthropic();

  const members = await client.beta.organization.rbacGroups.members.list(
    "rbac_group_01UvWxYzAbCdEfGhIjKlMn",
    { limit: 100 }
  );

  for await (const member of members) {
    console.log(`${member.user_id}: ${member.email}`);
  }
  ```

  ```csharp C#
  AnthropicClient client = new();

  var page = await client.Beta.Organization.RbacGroups.Members.List(
      "rbac_group_01UvWxYzAbCdEfGhIjKlMn",
      new() { Limit = 100 }
  );

  await foreach (var member in page.Paginate())
  {
      Console.WriteLine($"{member.UserID}: {member.Email}");
  }
  ```

  ```go Go
  client := anthropic.NewClient()

  members := client.Beta.Organization.RBACGroups.Members.ListAutoPaging(
  	context.Background(),
  	"rbac_group_01UvWxYzAbCdEfGhIjKlMn",
  	anthropic.BetaOrganizationRBACGroupMemberListParams{
  		Limit: anthropic.Int(100),
  	},
  )

  for members.Next() {
  	member := members.Current()
  	fmt.Printf("%s: %s\n", member.UserID, member.Email)
  }
  if err := members.Err(); err != nil {
  	log.Fatal(err)
  }
  ```

  ```java Java
  import com.anthropic.models.beta.organization.rbacgroups.members.MemberListParams;

  void main() {
      AnthropicClient client = AnthropicOkHttpClient.fromEnv();

      var params = MemberListParams.builder()
          .limit(100)
          .build();
      var members = client.beta().organization().rbacGroups().members()
          .list("rbac_group_01UvWxYzAbCdEfGhIjKlMn", params);

      for (var member : members.autoPager()) {
          IO.println(member.userId() + ": " + member.email());
      }
  }
  ```

  ```php PHP
  $client = new Client();

  $members = $client->beta->organization->rbacGroups->members->list(
      rbacGroupID: 'rbac_group_01UvWxYzAbCdEfGhIjKlMn',
      limit: 100,
  );

  foreach ($members->pagingEachItem() as $member) {
      echo "{$member->userID}: {$member->email}\n";
  }
  ```

  ```ruby Ruby
  client = Anthropic::Client.new

  rbac_group_id = "rbac_group_01UvWxYzAbCdEfGhIjKlMn"
  members = client.beta.organization.rbac_groups.members.list(rbac_group_id, limit: 100)

  members.auto_paging_each do |member|
    puts "#{member.user_id}: #{member.email}"
  end
  ```

  ```rust Rust
  let client = Client::from_env()?;

  let params = MemberListParams::new("rbac_group_01UvWxYzAbCdEfGhIjKlMn").limit(100);
  let mut members = client
      .beta()
      .organization()
      .rbac_groups()
      .members()
      .list(params)
      .auto_pager();

  while let Some(member) = members.try_next().await? {
      println!("{}: {}", member.user_id, member.email);
  }
  ```
</CodeGroup>

```json
{
  "data": [
    {
      "type": "rbac_group_member",
      "rbac_group_id": "rbac_group_01UvWxYzAbCdEfGhIjKlMn",
      "user_id": "user_01AbCdEfGhIjKlMnOpQrSt",
      "email": "jane@example.com",
      "created_at": "2026-04-07T12:30:00Z"
    }
  ],
  "has_more": false,
  "next_page": null
}
```

### Add a member to a group

`POST /v1/organizations/rbac_groups/{rbac_group_id}/members` adds an organization member to the group by `user_id`. The user must already be a member of one of your enterprise’s organizations (the request returns 404 otherwise), and adding someone who is already in the group returns 400. For `scim` groups, membership is managed in your identity provider and this request returns 400. To assign groups to a person who has not joined yet, use `rbac_group_ids` on [invite creation](https://platform.claude.com/docs/en/manage-claude/user-management#create-an-invite) instead. Requires the `write:rbac_groups` scope.

For complete parameter details and response schemas, see [Add group member](https://platform.claude.com/docs/en/api/beta/organization/rbac_groups/members/add) in the API reference.

<CodeGroup>
  ```bash cURL
  curl -X POST "https://api.anthropic.com/v1/organizations/rbac_groups/rbac_group_01UvWxYzAbCdEfGhIjKlMn/members" \
    -H "content-type: application/json" \
    -H "x-api-key: $ANTHROPIC_API_KEY" \
    -H "anthropic-version: 2026-10-21" \
    -d '{"user_id": "user_01AbCdEfGhIjKlMnOpQrSt"}'
  ```

  ```bash CLI
  ant beta:organization:rbac-groups:members add \
    --rbac-group-id rbac_group_01UvWxYzAbCdEfGhIjKlMn \
    --user-id user_01AbCdEfGhIjKlMnOpQrSt
  ```

  ```python Python
  client = anthropic.Anthropic()

  member = client.beta.organization.rbac_groups.members.add(
      "rbac_group_01UvWxYzAbCdEfGhIjKlMn", user_id="user_01AbCdEfGhIjKlMnOpQrSt"
  )

  print(f"user_id: {member.user_id}")
  print(f"email: {member.email}")
  ```

  ```typescript TypeScript
  const client = new Anthropic();

  const member = await client.beta.organization.rbacGroups.members.add(
    "rbac_group_01UvWxYzAbCdEfGhIjKlMn",
    { user_id: "user_01AbCdEfGhIjKlMnOpQrSt" }
  );

  console.log(`user_id: ${member.user_id}`);
  console.log(`email: ${member.email}`);
  ```

  ```csharp C#
  AnthropicClient client = new();

  var member = await client.Beta.Organization.RbacGroups.Members.Add(
      "rbac_group_01UvWxYzAbCdEfGhIjKlMn",
      new() { UserID = "user_01AbCdEfGhIjKlMnOpQrSt" }
  );

  Console.WriteLine($"user_id: {member.UserID}");
  Console.WriteLine($"email: {member.Email}");
  ```

  ```go Go
  client := anthropic.NewClient()

  member, err := client.Beta.Organization.RBACGroups.Members.Add(
  	context.Background(),
  	"rbac_group_01UvWxYzAbCdEfGhIjKlMn",
  	anthropic.BetaOrganizationRBACGroupMemberAddParams{
  		UserID: "user_01AbCdEfGhIjKlMnOpQrSt",
  	},
  )
  if err != nil {
  	log.Fatal(err)
  }

  fmt.Printf("user_id: %s\n", member.UserID)
  fmt.Printf("email: %s\n", member.Email)
  ```

  ```java Java
  import com.anthropic.models.beta.organization.rbacgroups.members.MemberAddParams;

  void main() {
      AnthropicClient client = AnthropicOkHttpClient.fromEnv();

      var params = MemberAddParams.builder()
          .userId("user_01AbCdEfGhIjKlMnOpQrSt")
          .build();
      var member = client.beta().organization().rbacGroups().members()
          .add("rbac_group_01UvWxYzAbCdEfGhIjKlMn", params);

      IO.println("user_id: " + member.userId());
      IO.println("email: " + member.email());
  }
  ```

  ```php PHP
  $client = new Client();

  $member = $client->beta->organization->rbacGroups->members->add(
      rbacGroupID: 'rbac_group_01UvWxYzAbCdEfGhIjKlMn',
      userID: 'user_01AbCdEfGhIjKlMnOpQrSt',
  );

  echo "user_id: {$member->userID}\n";
  echo "email: {$member->email}\n";
  ```

  ```ruby Ruby
  client = Anthropic::Client.new

  rbac_group_id = "rbac_group_01UvWxYzAbCdEfGhIjKlMn"
  member = client.beta.organization.rbac_groups.members.add(
    rbac_group_id,
    user_id: "user_01AbCdEfGhIjKlMnOpQrSt"
  )

  puts "user_id: #{member.user_id}"
  puts "email: #{member.email}"
  ```

  ```rust Rust
  let client = Client::from_env()?;

  let params = MemberAddParams::builder()
      .rbac_group_id("rbac_group_01UvWxYzAbCdEfGhIjKlMn")
      .user_id("user_01AbCdEfGhIjKlMnOpQrSt")
      .build();
  let member = client
      .beta()
      .organization()
      .rbac_groups()
      .members()
      .add(params)
      .await?;

  println!("user_id: {}", member.user_id);
  println!("email: {}", member.email);
  ```
</CodeGroup>

```json
{
  "type": "rbac_group_member",
  "rbac_group_id": "rbac_group_01UvWxYzAbCdEfGhIjKlMn",
  "user_id": "user_01AbCdEfGhIjKlMnOpQrSt",
  "email": "jane@example.com",
  "created_at": "2026-07-09T18:00:00Z"
}
```

### Remove a member from a group

`DELETE /v1/organizations/rbac_groups/{rbac_group_id}/members/{user_id}` removes the member from the group; they remain a member of their organization. The request returns 404 if the user is not a member of the group, and 400 for `scim` groups, whose membership is managed in your identity provider. Requires the `write:rbac_groups` scope.

For complete parameter details and response schemas, see [Remove group member](https://platform.claude.com/docs/en/api/beta/organization/rbac_groups/members/remove) in the API reference.

<CodeGroup>
  ```bash cURL
  curl -X DELETE "https://api.anthropic.com/v1/organizations/rbac_groups/rbac_group_01UvWxYzAbCdEfGhIjKlMn/members/user_01AbCdEfGhIjKlMnOpQrSt" \
    -H "x-api-key: $ANTHROPIC_API_KEY" \
    -H "anthropic-version: 2026-10-21"
  ```

  ```bash CLI
  ant beta:organization:rbac-groups:members remove \
    --rbac-group-id rbac_group_01UvWxYzAbCdEfGhIjKlMn \
    --user-id user_01AbCdEfGhIjKlMnOpQrSt
  ```

  ```python Python
  client = anthropic.Anthropic()

  removed_member = client.beta.organization.rbac_groups.members.remove(
      "user_01AbCdEfGhIjKlMnOpQrSt", rbac_group_id="rbac_group_01UvWxYzAbCdEfGhIjKlMn"
  )

  print(f"user_id: {removed_member.user_id}")
  ```

  ```typescript TypeScript
  const client = new Anthropic();

  const removedMember = await client.beta.organization.rbacGroups.members.remove(
    "user_01AbCdEfGhIjKlMnOpQrSt",
    { rbac_group_id: "rbac_group_01UvWxYzAbCdEfGhIjKlMn" }
  );

  console.log(`user_id: ${removedMember.user_id}`);
  ```

  ```csharp C#
  AnthropicClient client = new();

  var removedMember = await client.Beta.Organization.RbacGroups.Members.Remove(
      "user_01AbCdEfGhIjKlMnOpQrSt",
      new() { RbacGroupID = "rbac_group_01UvWxYzAbCdEfGhIjKlMn" }
  );

  Console.WriteLine($"user_id: {removedMember.UserID}");
  ```

  ```go Go
  client := anthropic.NewClient()

  removedMember, err := client.Beta.Organization.RBACGroups.Members.Remove(
  	context.Background(),
  	"user_01AbCdEfGhIjKlMnOpQrSt",
  	anthropic.BetaOrganizationRBACGroupMemberRemoveParams{
  		RBACGroupID: "rbac_group_01UvWxYzAbCdEfGhIjKlMn",
  	},
  )
  if err != nil {
  	log.Fatal(err)
  }

  fmt.Printf("user_id: %s\n", removedMember.UserID)
  ```

  ```java Java
  import com.anthropic.models.beta.organization.rbacgroups.members.MemberRemoveParams;

  void main() {
      AnthropicClient client = AnthropicOkHttpClient.fromEnv();

      var params = MemberRemoveParams.builder()
          .rbacGroupId("rbac_group_01UvWxYzAbCdEfGhIjKlMn")
          .build();
      var removedMember = client.beta().organization().rbacGroups().members()
          .remove("user_01AbCdEfGhIjKlMnOpQrSt", params);

      IO.println("user_id: " + removedMember.userId());
  }
  ```

  ```php PHP
  $client = new Client();

  $removedMember = $client->beta->organization->rbacGroups->members->remove(
      userID: 'user_01AbCdEfGhIjKlMnOpQrSt',
      rbacGroupID: 'rbac_group_01UvWxYzAbCdEfGhIjKlMn',
  );

  echo "user_id: {$removedMember->userID}\n";
  ```

  ```ruby Ruby
  client = Anthropic::Client.new

  rbac_group_id = "rbac_group_01UvWxYzAbCdEfGhIjKlMn"
  removed_member = client.beta.organization.rbac_groups.members.remove(
    "user_01AbCdEfGhIjKlMnOpQrSt",
    rbac_group_id: rbac_group_id
  )

  puts "user_id: #{removed_member.user_id}"
  ```

  ```rust Rust
  let client = Client::from_env()?;

  let params = MemberRemoveParams::builder()
      .rbac_group_id("rbac_group_01UvWxYzAbCdEfGhIjKlMn")
      .user_id("user_01AbCdEfGhIjKlMnOpQrSt")
      .build();
  let removed_member = client
      .beta()
      .organization()
      .rbac_groups()
      .members()
      .remove(params)
      .await?;

  println!("user_id: {}", removed_member.user_id);
  ```
</CodeGroup>

```json
{
  "rbac_group_id": "rbac_group_01UvWxYzAbCdEfGhIjKlMn",
  "user_id": "user_01AbCdEfGhIjKlMnOpQrSt",
  "type": "rbac_group_member_deleted"
}
```

## Custom roles

Custom roles are read-only through the API: these endpoints catalog your organization’s custom roles (defined in [claude.ai organization settings](https://claude.ai/admin-settings) or provisioned by Anthropic) and the permissions each role grants. Custom-role reads accept the `read:members` scope and work with an organization-level key, and the catalog returned is your organization’s own.

Read a role’s name from its `display_name` field. For a role provisioned by Anthropic, `display_name` can differ from the label claude.ai shows, and Anthropic might change the name. To keep a lasting reference to a role, store its `id`.

### List roles

`GET /v1/organizations/rbac_roles` returns your organization’s custom roles. Requires the `read:members` scope.

For complete parameter details and response schemas, see [List roles](https://platform.claude.com/docs/en/api/beta/organization/rbac_roles/list) in the API reference.

<CodeGroup>
  ```bash cURL
  curl "https://api.anthropic.com/v1/organizations/rbac_roles?limit=20" \
    -H "x-api-key: $ANTHROPIC_API_KEY" \
    -H "anthropic-version: 2026-10-21"
  ```

  ```bash CLI
  ant beta:organization:rbac-roles list --limit 20
  ```

  ```python Python
  client = anthropic.Anthropic()

  roles = client.beta.organization.rbac_roles.list(limit=20)

  for role in roles:
      print(f"{role.id}: {role.display_name}")
  ```

  ```typescript TypeScript
  const client = new Anthropic();

  const roles = await client.beta.organization.rbacRoles.list({ limit: 20 });

  for await (const role of roles) {
    console.log(`${role.id}: ${role.display_name}`);
  }
  ```

  ```csharp C#
  AnthropicClient client = new();

  var page = await client.Beta.Organization.RbacRoles.List(new() { Limit = 20 });

  await foreach (var role in page.Paginate())
  {
      Console.WriteLine($"{role.ID}: {role.DisplayName}");
  }
  ```

  ```go Go
  client := anthropic.NewClient()

  roles := client.Beta.Organization.RBACRoles.ListAutoPaging(context.Background(), anthropic.BetaOrganizationRBACRoleListParams{
  	Limit: anthropic.Int(20),
  })

  for roles.Next() {
  	role := roles.Current()
  	fmt.Printf("%s: %s\n", role.ID, role.DisplayName)
  }
  if err := roles.Err(); err != nil {
  	log.Fatal(err)
  }
  ```

  ```java Java
  import com.anthropic.models.beta.organization.rbacroles.RbacRoleListParams;

  void main() {
      AnthropicClient client = AnthropicOkHttpClient.fromEnv();

      var params = RbacRoleListParams.builder()
          .limit(20)
          .build();
      var roles = client.beta().organization().rbacRoles().list(params);

      for (var role : roles.autoPager()) {
          IO.println(role.id() + ": " + role.displayName());
      }
  }
  ```

  ```php PHP
  $client = new Client();

  $roles = $client->beta->organization->rbacRoles->list(limit: 20);

  foreach ($roles->pagingEachItem() as $role) {
      echo "{$role->id}: {$role->displayName}\n";
  }
  ```

  ```ruby Ruby
  client = Anthropic::Client.new

  roles = client.beta.organization.rbac_roles.list(limit: 20)

  roles.auto_paging_each do |role|
    puts "#{role.id}: #{role.display_name}"
  end
  ```

  ```rust Rust
  let client = Client::from_env()?;

  let params = RbacRoleListParams::new().limit(20);
  let mut roles = client
      .beta()
      .organization()
      .rbac_roles()
      .list(params)
      .auto_pager();

  while let Some(role) = roles.try_next().await? {
      println!("{}: {}", role.id, role.display_name);
  }
  ```
</CodeGroup>

```json
{
  "data": [
    {
      "type": "rbac_role",
      "id": "rbac_role_01CdEfGhIjKlMnOpQrStUv",
      "display_name": "Engineering base",
      "created_at": "2026-03-18T10:01:42Z",
      "updated_at": "2026-05-02T08:55:09Z"
    }
  ],
  "has_more": false,
  "next_page": null
}
```

### Get a role

`GET /v1/organizations/rbac_roles/{rbac_role_id}` returns one role by ID. Requires the `read:members` scope.

For complete parameter details and response schemas, see [Get role](https://platform.claude.com/docs/en/api/beta/organization/rbac_roles/retrieve) in the API reference.

<CodeGroup>
  ```bash cURL
  curl "https://api.anthropic.com/v1/organizations/rbac_roles/rbac_role_01CdEfGhIjKlMnOpQrStUv" \
    -H "x-api-key: $ANTHROPIC_API_KEY" \
    -H "anthropic-version: 2026-10-21"
  ```

  ```bash CLI
  ant beta:organization:rbac-roles retrieve \
    --rbac-role-id rbac_role_01CdEfGhIjKlMnOpQrStUv
  ```

  ```python Python
  client = anthropic.Anthropic()

  role = client.beta.organization.rbac_roles.retrieve("rbac_role_01CdEfGhIjKlMnOpQrStUv")

  print(f"id: {role.id}")
  print(f"display_name: {role.display_name}")
  ```

  ```typescript TypeScript
  const client = new Anthropic();

  const role = await client.beta.organization.rbacRoles.retrieve(
    "rbac_role_01CdEfGhIjKlMnOpQrStUv"
  );

  console.log(`id: ${role.id}`);
  console.log(`display_name: ${role.display_name}`);
  ```

  ```csharp C#
  AnthropicClient client = new();

  var role = await client.Beta.Organization.RbacRoles.Retrieve("rbac_role_01CdEfGhIjKlMnOpQrStUv");

  Console.WriteLine($"id: {role.ID}");
  Console.WriteLine($"display_name: {role.DisplayName}");
  ```

  ```go Go
  client := anthropic.NewClient()

  role, err := client.Beta.Organization.RBACRoles.Get(context.Background(), "rbac_role_01CdEfGhIjKlMnOpQrStUv")
  if err != nil {
  	log.Fatal(err)
  }

  fmt.Printf("id: %s\n", role.ID)
  fmt.Printf("display_name: %s\n", role.DisplayName)
  ```

  ```java Java
  AnthropicClient client = AnthropicOkHttpClient.fromEnv();

  var role = client.beta().organization().rbacRoles()
      .retrieve("rbac_role_01CdEfGhIjKlMnOpQrStUv");

  IO.println("id: " + role.id());
  IO.println("display_name: " + role.displayName());
  ```

  ```php PHP
  $client = new Client();

  $role = $client->beta->organization->rbacRoles->retrieve(
      rbacRoleID: 'rbac_role_01CdEfGhIjKlMnOpQrStUv',
  );

  echo "id: {$role->id}\n";
  echo "display_name: {$role->displayName}\n";
  ```

  ```ruby Ruby
  client = Anthropic::Client.new

  rbac_role_id = "rbac_role_01CdEfGhIjKlMnOpQrStUv"
  role = client.beta.organization.rbac_roles.retrieve(rbac_role_id)

  puts "id: #{role.id}"
  puts "display_name: #{role.display_name}"
  ```

  ```rust Rust
  let client = Client::from_env()?;

  let role = client
      .beta()
      .organization()
      .rbac_roles()
      .retrieve("rbac_role_01CdEfGhIjKlMnOpQrStUv")
      .await?;

  println!("id: {}", role.id);
  println!("display_name: {}", role.display_name);
  ```
</CodeGroup>

### List a role’s permissions

`GET /v1/organizations/rbac_roles/{rbac_role_id}/permissions` returns the role’s permissions. Each permission pairs a `resource` (what it applies to: the organization’s product features, a connector tool, a connector OAuth scope, one connector, or every connector) with an `action` (what it grants on that resource). Rows for features not enabled for your organization are omitted, so a page might contain fewer than `limit` rows while `has_more` is `true`. Requires the `read:members` scope.

Two `action` values need special care. An `organization` permission whose action is `capability_access_all` (every product feature) or `capability_access_all_ga` (every stable product feature, that is, every feature not labeled beta or research preview) is a blanket grant. It is listed as that single row rather than expanded. A blanket grant covers neither model access nor the `permission_`-prefixed admin-panel permissions, nor `inference_hooks_inspection`, which a role holds only through a row that names it. When you tally what a role grants, treat a blanket row as covering everything its variant describes, not just the features named in other rows.

For complete parameter details and response schemas, see [List role permissions](https://platform.claude.com/docs/en/api/beta/organization/rbac_roles/permissions/list) in the API reference.

<CodeGroup>
  ```bash cURL
  curl "https://api.anthropic.com/v1/organizations/rbac_roles/rbac_role_01CdEfGhIjKlMnOpQrStUv/permissions?limit=20" \
    -H "x-api-key: $ANTHROPIC_API_KEY" \
    -H "anthropic-version: 2026-10-21"
  ```

  ```bash CLI
  ant beta:organization:rbac-roles:permissions list \
    --rbac-role-id rbac_role_01CdEfGhIjKlMnOpQrStUv \
    --limit 20
  ```

  ```python Python
  client = anthropic.Anthropic()

  permissions = client.beta.organization.rbac_roles.permissions.list(
      "rbac_role_01CdEfGhIjKlMnOpQrStUv", limit=20
  )

  for permission in permissions:
      print(permission.action)
  ```

  ```typescript TypeScript
  const client = new Anthropic();

  const permissions = await client.beta.organization.rbacRoles.permissions.list(
    "rbac_role_01CdEfGhIjKlMnOpQrStUv",
    { limit: 20 }
  );

  for await (const permission of permissions) {
    console.log(permission.action);
  }
  ```

  ```csharp C#
  AnthropicClient client = new();

  var page = await client.Beta.Organization.RbacRoles.Permissions.List(
      "rbac_role_01CdEfGhIjKlMnOpQrStUv",
      new() { Limit = 20 }
  );

  await foreach (var permission in page.Paginate())
  {
      Console.WriteLine(permission.Action);
  }
  ```

  ```go Go
  client := anthropic.NewClient()

  permissions := client.Beta.Organization.RBACRoles.Permissions.ListAutoPaging(
  	context.Background(),
  	"rbac_role_01CdEfGhIjKlMnOpQrStUv",
  	anthropic.BetaOrganizationRBACRolePermissionListParams{
  		Limit: anthropic.Int(20),
  	},
  )

  for permissions.Next() {
  	permission := permissions.Current()
  	fmt.Println(permission.Action)
  }
  if err := permissions.Err(); err != nil {
  	log.Fatal(err)
  }
  ```

  ```java Java
  import com.anthropic.models.beta.organization.rbacroles.permissions.PermissionListParams;

  void main() {
      AnthropicClient client = AnthropicOkHttpClient.fromEnv();

      var params = PermissionListParams.builder()
          .limit(20)
          .build();
      var permissions = client.beta().organization().rbacRoles().permissions()
          .list("rbac_role_01CdEfGhIjKlMnOpQrStUv", params);

      for (var permission : permissions.autoPager()) {
          IO.println(permission.action());
      }
  }
  ```

  ```php PHP
  $client = new Client();

  $permissions = $client->beta->organization->rbacRoles->permissions->list(
      rbacRoleID: 'rbac_role_01CdEfGhIjKlMnOpQrStUv',
      limit: 20,
  );

  foreach ($permissions->pagingEachItem() as $permission) {
      echo "{$permission->action}\n";
  }
  ```

  ```ruby Ruby
  client = Anthropic::Client.new

  rbac_role_id = "rbac_role_01CdEfGhIjKlMnOpQrStUv"
  permissions = client.beta.organization.rbac_roles.permissions.list(rbac_role_id, limit: 20)

  permissions.auto_paging_each do |permission|
    puts permission.action
  end
  ```

  ```rust Rust
  let client = Client::from_env()?;

  let params = PermissionListParams::new("rbac_role_01CdEfGhIjKlMnOpQrStUv").limit(20);
  let mut permissions = client
      .beta()
      .organization()
      .rbac_roles()
      .permissions()
      .list(params)
      .auto_pager();

  while let Some(permission) = permissions.try_next().await? {
      println!("{}", permission.action);
  }
  ```
</CodeGroup>

```json
{
  "data": [
    {
      "type": "rbac_role_permission",
      "resource": {
        "type": "organization",
        "organization_id": "12345678-1234-5678-1234-567812345678"
      },
      "action": "capability_access_all_ga"
    },
    {
      "type": "rbac_role_permission",
      "resource": {
        "type": "connector_tool",
        "connector_id": "mcpsrv_01WxYzAbCdEfGhIjKlMnOp",
        "tool_name": "search_tickets"
      },
      "action": "use"
    }
  ],
  "has_more": false,
  "next_page": null
}
```

## Example workflows

### Offboard a departing employee

1. Look up the member by email:

   <CodeGroup>
     ```bash cURL
     curl "https://api.anthropic.com/v1/organizations/users?email=departing@example.com" \
       -H "x-api-key: $ANTHROPIC_API_KEY" \
       -H "anthropic-version: 2026-10-21"
     ```

     ```bash CLI
     ant organization:users list --email departing@example.com
     ```

     ```python Python
     client = anthropic.Anthropic()

     users = client.organization.users.list(email="departing@example.com")

     for user in users:
         print(f"{user.id}: {user.email} ({user.role})")
     ```

     ```typescript TypeScript
     const client = new Anthropic();

     const users = await client.organization.users.list({ email: "departing@example.com" });

     for await (const user of users) {
       console.log(`${user.id}: ${user.email} (${user.role})`);
     }
     ```

     ```csharp C#
     AnthropicClient client = new();

     var page = await client.Organization.Users.List(new() { Email = "departing@example.com" });

     await foreach (var user in page.Paginate())
     {
         Console.WriteLine($"{user.ID}: {user.Email} ({user.Role.Raw()})");
     }
     ```

     ```go Go
     client := anthropic.NewClient()

     users := client.Organization.Users.ListAutoPaging(context.Background(), anthropic.OrganizationUserListParams{
     	Email: anthropic.String("departing@example.com"),
     })

     for users.Next() {
     	user := users.Current()
     	fmt.Printf("%s: %s (%s)\n", user.ID, user.Email, user.Role)
     }
     if err := users.Err(); err != nil {
     	log.Fatal(err)
     }
     ```

     ```java Java
     import com.anthropic.models.organization.users.UserListParams;

     void main() {
         AnthropicClient client = AnthropicOkHttpClient.fromEnv();

         var params = UserListParams.builder()
             .email("departing@example.com")
             .build();
         var users = client.organization().users().list(params);

         for (var user : users.autoPager()) {
             IO.println(user.id() + ": " + user.email() + " (" + user.role().asString() + ")");
         }
     }
     ```

     ```php PHP
     $client = new Client();

     $users = $client->organization->users->list(email: 'departing@example.com');

     foreach ($users->pagingEachItem() as $user) {
         echo "{$user->id}: {$user->email} ({$user->role})\n";
     }
     ```

     ```ruby Ruby
     client = Anthropic::Client.new

     users = client.organization.users.list(email: "departing@example.com")

     users.auto_paging_each do |user|
       puts "#{user.id}: #{user.email} (#{user.role})"
     end
     ```

     ```rust Rust
     let client = Client::from_env()?;

     let params = UserListParams::new().email("departing@example.com");
     let mut users = client.organization().users().list(params).auto_pager();

     while let Some(user) = users.try_next().await? {
         println!("{}: {} ({})", user.id, user.email, user.role);
     }
     ```
   </CodeGroup>

2. Remove them with `DELETE /v1/organizations/users/{user_id}`, using the `id` from the response. Their seat, if any, returns to the pool.

3. If the person had not yet joined, the lookup returns no member; list invites and withdraw their `pending` invite instead.

### Respond to a lost or stolen device

Before you need this workflow, create a key with the `write:members` and `read:members` scopes for the [sign-out endpoint](https://platform.claude.com/docs/en/manage-claude/user-management#sign-a-member-out-everywhere). If you have no key yet, an owner can use the **Sign out everywhere** action on the Members page of [claude.ai organization settings](https://claude.ai/admin-settings) in place of steps 2 to 4. An owner can’t use it on their own account: they sign out their own sessions from their account settings in claude.ai.

1. First, sign the person out of your identity provider, or disable their account there. Otherwise, whoever holds the lost device can sign in to Claude again through that device’s identity provider session or the person’s mailbox.

2. Look up the member by email address, as in step 1 of [Offboard a departing employee](https://platform.claude.com/docs/en/manage-claude/user-management#offboard-a-departing-employee). The email match tolerates variants of the same address, so check that the response is the right person.

3. Sign them out with `POST /v1/organizations/users/{user_id}/sign_out`, using the `id` from the response. [Sign a member out everywhere](https://platform.claude.com/docs/en/manage-claude/user-management#sign-a-member-out-everywhere) lists the headers that the request needs and what it ends.

4. If the request returns 503, send it again until it returns 200. If it returns 400 with `cannot_sign_out_primary_owner`, see [Who you can’t sign out](https://platform.claude.com/docs/en/manage-claude/user-management#who-you-cant-sign-out).

5. Check the [audit log export](https://platform.claude.com/docs/en/manage-claude/compliance-api#export-audit-logs) or [Activity Feed](https://platform.claude.com/docs/en/manage-claude/compliance-activity-feed) for a sign-in after the first request. If you find one, or the person was signing in to an app such as Claude Code, send the request again after 5 minutes. If you can’t send the request, use the **Sign out everywhere** action again instead. This also signs the member out of any session that they have started since, so tell them first.

6. Confirm the sign-out [where it is recorded](https://platform.claude.com/docs/en/manage-claude/user-management#where-the-sign-out-is-recorded), and review [what the request doesn’t end](https://platform.claude.com/docs/en/manage-claude/user-management#what-the-request-doesnt-end).

### Audit group membership

1. List groups and record each group’s `id`, `name`, and `role_ids`.

2. For each group that carries sensitive roles, page through `GET /v1/organizations/rbac_groups/{rbac_group_id}/members` and compare the member emails against your identity provider’s roster.

3. Remove members who should no longer be in the group with `DELETE /v1/organizations/rbac_groups/{rbac_group_id}/members/{user_id}`. For `scim` groups, make the change in your identity provider instead.

For a workflow that combines group membership with a temporary spend limit raise, see [Temporarily raise a member’s spend limit during an incident](https://platform.claude.com/docs/en/manage-claude/spend-limits-api#temporarily-raise-a-members-spend-limit-during-an-incident) on the Spend Limits API page.

## Frequently asked questions

### Is this a different API from the Admin API?

No. The member and invite endpoints are the same `/v1/organizations/` endpoints that Claude Console organizations use; this page documents their Claude Enterprise behavior. The group and custom-role endpoints are part of the same API and exist only for Claude Enterprise organizations. The [availability table](https://platform.claude.com/docs/en/manage-claude/user-management#which-endpoints-can-your-organization-use) shows which endpoints each organization type can call.

### Can the API assign the owner or membership admin role?

No. The API assigns only `user` and `managed`, on invite creation and role updates. Administrative roles are assigned in claude.ai organization settings, and members holding them cannot be modified or removed through the API.

### Can the API create or modify groups?

Yes, with the `write:rbac_groups` scope: create, rename, and delete groups, and add or remove their members. Two things the API cannot change: groups provisioned by your identity provider (`source_type: "scim"`), whose name and membership are owned by the identity provider, and [custom roles](https://platform.claude.com/docs/en/manage-claude/user-management#custom-roles), which are managed in claude.ai organization settings (the API reads them).

### Does an unaccepted invite consume a seat?

On plans with a finite seat pool, yes: a `pending` invite holds a seat. Withdrawing the invite or letting it expire frees the seat. On plans without a seat pool, invites consume nothing.

### Which operations work when your organization uses single sign-on?

If your identity provider provisions users automatically (JIT or SCIM), invite creation returns 400. If it manages roles (advanced SSO or advanced SCIM provisioning), role updates return 400. If it manages membership (SCIM provisioning), member removals return 400. Reads work regardless. So does [signing a member out everywhere](https://platform.claude.com/docs/en/manage-claude/user-management#sign-a-member-out-everywhere), whichever single sign-on mode your organization uses.

### Does signing a member out keep them out?

No. [Signing a member out](https://platform.claude.com/docs/en/manage-claude/user-management#sign-a-member-out-everywhere) ends their sign-in sessions, trusted devices, and OAuth tokens for your organization, but they can sign in again right away. To keep someone out, [remove them](https://platform.claude.com/docs/en/manage-claude/user-management#remove-a-member) or, if your organization requires single sign-on, disable their account in your identity provider. Disabling the account alone might not end sessions that are already open, so first sign the person out of your identity provider, then sign them out of Claude, and then remove them or disable their account.

### What happens to an Admin API key when the person who created it leaves?

The key keeps working. Admin API keys belong to the organization, not to individual users, and a key created in claude.ai does not expire. Removing the creator from the organization or deprovisioning them through your identity provider ends their own access, but not the keys they created. Downgrading their role does not change the keys either: each key stays active with its original scopes.

A key’s secret still works for anyone who has a copy. When you offboard someone who created Admin API keys, create replacement keys and switch your integrations to them, as [Replace an Admin API key](https://platform.claude.com/docs/en/manage-claude/admin-api-keys#replace-an-admin-api-key) describes. Then, delete the old keys in the **Keys** section of the [API settings](https://claude.ai/admin-settings/api-access) page in claude.ai or on the [API keys page of admin.claude.com](https://admin.claude.com/api-keys). The claude.ai page is **API** under **Organization settings**.

## See also

<CardGroup cols={2}>
  <Card title="Admin API keys and tokens" href="https://platform.claude.com/docs/en/manage-claude/admin-api-keys">
    Where to create an Enterprise Admin API key and which scopes to select.
  </Card>

  <Card title="Compliance API" href="https://platform.claude.com/docs/en/manage-claude/compliance-api">
    Audit activity and retrieve or delete user content across your organization.
  </Card>

  <Card title="Usage and Cost Analytics API" href="https://platform.claude.com/docs/en/manage-claude/usage-cost-analytics-api">
    Track token usage and costs for your organization.
  </Card>

  <Card title="Spend Limits API" href="https://platform.claude.com/docs/en/manage-claude/spend-limits-api">
    Set per-member spend limits and review increase requests.
  </Card>
</CardGroup>