---
title: Workspaces
url: https://platform.claude.com/docs/en/manage-claude/workspaces
description: Organize API keys, manage team access, and control costs with workspaces.
---

Workspaces provide a way to organize your API usage within an organization. Use workspaces to separate different projects, environments, or teams while maintaining centralized billing and administration.

## How workspaces work

Every organization has a **default workspace** that cannot be renamed, archived, or deleted. It has no member list of its own, because access to it follows each member’s organization role. When you create additional workspaces, you can assign members, service accounts, Developer API keys, and resource limits to each one.

Key characteristics:

* **Workspace identifiers** use the `wrkspc_` prefix (for example, `wrkspc_01JwQvzr7rXLA5AGx3HKfFUJ`).

* **Maximum 1,000 workspaces** for each organization by default (archived workspaces and the default workspace don’t count). Creating a workspace at the limit returns a `400` error with the message `Workspace limit reached`. Contact your account team if you need more.

* **The default workspace** has a `wrkspc_` ID like any other workspace:

  * API responses carry that ID in the [`anthropic-workspace-id` response header](https://platform.claude.com/docs/en/manage-claude/workspaces#identify-the-workspace-behind-an-api-response). [Get Workspace](https://platform.claude.com/docs/en/api/organization/workspaces/retrieve) and [Update Workspace](https://platform.claude.com/docs/en/api/organization/workspaces/update) accept it, but Update Workspace rejects a new name for the default workspace.
  * [List Workspaces](https://platform.claude.com/docs/en/api/organization/workspaces/list) includes the default workspace only when you pass `include_default=true`.
  * The [Usage and Cost Analytics API](https://platform.claude.com/docs/en/manage-claude/usage-cost-analytics-api) reports its usage and cost under that ID. The legacy [Usage and Cost API](https://platform.claude.com/docs/en/manage-claude/usage-cost-api) reports show `null` for its `workspace_id`.
  * For a Developer API key scoped to the default workspace, the key’s `scope` field carries that ID.

* **Developer API keys** are scoped to one workspace or to the organization. A key scoped to a workspace can only access resources within that workspace. With a key scoped to the organization, send a [workspace ID header](https://platform.claude.com/docs/en/manage-claude/api-keys#select-a-workspace) on each Claude API request to choose the workspace. For the key types, see [Key types](https://platform.claude.com/docs/en/manage-claude/api-keys#key-types) on the Developer API keys page.

### Claude Code workspace

When a member of your organization first signs in to [Claude Code](https://code.claude.com/docs/en/overview) with their Claude Console account, Anthropic automatically creates a **Claude Code** workspace in the organization and adds that member to it. Every subsequent member who signs in to Claude Code is added the same way.

The Claude Code workspace keeps Claude Code traffic separate from your other API workloads:

* Claude Code mints a per-user API key in this workspace at sign-in. You cannot create keys in it manually from the Console.
* A Claude Code key stops working if its owner is removed from the workspace or organization, unlike a workspace key.
* Claude Code usage is rate-limited separately, and admins can cap its share of the organization’s limits under [Rate limits in the Claude Console](https://platform.claude.com/spending/rate-limits).
* It is the only workspace that supports per-user monthly spend limits.

<Warning>
  Archiving the Claude Code workspace disables Claude Code sign-in through Console billing for the whole organization.
</Warning>

## Workspace roles and permissions

Members can have different roles in each workspace, allowing fine-grained access control.

| Role | Permissions |
| ----- | ----- |
| Workspace User | Use playground only |
| Workspace Limited Developer | Create and manage API keys, use the API (with some limits in the Claude Console, listed after this table) |
| Workspace Developer | Create and manage API keys, use the API |
| Workspace Admin | Manage workspace settings and members (adding service accounts also requires the organization developer or admin role) |
| Workspace Billing | View workspace billing information (inherited from organization billing role) |

The following limits apply only to the Claude Console’s interface, not to the API. In the Console, a Workspace Limited Developer cannot:

* Open or start sessions, open memory stores, or manage deployments for [Claude Managed Agents](https://platform.claude.com/docs/en/managed-agents/overview)
* Download or delete files on the [Files](https://platform.claude.com/files) page

These limits help keep members from seeing session content by accident. They aren’t a security control. With an API key or [`ant auth login`](https://platform.claude.com/docs/en/cli-sdks-libraries/cli/authentication#interactive-login), a Workspace Limited Developer has the same access as a Workspace Developer. In the Admin API, the Workspace Limited Developer role is `workspace_restricted_developer`.

### Role inheritance

* **Organization admins** automatically receive Workspace Admin access to all workspaces.
* **Organization billing members** automatically receive Workspace Billing access to all workspaces.
* **Organization users and developers** must be explicitly added to each workspace.
* **Service accounts** are added to workspaces on the [Service accounts](https://platform.claude.com/keys/service-accounts) page (`platform.claude.com/keys/service-accounts`) in the Claude Console: select **Add to workspace** in the account’s menu or on its own page. To see the accounts in one workspace, filter the list by workspace. To add one, you must be an organization admin, or an organization developer who is a Workspace Admin in that workspace.

<Note>
  The Workspace Billing role cannot be manually assigned. It’s inherited from having the organization billing role.
</Note>

### Key creation by role

Workspace Limited Developers, Workspace Developers, and Workspace Admins can create two [key types](https://platform.claude.com/docs/en/manage-claude/api-keys#key-types) in their workspace: personal keys and legacy workspace keys. The [Claude Code workspace](https://platform.claude.com/docs/en/manage-claude/workspaces#claude-code-workspace) is an exception. A member’s [organization role](https://platform.claude.com/docs/en/manage-claude/admin-api#organization-roles-and-permissions) determines whether they can create service account keys, keys for the default workspace, or keys scoped to the organization. See [Who can create which key](https://platform.claude.com/docs/en/manage-claude/api-keys#who-can-create-which-key) on the Developer API keys page.

### Access on cloud platforms

On the following platforms, your cloud provider’s identity and access management (IAM) controls who can call the API in a workspace. You don’t assign members or [workspace roles](https://platform.claude.com/docs/en/manage-claude/workspaces#workspace-roles-and-permissions), even in the Claude Console.

* **Claude Platform on AWS:** A request names its workspace in the `anthropic-workspace-id` header. IAM policies that name the workspace’s [Amazon Resource Name (ARN)](https://platform.claude.com/docs/en/build-with-claude/claude-platform-on-aws#workspace-scoping) grant or deny access to that workspace.

  * If you use a workspace for each of your customers, these policies can limit each IAM principal to one customer’s workspace.
  * A Claude Console session covers the whole organization, and some Console pages [bypass IAM checks](https://platform.claude.com/docs/en/api/claude-platform-on-aws-iam-actions#console-access).

* **Claude Models on Google Cloud (Anthropic managed):** A request names its workspace in the [base URL](https://platform.claude.com/docs/en/build-with-claude/claude-models-on-google-cloud/anthropic-managed#making-requests). You grant [IAM roles](https://platform.claude.com/docs/en/build-with-claude/claude-models-on-google-cloud/anthropic-managed#iam-roles) on your Google Cloud project, so a role applies to every workspace in that project.

  * Workspaces in that project keep resources apart, but they don’t limit who can read, use, or manage those resources.
  * When people or services must not reach certain resources, keep those resources in a separate project. Each project has its own Anthropic organization, so repeat the [account setup](https://platform.claude.com/docs/en/build-with-claude/claude-models-on-google-cloud/anthropic-managed#set-up-your-account) in each project, starting from step 2 (enabling the services).
  * If you use a workspace for each of your customers, separation depends on your application sending the right workspace ID.

## Managing workspaces

<Note>
  Only organization admins can create workspaces. Organization users and developers must be added to workspaces by an admin.
</Note>

### Using the Console

Create and manage workspaces on the [Workspaces](https://platform.claude.com/settings/workspaces) page in the Claude Console.

#### Create a workspace

<Steps>
  <Step title="Open workspace settings">
    In the Claude Console, go to the [Workspaces](https://platform.claude.com/settings/workspaces) page (`platform.claude.com/settings/workspaces`).
  </Step>

  <Step title="Open the Create workspace page">
    Click **Create workspace** to open the [Create workspace](https://platform.claude.com/settings/workspaces/new) page (`platform.claude.com/settings/workspaces/new`) in the Console.
  </Step>

  <Step title="Configure the workspace">
    Enter a workspace name and select a color for visual identification.
  </Step>

  <Step title="Create the workspace">
    Click **Create workspace** to finalize.
  </Step>
</Steps>

<Tip>
  To switch between workspaces in the Console, open a page that belongs to a workspace, such as [Files](https://platform.claude.com/files) (`platform.claude.com/files`), and use the workspace picker in the sidebar.
</Tip>

#### Edit workspace details

To modify a workspace’s name or color:

1. Select the workspace from the list.
2. Open the **More actions** menu (three dots) and select **Edit details**.
3. Update the name or color and save your changes.

<Note>
  The default workspace cannot be renamed, archived, or deleted.
</Note>

#### Add members to a workspace

1. In the Claude Console, go to the [Members](https://platform.claude.com/settings/members) page (`platform.claude.com/settings/members`).
2. Click **Add to workspace**.
3. Select the workspace, the organization member to add, and their [workspace role](https://platform.claude.com/docs/en/manage-claude/workspaces#workspace-roles-and-permissions).
4. Click **Add to workspace** to confirm.

#### Remove members from a workspace

1. On the [Members](https://platform.claude.com/settings/members) page in the Claude Console, select the workspace from the **Workspace** dropdown menu. If it shows **All**, **Remove member** removes the member from your organization instead.
2. At the end of the member’s row, open the **More actions** menu (three dots) and select **Remove member**.
3. Click **Remove** to confirm.

<Note>
  Organization admins and billing members cannot be removed from workspaces while they hold those organization roles.
</Note>

#### Set workspace limits

You set a workspace’s spend limits and rate limits on different Console pages. For the steps, see [Setting workspace limits](https://platform.claude.com/docs/en/manage-claude/workspaces#setting-workspace-limits).

#### Archive a workspace

<Warning>
  Archiving a workspace can’t be undone. Within seconds, it archives every Developer API key created for that workspace. Keys scoped to the organization can no longer act in the workspace.
</Warning>

If you archive the Claude Code workspace, members of your organization can no longer sign in to Claude Code through Console billing. See this page’s [Claude Code workspace](https://platform.claude.com/docs/en/manage-claude/workspaces#claude-code-workspace) section.

To archive a workspace, open its **More actions** menu (three dots) and select **Archive workspace**. Archiving deactivates the workspace and keeps its historical data for reporting.

The Admin API still lists the workspace’s keys, marked as archived.

### Using the Admin API

Programmatically manage workspaces using the [Admin API](https://platform.claude.com/docs/en/manage-claude/admin-api).

<Check>
  **Admin API credentials required.** These endpoints are part of the Admin API.
</Check>

Authenticate with a [Console Admin API key](https://platform.claude.com/docs/en/manage-claude/admin-api-keys) or an access token with the `org:admin` scope. You can also use a personal or service account key scoped to the organization. A personal or service account key has the permissions of its user or service account. Keys scoped to a single workspace, including workspace keys, don’t work. See [Admin API authentication](https://platform.claude.com/docs/en/manage-claude/admin-api#authentication).

On Claude Models on Google Cloud (Anthropic managed) and Claude Platform on AWS, use the platform’s base URL and credentials instead. See the Admin API page’s [Cloud platforms](https://platform.claude.com/docs/en/manage-claude/admin-api#cloud-platforms) section.

The following examples read the Admin API key from the `ANTHROPIC_API_KEY` environment variable. The SDK exposes these endpoints under `client.organization.workspaces` (csharp, go: `client.Organization.Workspaces`; java, rust: `client.organization().workspaces()`; php: `$client->organization->workspaces`).

Create a workspace:

<CodeGroup>
  ```bash cURL
  curl -X POST "https://api.anthropic.com/v1/organizations/workspaces" \
    -H "x-api-key: $ANTHROPIC_API_KEY" \
    -H "anthropic-version: 2026-10-21" \
    -H "content-type: application/json" \
    -d '{"name": "Production"}'
  ```

  ```bash CLI
  ant organization:workspaces create --name Production
  ```

  ```python Python
  client = anthropic.Anthropic()

  workspace = client.organization.workspaces.create(name="Production")

  print(f"id: {workspace.id}")
  print(f"name: {workspace.name}")
  ```

  ```typescript TypeScript
  const client = new Anthropic();

  const workspace = await client.organization.workspaces.create({ name: "Production" });

  console.log(`id: ${workspace.id}`);
  console.log(`name: ${workspace.name}`);
  ```

  ```csharp C#
  AnthropicClient client = new();

  var workspace = await client.Organization.Workspaces.Create(new()
  {
      Name = "Production"
  });

  Console.WriteLine($"id: {workspace.ID}");
  Console.WriteLine($"name: {workspace.Name}");
  ```

  ```go Go
  client := anthropic.NewClient()

  workspace, err := client.Organization.Workspaces.New(context.Background(), anthropic.OrganizationWorkspaceNewParams{
  	Name: "Production",
  })
  if err != nil {
  	log.Fatal(err)
  }

  fmt.Printf("id: %s\n", workspace.ID)
  fmt.Printf("name: %s\n", workspace.Name)
  ```

  ```java Java
  import com.anthropic.models.organization.workspaces.WorkspaceCreateParams;

  void main() {
      AnthropicClient client = AnthropicOkHttpClient.fromEnv();

      var params = WorkspaceCreateParams.builder()
          .name("Production")
          .build();
      var workspace = client.organization().workspaces().create(params);

      IO.println("id: " + workspace.id());
      IO.println("name: " + workspace.name());
  }
  ```

  ```php PHP
  $client = new Client();

  $workspace = $client->organization->workspaces->create(
      name: 'Production',
  );

  echo "id: {$workspace->id}\n";
  echo "name: {$workspace->name}\n";
  ```

  ```ruby Ruby
  client = Anthropic::Client.new

  workspace = client.organization.workspaces.create(name: "Production")

  puts "id: #{workspace.id}"
  puts "name: #{workspace.name}"
  ```

  ```rust Rust
  // cargo add anthropic --features admin
  let client = Client::from_env()?;

  let params = WorkspaceCreateParams::new("Production");
  let workspace = client.organization().workspaces().create(params).await?;

  println!("id: {}", workspace.id);
  println!("name: {}", workspace.name);
  ```
</CodeGroup>

List workspaces:

<CodeGroup>
  ```bash cURL
  # Returns one page.
  curl "https://api.anthropic.com/v1/organizations/workspaces?limit=10&include_archived=false" \
    -H "x-api-key: $ANTHROPIC_API_KEY" \
    -H "anthropic-version: 2026-10-21"
  ```

  ```bash CLI
  ant organization:workspaces list --limit 10 --include-archived=false
  ```

  ```python Python
  client = anthropic.Anthropic()

  workspaces = client.organization.workspaces.list(limit=10, include_archived=False)

  # Automatically fetches more pages as needed, so `limit` sets the page size, not the total.
  for workspace in workspaces:
      print(f"{workspace.id}: {workspace.name}")
  ```

  ```typescript TypeScript
  const client = new Anthropic();

  const workspaces = await client.organization.workspaces.list({
    limit: 10,
    include_archived: false
  });

  // Automatically fetches more pages as needed, so `limit` sets the page size, not the total.
  for await (const workspace of workspaces) {
    console.log(`${workspace.id}: ${workspace.name}`);
  }
  ```

  ```csharp C#
  AnthropicClient client = new();

  var workspaces = await client.Organization.Workspaces.List(new()
  {
      Limit = 10,
      IncludeArchived = false
  });

  // Automatically fetches more pages as needed, so `Limit` sets the page size, not the total.
  await foreach (var workspace in workspaces.Paginate())
  {
      Console.WriteLine($"{workspace.ID}: {workspace.Name}");
  }
  ```

  ```go Go
  client := anthropic.NewClient()

  workspaces := client.Organization.Workspaces.ListAutoPaging(context.Background(), anthropic.OrganizationWorkspaceListParams{
  	Limit:           anthropic.Int(10),
  	IncludeArchived: anthropic.Bool(false),
  })

  // Automatically fetches more pages as needed, so `Limit` sets the page size, not the total.
  for workspaces.Next() {
  	workspace := workspaces.Current()
  	fmt.Printf("%s: %s\n", workspace.ID, workspace.Name)
  }
  if err := workspaces.Err(); err != nil {
  	log.Fatal(err)
  }
  ```

  ```java Java
  import com.anthropic.models.organization.workspaces.WorkspaceListParams;

  void main() {
      AnthropicClient client = AnthropicOkHttpClient.fromEnv();

      var params = WorkspaceListParams.builder()
          .limit(10)
          .includeArchived(false)
          .build();
      var workspaces = client.organization().workspaces().list(params);

      // Automatically fetches more pages as needed, so `limit` sets the page size, not the total.
      for (var workspace : workspaces.autoPager()) {
          IO.println(workspace.id() + ": " + workspace.name());
      }
  }
  ```

  ```php PHP
  $client = new Client();

  $workspaces = $client->organization->workspaces->list(
      limit: 10,
      includeArchived: false,
  );

  // Automatically fetches more pages as needed, so `limit` sets the page size, not the total.
  foreach ($workspaces->pagingEachItem() as $workspace) {
      echo "{$workspace->id}: {$workspace->name}\n";
  }
  ```

  ```ruby Ruby
  client = Anthropic::Client.new

  workspaces = client.organization.workspaces.list(limit: 10, include_archived: false)

  # Automatically fetches more pages as needed, so `limit` sets the page size, not the total.
  workspaces.auto_paging_each do |workspace|
    puts "#{workspace.id}: #{workspace.name}"
  end
  ```

  ```rust Rust
  let client = Client::from_env()?;

  let params = WorkspaceListParams::new().limit(10).include_archived(false);
  let mut workspaces = client.organization().workspaces().list(params).auto_pager();

  // Automatically fetches more pages as needed, so `limit` sets the page size, not the total.
  while let Some(workspace) = workspaces.try_next().await? {
      println!("{}: {}", workspace.id, workspace.name);
  }
  ```
</CodeGroup>

Archive a workspace:

<CodeGroup>
  ```bash cURL
  curl -X POST "https://api.anthropic.com/v1/organizations/workspaces/wrkspc_01JwQvzr7rXLA5AGx3HKfFUJ/archive" \
    -H "x-api-key: $ANTHROPIC_API_KEY" \
    -H "anthropic-version: 2026-10-21"
  ```

  ```bash CLI
  ant organization:workspaces archive \
    --workspace-id wrkspc_01JwQvzr7rXLA5AGx3HKfFUJ
  ```

  ```python Python
  client = anthropic.Anthropic()

  workspace = client.organization.workspaces.archive("wrkspc_01JwQvzr7rXLA5AGx3HKfFUJ")

  print(f"id: {workspace.id}")
  print(f"archived_at: {workspace.archived_at}")
  ```

  ```typescript TypeScript
  const client = new Anthropic();

  const workspace = await client.organization.workspaces.archive(
    "wrkspc_01JwQvzr7rXLA5AGx3HKfFUJ"
  );

  console.log(`id: ${workspace.id}`);
  console.log(`archived_at: ${workspace.archived_at}`);
  ```

  ```csharp C#
  AnthropicClient client = new();

  var workspace = await client.Organization.Workspaces.Archive(
      "wrkspc_01JwQvzr7rXLA5AGx3HKfFUJ"
  );

  Console.WriteLine($"id: {workspace.ID}");
  Console.WriteLine($"archived_at: {workspace.ArchivedAt:O}");
  ```

  ```go Go
  client := anthropic.NewClient()

  workspace, err := client.Organization.Workspaces.Archive(context.Background(), "wrkspc_01JwQvzr7rXLA5AGx3HKfFUJ")
  if err != nil {
  	log.Fatal(err)
  }

  fmt.Printf("id: %s\n", workspace.ID)
  fmt.Printf("archived_at: %s\n", workspace.ArchivedAt)
  ```

  ```java Java
  AnthropicClient client = AnthropicOkHttpClient.fromEnv();

  var workspace = client.organization().workspaces()
      .archive("wrkspc_01JwQvzr7rXLA5AGx3HKfFUJ");

  IO.println("id: " + workspace.id());
  IO.println("archived_at: " + workspace.archivedAt().orElseThrow());
  ```

  ```php PHP
  $client = new Client();

  $workspace = $client->organization->workspaces->archive(
      workspaceID: 'wrkspc_01JwQvzr7rXLA5AGx3HKfFUJ',
  );

  echo "id: {$workspace->id}\n";
  echo "archived_at: {$workspace->archivedAt?->format(DATE_ATOM)}\n";
  ```

  ```ruby Ruby
  client = Anthropic::Client.new

  workspace_id = "wrkspc_01JwQvzr7rXLA5AGx3HKfFUJ"
  workspace = client.organization.workspaces.archive(workspace_id)

  puts "id: #{workspace.id}"
  puts "archived_at: #{workspace.archived_at}"
  ```

  ```rust Rust
  let client = Client::from_env()?;

  let workspace = client
      .organization()
      .workspaces()
      .archive("wrkspc_01JwQvzr7rXLA5AGx3HKfFUJ")
      .await?;

  println!("id: {}", workspace.id);
  if let Some(archived_at) = &workspace.archived_at {
      println!("archived_at: {archived_at}");
  }
  ```
</CodeGroup>

For complete parameter details and response schemas, see the [Workspaces API reference](https://platform.claude.com/docs/en/api/organization/workspaces/retrieve).

### Managing workspace members

The examples in this section read an [access token with the `org:admin` scope](https://platform.claude.com/docs/en/manage-claude/admin-api-keys#get-a-token-with-the-org-admin-scope) from `ANTHROPIC_AUTH_TOKEN`. Unset `ANTHROPIC_API_KEY` first. When both are set, the SDK and the `ant` CLI send the API key.

Add a member to a workspace:

<CodeGroup>
  ```bash cURL
  curl -X POST "https://api.anthropic.com/v1/organizations/workspaces/wrkspc_01JwQvzr7rXLA5AGx3HKfFUJ/members" \
    -H "authorization: Bearer $ANTHROPIC_AUTH_TOKEN" \
    -H "anthropic-version: 2026-10-21" \
    -H "content-type: application/json" \
    -d '{
      "user_id": "user_01WxYzAbCdEfGhJkMnPqRsTu",
      "workspace_role": "workspace_developer"
    }'
  ```

  ```bash CLI
  ant organization:workspaces:members add \
    --workspace-id wrkspc_01JwQvzr7rXLA5AGx3HKfFUJ \
    --user-id user_01WxYzAbCdEfGhJkMnPqRsTu \
    --workspace-role workspace_developer
  ```

  ```python Python
  client = anthropic.Anthropic()

  member = client.organization.workspaces.members.add(
      "wrkspc_01JwQvzr7rXLA5AGx3HKfFUJ",
      user_id="user_01WxYzAbCdEfGhJkMnPqRsTu",
      workspace_role="workspace_developer",
  )

  print(f"user_id: {member.user_id}")
  print(f"workspace_role: {member.workspace_role}")
  ```

  ```typescript TypeScript
  const client = new Anthropic();

  const member = await client.organization.workspaces.members.add(
    "wrkspc_01JwQvzr7rXLA5AGx3HKfFUJ",
    {
      user_id: "user_01WxYzAbCdEfGhJkMnPqRsTu",
      workspace_role: "workspace_developer"
    }
  );

  console.log(`user_id: ${member.user_id}`);
  console.log(`workspace_role: ${member.workspace_role}`);
  ```

  ```csharp C#
  using Anthropic.Models.Organization.Workspaces;

  AnthropicClient client = new();

  var member = await client.Organization.Workspaces.Members.Add(
      "wrkspc_01JwQvzr7rXLA5AGx3HKfFUJ",
      new()
      {
          UserID = "user_01WxYzAbCdEfGhJkMnPqRsTu",
          WorkspaceRole = NoBillingWorkspaceRole.WorkspaceDeveloper
      }
  );

  Console.WriteLine($"user_id: {member.UserID}");
  Console.WriteLine($"workspace_role: {member.WorkspaceRole.Raw()}");
  ```

  ```go Go
  client := anthropic.NewClient()

  member, err := client.Organization.Workspaces.Members.Add(
  	context.Background(),
  	"wrkspc_01JwQvzr7rXLA5AGx3HKfFUJ",
  	anthropic.OrganizationWorkspaceMemberAddParams{
  		UserID:        "user_01WxYzAbCdEfGhJkMnPqRsTu",
  		WorkspaceRole: anthropic.NoBillingWorkspaceRoleWorkspaceDeveloper,
  	},
  )
  if err != nil {
  	log.Fatal(err)
  }

  fmt.Printf("user_id: %s\n", member.UserID)
  fmt.Printf("workspace_role: %s\n", member.WorkspaceRole)
  ```

  ```java Java
  import com.anthropic.models.organization.workspaces.NoBillingWorkspaceRole;
  import com.anthropic.models.organization.workspaces.members.MemberAddParams;

  void main() {
      AnthropicClient client = AnthropicOkHttpClient.fromEnv();

      var params = MemberAddParams.builder()
          .userId("user_01WxYzAbCdEfGhJkMnPqRsTu")
          .workspaceRole(NoBillingWorkspaceRole.WORKSPACE_DEVELOPER)
          .build();
      var member = client.organization().workspaces().members()
          .add("wrkspc_01JwQvzr7rXLA5AGx3HKfFUJ", params);

      IO.println("user_id: " + member.userId());
      IO.println("workspace_role: " + member.workspaceRole().asString());
  }
  ```

  ```php PHP
  use Anthropic\Organization\Workspaces\NoBillingWorkspaceRole;
  // ...

  $client = new Client();

  $member = $client->organization->workspaces->members->add(
      workspaceID: 'wrkspc_01JwQvzr7rXLA5AGx3HKfFUJ',
      userID: 'user_01WxYzAbCdEfGhJkMnPqRsTu',
      workspaceRole: NoBillingWorkspaceRole::WORKSPACE_DEVELOPER,
  );

  echo "user_id: {$member->userID}\n";
  echo "workspace_role: {$member->workspaceRole}\n";
  ```

  ```ruby Ruby
  client = Anthropic::Client.new

  workspace_id = "wrkspc_01JwQvzr7rXLA5AGx3HKfFUJ"
  member = client.organization.workspaces.members.add(
    workspace_id,
    user_id: "user_01WxYzAbCdEfGhJkMnPqRsTu",
    workspace_role: :workspace_developer
  )

  puts "user_id: #{member.user_id}"
  puts "workspace_role: #{member.workspace_role}"
  ```

  ```rust Rust
  use anthropic::{
      Client,
      types::organization::workspaces::{NoBillingWorkspaceRole, members::MemberAddParams},
  };

  #[tokio::main]
  async fn main() -> anthropic::Result<()> {
      let client = Client::from_env()?;

      let params = MemberAddParams::builder()
          .workspace_id("wrkspc_01JwQvzr7rXLA5AGx3HKfFUJ")
          .user_id("user_01WxYzAbCdEfGhJkMnPqRsTu")
          .workspace_role(NoBillingWorkspaceRole::WorkspaceDeveloper)
          .build();
      let member = client
          .organization()
          .workspaces()
          .members()
          .add(params)
          .await?;

      println!("user_id: {}", member.user_id);
      println!("workspace_role: {}", member.workspace_role);
      Ok(())
  }
  ```
</CodeGroup>

Update a member’s role:

<CodeGroup>
  ```bash cURL
  curl -X POST "https://api.anthropic.com/v1/organizations/workspaces/wrkspc_01JwQvzr7rXLA5AGx3HKfFUJ/members/user_01WxYzAbCdEfGhJkMnPqRsTu" \
    -H "authorization: Bearer $ANTHROPIC_AUTH_TOKEN" \
    -H "anthropic-version: 2026-10-21" \
    -H "content-type: application/json" \
    -d '{"workspace_role": "workspace_admin"}'
  ```

  ```bash CLI
  ant organization:workspaces:members update \
    --user-id user_01WxYzAbCdEfGhJkMnPqRsTu \
    --workspace-id wrkspc_01JwQvzr7rXLA5AGx3HKfFUJ \
    --workspace-role workspace_admin
  ```

  ```python Python
  client = anthropic.Anthropic()

  member = client.organization.workspaces.members.update(
      "user_01WxYzAbCdEfGhJkMnPqRsTu",
      workspace_id="wrkspc_01JwQvzr7rXLA5AGx3HKfFUJ",
      workspace_role="workspace_admin",
  )

  print(f"user_id: {member.user_id}")
  print(f"workspace_role: {member.workspace_role}")
  ```

  ```typescript TypeScript
  const client = new Anthropic();

  const member = await client.organization.workspaces.members.update(
    "user_01WxYzAbCdEfGhJkMnPqRsTu",
    {
      workspace_id: "wrkspc_01JwQvzr7rXLA5AGx3HKfFUJ",
      workspace_role: "workspace_admin"
    }
  );

  console.log(`user_id: ${member.user_id}`);
  console.log(`workspace_role: ${member.workspace_role}`);
  ```

  ```csharp C#
  using Anthropic.Models.Organization.Workspaces;

  AnthropicClient client = new();

  var member = await client.Organization.Workspaces.Members.Update(
      "user_01WxYzAbCdEfGhJkMnPqRsTu",
      new()
      {
          WorkspaceID = "wrkspc_01JwQvzr7rXLA5AGx3HKfFUJ",
          WorkspaceRole = WorkspaceRole.WorkspaceAdmin
      }
  );

  Console.WriteLine($"user_id: {member.UserID}");
  Console.WriteLine($"workspace_role: {member.WorkspaceRole.Raw()}");
  ```

  ```go Go
  client := anthropic.NewClient()

  member, err := client.Organization.Workspaces.Members.Update(
  	context.Background(),
  	"user_01WxYzAbCdEfGhJkMnPqRsTu",
  	anthropic.OrganizationWorkspaceMemberUpdateParams{
  		WorkspaceID:   "wrkspc_01JwQvzr7rXLA5AGx3HKfFUJ",
  		WorkspaceRole: anthropic.WorkspaceRoleWorkspaceAdmin,
  	},
  )
  if err != nil {
  	log.Fatal(err)
  }

  fmt.Printf("user_id: %s\n", member.UserID)
  fmt.Printf("workspace_role: %s\n", member.WorkspaceRole)
  ```

  ```java Java
  import com.anthropic.models.organization.workspaces.WorkspaceRole;
  import com.anthropic.models.organization.workspaces.members.MemberUpdateParams;

  void main() {
      AnthropicClient client = AnthropicOkHttpClient.fromEnv();

      var params = MemberUpdateParams.builder()
          .workspaceId("wrkspc_01JwQvzr7rXLA5AGx3HKfFUJ")
          .workspaceRole(WorkspaceRole.WORKSPACE_ADMIN)
          .build();
      var member = client.organization().workspaces().members()
          .update("user_01WxYzAbCdEfGhJkMnPqRsTu", params);

      IO.println("user_id: " + member.userId());
      IO.println("workspace_role: " + member.workspaceRole().asString());
  }
  ```

  ```php PHP
  use Anthropic\Organization\Workspaces\WorkspaceRole;
  // ...

  $client = new Client();

  $member = $client->organization->workspaces->members->update(
      userID: 'user_01WxYzAbCdEfGhJkMnPqRsTu',
      workspaceID: 'wrkspc_01JwQvzr7rXLA5AGx3HKfFUJ',
      workspaceRole: WorkspaceRole::WORKSPACE_ADMIN,
  );

  echo "user_id: {$member->userID}\n";
  echo "workspace_role: {$member->workspaceRole}\n";
  ```

  ```ruby Ruby
  client = Anthropic::Client.new

  user_id = "user_01WxYzAbCdEfGhJkMnPqRsTu"
  member = client.organization.workspaces.members.update(
    user_id,
    workspace_id: "wrkspc_01JwQvzr7rXLA5AGx3HKfFUJ",
    workspace_role: :workspace_admin
  )

  puts "user_id: #{member.user_id}"
  puts "workspace_role: #{member.workspace_role}"
  ```

  ```rust Rust
  use anthropic::{
      Client,
      types::organization::workspaces::{WorkspaceRole, members::MemberUpdateParams},
  };

  #[tokio::main]
  async fn main() -> anthropic::Result<()> {
      let client = Client::from_env()?;

      let params = MemberUpdateParams::builder()
          .workspace_id("wrkspc_01JwQvzr7rXLA5AGx3HKfFUJ")
          .user_id("user_01WxYzAbCdEfGhJkMnPqRsTu")
          .workspace_role(WorkspaceRole::WorkspaceAdmin)
          .build();
      let member = client
          .organization()
          .workspaces()
          .members()
          .update(params)
          .await?;

      println!("user_id: {}", member.user_id);
      println!("workspace_role: {}", member.workspace_role);
      Ok(())
  }
  ```
</CodeGroup>

Remove a member from a workspace:

<CodeGroup>
  ```bash cURL
  curl -X DELETE "https://api.anthropic.com/v1/organizations/workspaces/wrkspc_01JwQvzr7rXLA5AGx3HKfFUJ/members/user_01WxYzAbCdEfGhJkMnPqRsTu" \
    -H "authorization: Bearer $ANTHROPIC_AUTH_TOKEN" \
    -H "anthropic-version: 2026-10-21"
  ```

  ```bash CLI
  ant organization:workspaces:members remove \
    --user-id user_01WxYzAbCdEfGhJkMnPqRsTu \
    --workspace-id wrkspc_01JwQvzr7rXLA5AGx3HKfFUJ
  ```

  ```python Python
  client = anthropic.Anthropic()

  removed_member = client.organization.workspaces.members.remove(
      "user_01WxYzAbCdEfGhJkMnPqRsTu",
      workspace_id="wrkspc_01JwQvzr7rXLA5AGx3HKfFUJ",
  )

  print(f"user_id: {removed_member.user_id}")
  ```

  ```typescript TypeScript
  const client = new Anthropic();

  const removedMember = await client.organization.workspaces.members.remove(
    "user_01WxYzAbCdEfGhJkMnPqRsTu",
    { workspace_id: "wrkspc_01JwQvzr7rXLA5AGx3HKfFUJ" }
  );

  console.log(`user_id: ${removedMember.user_id}`);
  ```

  ```csharp C#
  AnthropicClient client = new();

  var removedMember = await client.Organization.Workspaces.Members.Remove(
      "user_01WxYzAbCdEfGhJkMnPqRsTu",
      new() { WorkspaceID = "wrkspc_01JwQvzr7rXLA5AGx3HKfFUJ" }
  );

  Console.WriteLine($"user_id: {removedMember.UserID}");
  ```

  ```go Go
  client := anthropic.NewClient()

  removedMember, err := client.Organization.Workspaces.Members.Remove(
  	context.Background(),
  	"user_01WxYzAbCdEfGhJkMnPqRsTu",
  	anthropic.OrganizationWorkspaceMemberRemoveParams{
  		WorkspaceID: "wrkspc_01JwQvzr7rXLA5AGx3HKfFUJ",
  	},
  )
  if err != nil {
  	log.Fatal(err)
  }

  fmt.Printf("user_id: %s\n", removedMember.UserID)
  ```

  ```java Java
  import com.anthropic.models.organization.workspaces.members.MemberRemoveParams;

  void main() {
      AnthropicClient client = AnthropicOkHttpClient.fromEnv();

      var params = MemberRemoveParams.builder()
          .workspaceId("wrkspc_01JwQvzr7rXLA5AGx3HKfFUJ")
          .build();
      var removedMember = client.organization().workspaces().members()
          .remove("user_01WxYzAbCdEfGhJkMnPqRsTu", params);

      IO.println("user_id: " + removedMember.userId());
  }
  ```

  ```php PHP
  $client = new Client();

  $removedMember = $client->organization->workspaces->members->remove(
      userID: 'user_01WxYzAbCdEfGhJkMnPqRsTu',
      workspaceID: 'wrkspc_01JwQvzr7rXLA5AGx3HKfFUJ',
  );

  echo "user_id: {$removedMember->userID}\n";
  ```

  ```ruby Ruby
  client = Anthropic::Client.new

  user_id = "user_01WxYzAbCdEfGhJkMnPqRsTu"
  removed_member = client.organization.workspaces.members.remove(
    user_id,
    workspace_id: "wrkspc_01JwQvzr7rXLA5AGx3HKfFUJ"
  )

  puts "user_id: #{removed_member.user_id}"
  ```

  ```rust Rust
  let client = Client::from_env()?;

  let params = MemberRemoveParams::builder()
      .workspace_id("wrkspc_01JwQvzr7rXLA5AGx3HKfFUJ")
      .user_id("user_01WxYzAbCdEfGhJkMnPqRsTu")
      .build();
  let removed_member = client
      .organization()
      .workspaces()
      .members()
      .remove(params)
      .await?;

  println!("user_id: {}", removed_member.user_id);
  ```
</CodeGroup>

For complete parameter details, see the [Workspace Members API reference](https://platform.claude.com/docs/en/api/organization/workspaces/members/retrieve).

## API keys and resource scoping

Apart from organization-level requests, such as Admin API requests, every request runs in exactly one workspace. It can only access resources within that workspace. Which workspace a key’s requests run in depends on the key’s type and scope: see [Key types](https://platform.claude.com/docs/en/manage-claude/api-keys#key-types) on the Developer API keys page.

On Claude Models on Google Cloud (Anthropic managed) and Claude Platform on AWS, these key types don’t apply. The request names the workspace, as [Access on cloud platforms](https://platform.claude.com/docs/en/manage-claude/workspaces#access-on-cloud-platforms) describes.

Resources scoped to workspaces include:

* **Files** created through the [Files API](https://platform.claude.com/docs/en/build-with-claude/files)
* **Message Batches** created through the [Batch API](https://platform.claude.com/docs/en/build-with-claude/batch-processing)
* **Skills** created through the [Skills API](https://platform.claude.com/docs/en/build-with-claude/skills-guide)

[Prompt caches](https://platform.claude.com/docs/en/build-with-claude/prompt-caching) are also isolated by workspace on the Claude API and on [some cloud platforms](https://platform.claude.com/docs/en/build-with-claude/prompt-caching#cache-storage-and-sharing).

Some resources are managed differently:

* **[MCP tunnels](https://platform.claude.com/docs/en/agents-and-tools/mcp-tunnels/overview)** are managed with a `workspace:manage_tunnels` access token obtained through [Workload Identity Federation](https://platform.claude.com/docs/en/manage-claude/workload-identity-federation), not an API key.

  * Tunnels are created in a workspace. The Console **MCP tunnels** list and the MCP server picker for Claude Managed Agents show tunnels in the current workspace only.
  * The cap of 10 active tunnels applies organization-wide.
  * In the Claude Console, managing tunnels requires the admin organization role. Organization developers can view tunnels there but not change them.

* **Workspaces** themselves and **organization members** are managed at the organization level through the [Admin API](https://platform.claude.com/docs/en/manage-claude/admin-api). For the credentials it accepts, see [Using the Admin API](https://platform.claude.com/docs/en/manage-claude/workspaces#using-the-admin-api).

To find a workspace’s ID, use either of these:

* The **ID** column on the [Workspaces](https://platform.claude.com/settings/workspaces) page in the Claude Console. The page lists the default workspace too.
* [List Workspaces](https://platform.claude.com/docs/en/api/organization/workspaces/list) in the Admin API. It includes the default workspace only when you pass `include_default=true`.

## Identify the workspace behind an API response

Claude API responses include an `anthropic-workspace-id` header alongside the `request-id` and `anthropic-organization-id` [response headers](https://platform.claude.com/docs/en/api/overview#response-headers). Its value is the `wrkspc_`-prefixed ID of the workspace that the request’s API key or access token resolved to, including when that workspace is the default workspace. For example, a successful response includes headers like these:

```http
HTTP/1.1 200 OK
request-id: req_018EeWyXxfu5pfWkrYcMdjWG
anthropic-organization-id: 0d0e7a3b-52f1-4c7e-9a51-3f6f2f7c1b9e
anthropic-workspace-id: wrkspc_01JwQvzr7rXLA5AGx3HKfFUJ
```

The header is absent when the credential doesn’t resolve to a workspace (for example, on Admin API requests) or when the request fails before authentication completes, such as a 401 error.

The following examples send a Messages API request and read the workspace ID from the response headers. Set `ANTHROPIC_API_KEY` to a key scoped to a single workspace (see [Developer API key scope](https://platform.claude.com/docs/en/manage-claude/api-keys#scope)), not to an Admin API key:

<CodeGroup>
  ```bash cURL
  # -i prints the response headers, including anthropic-workspace-id, before the body
  curl -sS -i https://api.anthropic.com/v1/messages \
    -H "x-api-key: $ANTHROPIC_API_KEY" \
    -H "anthropic-version: 2026-10-21" \
    -H "content-type: application/json" \
    -d '{
      "model": "claude-opus-5-6",
      "max_tokens": 1024,
      "messages": [{"role": "user", "content": "Hello, Claude"}]
    }'
  ```

  ```bash CLI
  # --debug prints the HTTP response, including the Anthropic-Workspace-Id
  # header, to stderr
  ant --debug messages create \
    --model claude-opus-5-6 \
    --max-tokens 1024 \
    --message '{role: user, content: "Hello, Claude"}'
  ```

  ```python Python
  client = anthropic.Anthropic()

  response = client.messages.with_raw_response.create(
      model="claude-opus-5-6",
      max_tokens=1024,
      messages=[{"role": "user", "content": "Hello, Claude"}],
  )
  workspace_id = response.headers.get("anthropic-workspace-id")
  print(f"Workspace ID: {workspace_id}")
  ```

  ```typescript TypeScript
  const client = new Anthropic();

  const { response } = await client.messages
    .create({
      model: "claude-opus-5-6",
      max_tokens: 1024,
      messages: [{ role: "user", content: "Hello, Claude" }]
    })
    .withResponse();
  console.log("Workspace ID:", response.headers.get("anthropic-workspace-id"));
  ```

  ```csharp C#
  AnthropicClient client = new();

  using var response = await client.WithRawResponse.Messages.Create(new()
  {
      Model = Model.ClaudeOpus5_6,
      MaxTokens = 1024,
      Messages = [new UserMessageParam { Content = "Hello, Claude" }]
  });
  var workspaceId = response.GetHeaderValues("anthropic-workspace-id").First();
  Console.WriteLine($"Workspace ID: {workspaceId}");
  ```

  ```go Go
  client := anthropic.NewClient()

  var response *http.Response
  _, err := client.Messages.New(
  	context.Background(),
  	anthropic.MessageNewParams{
  		Model:     anthropic.ModelClaudeOpus5_6,
  		MaxTokens: 1024,
  		Messages: []anthropic.MessageParam{
  			anthropic.NewUserMessage(anthropic.NewTextBlock("Hello, Claude")),
  		},
  	},
  	option.WithResponseInto(&response),
  )
  if err != nil {
  	log.Fatal(err)
  }

  fmt.Println("Workspace ID:", response.Header.Get("anthropic-workspace-id"))
  ```

  ```java Java
  import com.anthropic.core.http.HttpResponseFor;
  import com.anthropic.models.messages.Message;
  import com.anthropic.models.messages.MessageCreateParams;
  import com.anthropic.models.messages.Model;

  void main() {
      AnthropicClient client = AnthropicOkHttpClient.fromEnv();

      HttpResponseFor<Message> response = client.messages().withRawResponse().create(
          MessageCreateParams.builder()
              .model(Model.CLAUDE_OPUS_5_6)
              .maxTokens(1024)
              .addUserMessage("Hello, Claude")
              .build()
      );

      String workspaceId = response.headers().values("anthropic-workspace-id").getFirst();
      IO.println("Workspace ID: " + workspaceId);
  }
  ```

  ```php PHP
  $client = new Client();

  $response = $client->messages->raw->create([
      'model' => Model::CLAUDE_OPUS_5_6,
      'maxTokens' => 1024,
      'messages' => [['role' => 'user', 'content' => 'Hello, Claude']],
  ]);
  echo 'Workspace ID: ' . $response->getHeaderLine('anthropic-workspace-id') . "\n";
  ```

  ```ruby Ruby
  client = Anthropic::Client.new

  # Read response headers in per-request middleware, which receives the
  # raw HTTP response before the SDK parses it
  workspace_id = nil
  read_workspace_id = lambda do |request, call_next|
    response = call_next.call(request)
    # Keys in response.headers are lowercase
    workspace_id = response.headers["anthropic-workspace-id"]
    response
  end

  client.messages.create(
    model: Anthropic::Model::CLAUDE_OPUS_5_6,
    max_tokens: 1024,
    messages: [{ role: "user", content: "Hello, Claude" }],
    request_options: { middleware: [read_workspace_id] }
  )
  puts "Workspace ID: #{workspace_id}"
  ```

  ```rust Rust
  let client = Client::from_env()?;

  let question = MessageParam::user("Hello, Claude");
  let params = MessageCreateParams::builder()
      .model(Model::ClaudeOpus5_6)
      .max_tokens(1024)
      .messages([question])
      .build();
  let message = client.messages().create(params).await?;
  if let Some(workspace_id) = message.request_workspace_id() {
      println!("Workspace ID: {workspace_id}");
  }
  ```
</CodeGroup>

```text Output wrap
Workspace ID: wrkspc_01JwQvzr7rXLA5AGx3HKfFUJ
```

The same accessors read the header from other Claude API endpoints too, including the [Claude Managed Agents](https://platform.claude.com/docs/en/managed-agents/overview) APIs. For example, read `anthropic-workspace-id` from the response that [creates a session](https://platform.claude.com/docs/en/managed-agents/sessions) to record which workspace the session belongs to.

With the workspace ID from a response, you can:

* Confirm which workspace’s usage, cost, and [rate limits](https://platform.claude.com/docs/en/api/rate-limits) the request counted toward
* Match it against the `workspace_id` field in [Usage and Cost Analytics API](https://platform.claude.com/docs/en/manage-claude/usage-cost-analytics-api) rows, which carry this same ID for the default workspace
* Match it against the `scope` field of Developer API keys in the [Admin API](https://platform.claude.com/docs/en/manage-claude/admin-api), which carries the ID of the workspace that a key is scoped to, including the default workspace
* Pass it to [Get Workspace](https://platform.claude.com/docs/en/api/organization/workspaces/retrieve) with an [Admin API key](https://platform.claude.com/docs/en/manage-claude/admin-api-keys) to check whether it’s your default workspace, which comes back with `"name": "Default"`
* Find the request’s resources, such as sessions, files, message batches, and skills: look up the workspace’s name on the [Workspaces](https://platform.claude.com/settings/workspaces) page in the Claude Console, then select it in the workspace picker on a page such as [Files](https://platform.claude.com/files)

## Workspace limits

You can set custom spend and rate limits for each workspace to protect against overuse and ensure fair resource distribution.

### Setting workspace limits

Workspace limits can keep a workspace below your organization’s limits, but they can’t raise those limits:

* **Spend limits:** Cap monthly spending for a workspace. To set these, go to [Spend limits in the Claude Console](https://platform.claude.com/spending/spend-limits?workspace=default) (`platform.claude.com/spending/spend-limits`). Under **Workspace limits**, select the workspace from the dropdown menu. Then click **Set limit** or **Adjust limit** next to **Monthly spend limit**. If Anthropic bills your organization directly, you can also set up email alerts for when spending reaches an amount you choose: click **Add notification** or **Edit** next to **Email notifications**.
* **Rate limits:** Limit requests per minute, input tokens per minute, or output tokens per minute. To set these, go to [Rate limits in the Claude Console](https://platform.claude.com/spending/rate-limits?workspace=default), select the workspace from the **Workspace** dropdown menu, and click **Edit** next to a model.

Workspace limits follow these rules:

* If not set, workspace limits match the organization’s limits.
* Organization-wide limits always apply, even if workspace limits add up to more.
* Spend limits are not available for the default workspace on [Claude Models on Google Cloud (Anthropic managed)](https://platform.claude.com/docs/en/build-with-claude/claude-models-on-google-cloud/anthropic-managed#spend-limits) or [Claude Platform on AWS](https://platform.claude.com/docs/en/build-with-claude/claude-platform-on-aws#spend-limits).

A spend limit on the default workspace might not count or stop some usage in that workspace. This includes usage from the Claude Console (such as playground) and from Claude Managed Agents sessions. It also includes Claude Code or Claude Desktop usage when a member signs in with a Claude Console account and uses the default workspace. Your organization’s [spend limit](https://platform.claude.com/docs/en/api/rate-limits#setting-your-own-spend-limit) applies to all of this usage.

For detailed information on rate limits and how they work, see [Rate limits](https://platform.claude.com/docs/en/api/rate-limits). You can also read your current organization and workspace rate limits and set workspace rate limits programmatically with the [Rate Limits API](https://platform.claude.com/docs/en/manage-claude/rate-limits-api). If you set a workspace limit above the organization’s, the API stores it but enforces the lower of the two.

## Usage and cost tracking

Track usage and costs by workspace using the [Usage and Cost Analytics API](https://platform.claude.com/docs/en/manage-claude/usage-cost-analytics-api):

<CodeGroup>
  ```bash cURL
  curl --globoff "https://api.anthropic.com/v1/organizations/analytics/usage?\
  starting_at=2026-09-01T00:00:00Z&\
  ending_at=2026-09-08T00:00:00Z&\
  workspace_ids[]=wrkspc_01JwQvzr7rXLA5AGx3HKfFUJ&\
  group_by[]=workspace_id&\
  time_bucket_width=1d" \
    -H "anthropic-version: 2026-10-21" \
    -H "anthropic-beta: analytics-usage-cost-2026-08-24" \
    -H "x-api-key: $ANTHROPIC_API_KEY"
  ```

  ```bash CLI
  ant beta:organization:analytics:usage list \
    --starting-at 2026-09-01T00:00:00Z \
    --ending-at 2026-09-08T00:00:00Z \
    --time-bucket-width 1d \
    --workspace-id wrkspc_01JwQvzr7rXLA5AGx3HKfFUJ \
    --group-by workspace_id
  ```

  ```python Python
  client = anthropic.Anthropic()

  rows = client.beta.organization.analytics.usage.list(
      starting_at="2026-09-01T00:00:00Z",
      ending_at="2026-09-08T00:00:00Z",
      time_bucket_width="1d",
      workspace_ids=["wrkspc_01JwQvzr7rXLA5AGx3HKfFUJ"],
      group_by=["workspace_id"],
  )

  for row in rows:
      print(f"{row.starting_at} {row.group.workspace_id}: {row.usage.total_tokens}")
  ```

  ```typescript TypeScript
  const client = new Anthropic();

  const rows = await client.beta.organization.analytics.usage.list({
    starting_at: "2026-09-01T00:00:00Z",
    ending_at: "2026-09-08T00:00:00Z",
    time_bucket_width: "1d",
    workspace_ids: ["wrkspc_01JwQvzr7rXLA5AGx3HKfFUJ"],
    group_by: ["workspace_id"]
  });

  for await (const row of rows) {
    console.log(`${row.starting_at} ${row.group.workspace_id}: ${row.usage.total_tokens}`);
  }
  ```

  ```csharp C#
  using Anthropic.Models.Beta.Organization.Analytics;
  using Anthropic.Models.Beta.Organization.Analytics.Usage;

  AnthropicClient client = new();

  var page = await client.Beta.Organization.Analytics.Usage.List(
      new()
      {
          StartingAt = DateTimeOffset.Parse("2026-09-01T00:00:00Z"),
          EndingAt = DateTimeOffset.Parse("2026-09-08T00:00:00Z"),
          TimeBucketWidth = BetaAnalyticsTimeBucketWidth.Day,
          WorkspaceIds = ["wrkspc_01JwQvzr7rXLA5AGx3HKfFUJ"],
          GroupBy = [BetaAnalyticsUsageGroupBy.WorkspaceID],
      }
  );

  await foreach (var row in page.Paginate())
  {
      Console.WriteLine($"{row.StartingAt} {row.Group.WorkspaceID}: {row.Usage.TotalTokens}");
  }
  ```

  ```go Go
  client := anthropic.NewClient()

  rows := client.Beta.Organization.Analytics.Usage.ListAutoPaging(context.Background(), anthropic.BetaOrganizationAnalyticsUsageListParams{
  	StartingAt:      time.Date(2026, time.September, 1, 0, 0, 0, 0, time.UTC),
  	EndingAt:        anthropic.Time(time.Date(2026, time.September, 8, 0, 0, 0, 0, time.UTC)),
  	TimeBucketWidth: anthropic.BetaAnalyticsTimeBucketWidthDay,
  	WorkspaceIDs:    []string{"wrkspc_01JwQvzr7rXLA5AGx3HKfFUJ"},
  	GroupBy:         []anthropic.BetaAnalyticsUsageGroupBy{anthropic.BetaAnalyticsUsageGroupByWorkspaceID},
  })

  for rows.Next() {
  	row := rows.Current()
  	fmt.Printf("%s %s: %d\n", row.StartingAt.Format(time.RFC3339), row.Group.WorkspaceID, row.Usage.TotalTokens)
  }
  if err := rows.Err(); err != nil {
  	log.Fatal(err)
  }
  ```

  ```java Java
  import com.anthropic.models.beta.organization.analytics.BetaAnalyticsTimeBucketWidth;
  import com.anthropic.models.beta.organization.analytics.usage.BetaAnalyticsUsageGroupBy;
  import com.anthropic.models.beta.organization.analytics.usage.UsageListParams;
  import java.time.OffsetDateTime;

  void main() {
      AnthropicClient client = AnthropicOkHttpClient.fromEnv();

      var params = UsageListParams.builder()
          .startingAt(OffsetDateTime.parse("2026-09-01T00:00:00Z"))
          .endingAt(OffsetDateTime.parse("2026-09-08T00:00:00Z"))
          .timeBucketWidth(BetaAnalyticsTimeBucketWidth.DAY)
          .addWorkspaceId("wrkspc_01JwQvzr7rXLA5AGx3HKfFUJ")
          .addGroupBy(BetaAnalyticsUsageGroupBy.WORKSPACE_ID)
          .build();
      var rows = client.beta().organization().analytics().usage().list(params);

      for (var row : rows.autoPager()) {
          IO.println(row.startingAt() + " " + row.group().workspaceId().orElse(null) + ": " + row.usage().totalTokens());
      }
  }
  ```

  ```php PHP
  $client = new Client();

  $rows = $client->beta->organization->analytics->usage->list(
      startingAt: new \DateTimeImmutable('2026-09-01T00:00:00Z'),
      endingAt: new \DateTimeImmutable('2026-09-08T00:00:00Z'),
      timeBucketWidth: '1d',
      workspaceIDs: ['wrkspc_01JwQvzr7rXLA5AGx3HKfFUJ'],
      groupBy: ['workspace_id'],
  );

  foreach ($rows->pagingEachItem() as $row) {
      $startingAt = $row->startingAt->format(\DateTimeInterface::ATOM);
      echo "{$startingAt} {$row->group->workspaceID}: {$row->usage->totalTokens}\n";
  }
  ```

  ```ruby Ruby
  client = Anthropic::Client.new

  page = client.beta.organization.analytics.usage.list(
    starting_at: Time.utc(2026, 9, 1),
    ending_at: Time.utc(2026, 9, 8),
    time_bucket_width: :"1d",
    workspace_ids: ["wrkspc_01JwQvzr7rXLA5AGx3HKfFUJ"],
    group_by: [:workspace_id]
  )

  page.auto_paging_each do |row|
    puts "#{row.starting_at} #{row.group.workspace_id}: #{row.usage.total_tokens}"
  end
  ```

  ```rust Rust
  use anthropic::{
      Client, Timestamp,
      types::beta::organization::analytics::{
          BetaAnalyticsTimeBucketWidth,
          usage::{BetaAnalyticsUsageGroupBy, UsageListParams},
      },
  };

  #[tokio::main]
  async fn main() -> anthropic::Result<()> {
      let client = Client::from_env()?;

      let params = UsageListParams::builder()
          .starting_at(Timestamp::try_from("2026-09-01T00:00:00Z")?)
          .ending_at(Timestamp::try_from("2026-09-08T00:00:00Z")?)
          .time_bucket_width(BetaAnalyticsTimeBucketWidth::Day)
          .workspace_ids(["wrkspc_01JwQvzr7rXLA5AGx3HKfFUJ"])
          .group_by([BetaAnalyticsUsageGroupBy::WorkspaceId])
          .build();
      let mut rows = client
          .beta()
          .organization()
          .analytics()
          .usage()
          .list(params)
          .auto_pager();

      while let Some(row) = rows.try_next().await? {
          println!(
              "{} {}: {}",
              row.starting_at,
              row.group.workspace_id.as_deref().unwrap_or("none"),
              row.usage.total_tokens
          );
      }
      Ok(())
  }
  ```
</CodeGroup>

Usage and costs in the default workspace are reported under the default workspace’s own ID.

## Common use cases

### Environment separation

Create separate workspaces for development, staging, and production:

| Workspace | Purpose |
| ----- | ----- |
| Development | Testing and experimentation with lower rate limits |
| Staging | Pre-production testing with production-like limits |
| Production | Live traffic with full rate limits and monitoring |

### Team or department isolation

Assign workspaces to different teams for cost allocation and access control:

* **Engineering team** with developer access
* **Data science team** with their own API keys
* **Support team** with limited access for customer tools

These examples rely on [workspace roles](https://platform.claude.com/docs/en/manage-claude/workspaces#workspace-roles-and-permissions) and API keys, which work differently on Claude Models on Google Cloud (Anthropic managed) and Claude Platform on AWS. Before you plan your workspaces, read [Access on cloud platforms](https://platform.claude.com/docs/en/manage-claude/workspaces#access-on-cloud-platforms).

### Project-based organization

Create workspaces for specific projects or products to track usage and costs separately.

## Best practices

<Steps>
  <Step title="Plan your workspace structure">
    Consider how you’ll organize workspaces before creating them. Think about billing, access control, and usage tracking needs.
  </Step>

  <Step title="Use meaningful names">
    Name workspaces clearly to indicate their purpose (for example, “Production - Customer Chatbot” or “Dev - Internal Tools”).
  </Step>

  <Step title="Set appropriate limits">
    Configure spend and rate limits to prevent unexpected costs and ensure fair resource distribution.
  </Step>

  <Step title="Audit access regularly">
    Review workspace membership periodically to ensure only appropriate users have access.
  </Step>

  <Step title="Monitor usage">
    Use the [Usage and Cost Analytics API](https://platform.claude.com/docs/en/manage-claude/usage-cost-analytics-api) to track workspace-level consumption.
  </Step>
</Steps>

## FAQ

<AccordionGroup>
  <Accordion title="What’s the default workspace?">
    Every organization has a default workspace that cannot be renamed, archived, or deleted. For how it differs from other workspaces, see [How workspaces work](https://platform.claude.com/docs/en/manage-claude/workspaces#how-workspaces-work).
  </Accordion>

  <Accordion title="What’s the Claude Code workspace?">
    Anthropic creates the Claude Code workspace automatically the first time a member of your organization signs in to Claude Code with their Console account. It isolates Claude Code’s API keys, usage, and rate limits from your other workloads. See [Claude Code workspace](https://platform.claude.com/docs/en/manage-claude/workspaces#claude-code-workspace) for details.
  </Accordion>

  <Accordion title="Are there limits on workspaces?">
    Yes. Each organization can have up to 1,000 workspaces by default, and archived workspaces and the default workspace don’t count toward this limit. If you need more, contact your account team.
  </Accordion>

  <Accordion title="How do organization roles affect workspace access?">
    Organization admins automatically get the Workspace Admin role in all workspaces. Organization billing members automatically get the Workspace Billing role. Organization users and developers must be manually added to each workspace.
  </Accordion>

  <Accordion title="Which roles can be assigned in workspaces?">
    Organization users and developers can be assigned Workspace Admin, Workspace Developer, Workspace Limited Developer, or Workspace User roles. The Workspace Billing role cannot be manually assigned; it’s inherited from having the organization `billing` role.
  </Accordion>

  <Accordion title="Can organization admin or billing members’ workspace roles be changed?">
    Not while they hold those organization roles, with one exception: billing members can be upgraded to the Workspace Admin role. Organization admins and billing members also cannot be removed from workspaces while they hold those roles. To change their workspace access in any other way, change their organization role first.
  </Accordion>

  <Accordion title="What happens to workspace access when organization roles change?">
    If an organization admin or billing member is demoted to user or developer, they lose access to all workspaces except ones where they were manually assigned roles. When users are promoted to admin or billing roles, they gain automatic access to all workspaces.
  </Accordion>

  <Accordion title="What happens to API keys when a user is removed from a workspace?">
    Behavior depends on the [key type](https://platform.claude.com/docs/en/manage-claude/api-keys#key-types).

    A personal or service account key stops working in a workspace shortly after its user or service account is removed from it. A service account key keeps working even if the user who created it is removed. Workspace keys (legacy keys without an owner) continue to work. In the [Claude Code workspace](https://platform.claude.com/docs/en/manage-claude/workspaces#claude-code-workspace), each key is bound to the member who created it and stops working when that member is removed.

    Personal keys are archived when their user is removed from the organization. If the user is re-invited, they need to create new keys; archived keys are not restored.
  </Accordion>
</AccordionGroup>

## See also

* [Admin API](https://platform.claude.com/docs/en/manage-claude/admin-api)
* [Admin API reference](https://platform.claude.com/docs/en/api/organization)
* [Rate limits](https://platform.claude.com/docs/en/api/rate-limits)
* [Usage and Cost Analytics API](https://platform.claude.com/docs/en/manage-claude/usage-cost-analytics-api) and the legacy [Usage and Cost API](https://platform.claude.com/docs/en/manage-claude/usage-cost-api)
