---
title: Linked cloud accounts
url: https://platform.claude.com/docs/en/manage-claude/linked-cloud-accounts
description: Link an AWS account, Google Cloud project, or Azure subscription to your Anthropic organization, so that the programs you're approved for can apply where you use Claude.
---

Your security team might be approved for the [Cyber Verification Program](https://support.claude.com/en/articles/14604842), one of the programs that give approved organizations more access. If the team calls Claude from an AWS account, Anthropic can’t tell that the account is yours. A linked cloud account is an AWS account, Google Cloud project, or Azure subscription that you’ve proved you administer, so that your organization’s programs can apply there.

## When to use linked cloud accounts

Use linked cloud accounts when you:

* Use Claude through AWS, Google Cloud, or Microsoft Azure, and want an Anthropic program to apply there
* Start to use Claude in another account, project, or subscription that needs the same programs
* Send [user profile](https://platform.claude.com/docs/en/manage-claude/user-profiles) IDs from Claude Models on Google Cloud (Google managed) or Amazon Bedrock

Link another way in two cases:

* If your own customers use Claude through your product on Claude in Microsoft Foundry, don’t link the Azure subscription yourself. Your Anthropic account team links your Foundry organization instead. For what to send them, see [If you use Microsoft Foundry](https://platform.claude.com/docs/en/manage-claude/user-profiles/platforms#microsoft-foundry) in Use user profiles on a cloud platform.
* To get Enterprise Frontier Safeguards (EFS) or zero data retention (ZDR) on Amazon Bedrock, start the link from AWS. For EFS, follow [Enterprise Frontier Safeguards on Amazon Bedrock](https://platform.claude.com/docs/en/manage-claude/enterprise-frontier-safeguards/setup-amazon-bedrock). For ZDR for your end customers, follow [Set up ZDR for your end customers](https://platform.claude.com/docs/en/manage-claude/user-profiles/offer-zero-data-retention?cloud=aws_bedrock#set-up-zdr). For ZDR for your company’s own use, ask your account team how to start.

## How linked cloud accounts work

You enter the account’s ID in the Verification Portal, where organizations request Anthropic’s programs. An admin of the account runs a short setup in your cloud, and the portal checks the result. Only someone who administers the account can run the setup, so the link shows Anthropic that the account is yours.

A link isn’t an approval. Your organization still needs approval for each program, and some programs have access levels that you turn on for each account. Programs that you’re already approved for can apply once an account is linked, so link only the accounts that should have them.

<CardGroup cols={1}>
  <Card title="Link a cloud account" icon="rocket" href="https://platform.claude.com/docs/en/manage-claude/linked-cloud-accounts/setup">
    End with an account that shows as Linked in the Verification Portal
  </Card>
</CardGroup>

## Turn on program access for a linked account

The Cyber Verification Program has access levels that you turn on for each linked AWS account or Google Cloud project. Once your organization is approved, turn them on under **Access on linked accounts** on the program’s page in the portal. The portal can ask for billing details first, and a change can take some time to reach the account.

For what each platform needs, see [What to do after you’re approved](https://support.claude.com/en/articles/14604842-cyber-verification-program#h_f043681e51) in the Claude Help Center. With EFS, read [Use the Cyber Verification Program with Enterprise Frontier Safeguards](https://platform.claude.com/docs/en/manage-claude/enterprise-frontier-safeguards/cyber-verification-program) first, because some platforms need different steps.

## Refresh a linked account

You might set up Claude Models on Google Cloud (Anthropic managed) or Claude Platform on AWS after you link the account. A refresh verifies the account again and links its new Claude Platform organization to yours.

You can’t undo that link yourself, so first [check for reasons to wait](https://platform.claude.com/docs/en/manage-claude/linked-cloud-accounts/setup#check-first), as you would before you link an account.

To refresh, open the account on the portal’s **Linked accounts** page and click **Refresh**. Only an AWS account or Google Cloud project that you linked with the steps in [Link a cloud account](https://platform.claude.com/docs/en/manage-claude/linked-cloud-accounts/setup) has the button.

## Considerations

Before you link a cloud account, plan for the following:

* **Data retention:** Contact your Anthropic account team first if the account already has ZDR or a data retention exemption, or if you offer end customers ZDR. Setup starts with a step to [check for reasons to wait](https://platform.claude.com/docs/en/manage-claude/linked-cloud-accounts/setup#check-first).
* **Unlinking:** Only Anthropic can unlink an account or move it to another organization, as [Remove access or unlink the account](https://platform.claude.com/docs/en/manage-claude/linked-cloud-accounts/setup#remove-access) explains.
* **Program availability:** A link can’t make a program work on a platform that doesn’t offer it. The Claude Help Center lists the [platforms that offer the Cyber Verification Program](https://support.claude.com/en/articles/14604842-cyber-verification-program#h_fd157f3bb1).
* **Access to your cloud:** When you [grant verification access](https://platform.claude.com/docs/en/manage-claude/linked-cloud-accounts/setup#grant-verification-access), Anthropic gets read access that differs by cloud. You can remove it later.
* **Limits:** An account can be linked to one organization at a time. You can link 10 accounts on each cloud by default, and organizations that are linked together in the portal share that limit. After that, the portal says [“Account limit reached”](https://platform.claude.com/docs/en/manage-claude/linked-cloud-accounts/troubleshooting#account-limit-reached).

## Availability

A link covers these platforms in the account:

| What you link | Platforms that the link covers |
| ----- | ----- |
| AWS account | Amazon Bedrock and Claude Platform on AWS |
| Google Cloud project | Claude Models on Google Cloud (Anthropic managed) and Claude Models on Google Cloud (Google managed) |
| Azure subscription | Claude in Microsoft Foundry |

## More on linked cloud accounts

<CardGroup cols={2}>
  <Card title="Link a cloud account" icon="settings" href="https://platform.claude.com/docs/en/manage-claude/linked-cloud-accounts/setup">
    Identify the account, grant verification access, and verify
  </Card>

  <Card title="Linked cloud accounts troubleshooting" icon="wrench" href="https://platform.claude.com/docs/en/manage-claude/linked-cloud-accounts/troubleshooting">
    Match what you see in the portal to its fix
  </Card>
</CardGroup>