---
title: Plugins API
url: https://platform.claude.com/docs/en/manage-claude/plugins-api
description: "Inventory and manage the plugins in your Claude Enterprise organization: upload plugins and versions, choose the version members are served, control who can use each plugin, download plugin files for review, and validate a marketplace before you connect it."
---

The Plugins API lets you do the following:

* Inventory the plugins in your Claude Enterprise organization
* Publish plugins and new versions from your own pipelines
* Choose which version members are served
* Control who can use each plugin
* Download plugin files for review
* Check a Git marketplace before you connect it

For plugin *usage* reporting (which plugins and skills members use, and how often), see [Analytics APIs](https://platform.claude.com/docs/en/manage-claude/analytics-api).

<Check>
  **Enterprise Admin API key required**

  These endpoints require an Enterprise Admin API key. `GET` endpoints accept the `read:plugins` scope, and `POST` and `DELETE` endpoints accept the `write:plugins` scope. Some endpoints also accept other scopes: see [Scopes](https://platform.claude.com/docs/en/manage-claude/plugins-api#scopes).
</Check>

The Plugins API is available to Claude Enterprise organizations only. It is not available to Claude Platform (Claude Console) organizations or to organizations with HIPAA readiness enabled.

## Endpoints

The API exposes 18 endpoints across five resources:

| Resource | Endpoints |
| ----- | ----- |
| **Plugins:** list the plugins in the organization, upload a new one, look one up, choose the version members are served (roll back or promote), delete one | `GET /v1/organizations/plugins`<br />`POST /v1/organizations/plugins`<br />`GET /v1/organizations/plugins/{plugin_id}`<br />`POST /v1/organizations/plugins/{plugin_id}`<br />`DELETE /v1/organizations/plugins/{plugin_id}` |
| **Plugin versions:** list a plugin’s version history, upload a new version, look one up, download a version’s files | `GET /v1/organizations/plugins/{plugin_id}/versions`<br />`POST /v1/organizations/plugins/{plugin_id}/versions`<br />`GET /v1/organizations/plugins/{plugin_id}/versions/{version}`<br />`GET /v1/organizations/plugins/{plugin_id}/versions/{version}/content` |
| **Installation settings:** read who can use an organization-owned plugin, set it for the whole organization or for one group, remove either setting | `GET /v1/organizations/plugins/{plugin_id}/installation_settings`<br />`POST /v1/organizations/plugins/{plugin_id}/installation_settings/{target}`<br />`DELETE /v1/organizations/plugins/{plugin_id}/installation_settings/{target}` |
| **Shares:** read who a member has shared their own plugin with (read-only) | `GET /v1/organizations/plugins/{plugin_id}/shares` |
| **Plugin marketplaces:** find a marketplace’s ID, look one up, set the default installation setting for its plugins, check marketplace content before connecting it | `GET /v1/organizations/plugin_marketplaces`<br />`GET /v1/organizations/plugin_marketplaces/{marketplace_id}`<br />`POST /v1/organizations/plugin_marketplaces/{marketplace_id}`<br />`POST /v1/organizations/plugin_marketplaces/validate_repository`<br />`POST /v1/organizations/plugin_marketplaces/validate_archive` |

Plugins that Anthropic publishes are not inventoried; their usage is reported by the [Analytics APIs](https://platform.claude.com/docs/en/manage-claude/analytics-api). Marketplaces are created, connected to repositories, and deleted in claude.ai, not through this API.

Members and administrators can add plugins in claude.ai, so the inventory might list plugins that none of your pipelines created.

## Prerequisites

* Your organization must be on a Claude Enterprise plan.
* Your primary owner creates an Enterprise Admin API key on the [API settings](https://claude.ai/admin-settings/api-access) page in claude.ai (**API** under **Organization settings**). See [Create a key for a Claude Enterprise organization](https://platform.claude.com/docs/en/manage-claude/admin-api-keys#create-a-key-for-a-claude-enterprise-organization). The key needs the `read:plugins` scope, the `write:plugins` scope, or both. Two other scopes also allow reads: see [Scopes](https://platform.claude.com/docs/en/manage-claude/plugins-api#scopes).
* Without the SDK or the CLI, a request carries the `x-api-key` and `anthropic-version: 2026-10-21` headers. A request with a JSON body also carries `content-type: application/json`. For the `anthropic-version` header’s values, see [API versions](https://platform.claude.com/docs/en/api/versioning).

The SDK exposes these endpoints under `client.organization` (csharp, go: `client.Organization`; java, rust: `client.organization()`; php: `$client->organization`), and the [`ant` CLI](https://platform.claude.com/docs/en/cli-sdks-libraries/cli/quickstart) under `ant organization`; they send the `anthropic-version` header for you. The examples on this page read the Enterprise Admin API key from the `ANTHROPIC_API_KEY` environment variable. Where the SDK or the CLI fetches more pages for you, `limit` (csharp, go: `Limit`; java, rust: `.limit()`) sets the page size, not the total (see [Pagination](https://platform.claude.com/docs/en/manage-claude/plugins-api#pagination)).

A request that sends the [beta header](https://platform.claude.com/docs/en/api/beta-headers) `anthropic-beta: ce-plugins-2026-09-01` gets `content_scan.reason` values with hyphens in place of underscores, such as `credential-exposure` for `credential_exposure`. Some releases of the SDK and the `ant` CLI send this header for you. An upgrade to a release that does not send it changes the values you get.

API keys belong to the organization and keep working after the person who created them leaves. Do not share them or check them into source control.

## Quick start

List the plugins in your organization’s own marketplaces, newest first:

<CodeGroup>
  ```bash cURL
  curl "https://api.anthropic.com/v1/organizations/plugins?owner_type=organization&limit=20" \
    -H "x-api-key: $ANTHROPIC_API_KEY" \
    -H "anthropic-version: 2026-10-21"
  ```

  ```bash CLI
  ant organization:plugins list --owner-type organization --limit 20
  ```

  ```python Python
  client = anthropic.Anthropic()

  plugins = client.organization.plugins.list(owner_type="organization", limit=20)

  # Automatically fetches more pages as needed.
  for plugin in plugins:
      print(f"{plugin.id}: {plugin.name}")
  ```

  ```typescript TypeScript
  const client = new Anthropic();

  const plugins = await client.organization.plugins.list({
    owner_type: "organization",
    limit: 20
  });

  for await (const plugin of plugins) {
    console.log(`${plugin.id}: ${plugin.name}`);
  }
  ```

  ```csharp C#
  using Anthropic.Models.Organization.Plugins;

  AnthropicClient client = new();

  var page = await client.Organization.Plugins.List(
      new() { OwnerType = PluginOwnerType.Organization, Limit = 20 }
  );

  await foreach (var plugin in page.Paginate())
  {
      Console.WriteLine($"{plugin.ID}: {plugin.Name}");
  }
  ```

  ```go Go
  client := anthropic.NewClient()

  plugins := client.Organization.Plugins.ListAutoPaging(context.Background(), anthropic.OrganizationPluginListParams{
  	OwnerType: anthropic.PluginOwnerTypeOrganization,
  	Limit:     anthropic.Int(20),
  })

  for plugins.Next() {
  	plugin := plugins.Current()
  	fmt.Printf("%s: %s\n", plugin.ID, plugin.Name)
  }
  if err := plugins.Err(); err != nil {
  	log.Fatal(err)
  }
  ```

  ```java Java
  import com.anthropic.models.organization.plugins.PluginOwnerType;
  import com.anthropic.models.organization.plugins.PluginListParams;

  void main() {
      AnthropicClient client = AnthropicOkHttpClient.fromEnv();

      var params = PluginListParams.builder()
          .ownerType(PluginOwnerType.ORGANIZATION)
          .limit(20)
          .build();
      var plugins = client.organization().plugins().list(params);

      for (var plugin : plugins.autoPager()) {
          IO.println(plugin.id() + ": " + plugin.name());
      }
  }
  ```

  ```php PHP
  use Anthropic\Organization\Plugins\PluginOwnerType;
  // ...

  $client = new Client();

  $plugins = $client->organization->plugins->list(
      limit: 20,
      ownerType: PluginOwnerType::ORGANIZATION,
  );

  // Only this page; for the next, call list() again with page: $plugins->nextPage.
  foreach ($plugins->getItems() as $plugin) {
      echo "{$plugin->id}: {$plugin->name}\n";
  }
  ```

  ```ruby Ruby
  client = Anthropic::Client.new

  page = client.organization.plugins.list(owner_type: :organization, limit: 20)

  page.auto_paging_each do |plugin|
    puts "#{plugin.id}: #{plugin.name}"
  end
  ```

  ```rust Rust
  // cargo add anthropic --features admin
  use anthropic::types::organization::plugins::{PluginListParams, PluginOwnerType};

  let client = anthropic::Client::from_env()?;

  let params = PluginListParams::new()
      .owner_type(PluginOwnerType::Organization)
      .limit(20);
  let mut plugins = client.organization().plugins().list(params).auto_pager();

  // Automatically fetches more pages as needed.
  while let Some(plugin) = plugins.try_next().await? {
      println!("{}: {}", plugin.id, plugin.name);
  }
  ```
</CodeGroup>

```json
{
  "data": [
    {
      "type": "plugin",
      "id": "plugin_01Hq3vX8kZcN2mB7pR4tY9wL",
      "name": "sales-toolkit",
      "display_name": "Sales Toolkit",
      "description": "Account research and call prep for the sales team.",
      "served_version_id": "pluginver_01Km7tL4pR9xF5sU2zV3jP6q",
      "served_version_pinned": true,
      "latest_version_id": "pluginver_01Jd5sK2nQ8wE4rT6yU1iO3p",
      "manifest_version": "1.4.0",
      "owner": { "type": "organization" },
      "marketplace_id": "marketplace_01Lp8uM5qS1yG6tV3aW4kQ7r",
      "created_by": { "type": "api_actor", "api_key_id": "apikey_01Nq9vN6rT2zH7uW4bX5mR8s" },
      "organization_installation_preference": "available",
      "organization_installation_preference_inherited": true,
      "content_scan": { "status": "completed", "assessment": "pass", "reason": null },
      "components": [
        {
          "type": "skill",
          "name": "account-research",
          "description": "Researches a customer account before a call."
        },
        { "type": "mcp_server", "name": "crm", "description": null }
      ],
      "reach": "remote",
      "created_at": "2026-09-01T17:04:11Z",
      "updated_at": "2026-09-15T14:12:30Z"
    }
  ],
  "next_page": "page_xK9f2LqT7vNw3pRzBd8sHy"
}
```

In this example the plugin is pinned to an earlier version: a newer version (`latest_version_id`) is stored but not served.

## Scopes

| Scope | Grants |
| ----- | ----- |
| `read:plugins` | Every `GET` endpoint on this page, including archive downloads, plus marketplace validation. |
| `write:plugins` | Every `POST` and `DELETE` endpoint on this page: create a plugin, create a version, change the served version, delete a plugin, set and remove installation settings, and set a marketplace’s default, plus marketplace validation. It does not grant reads. |
| `read:org_audit` | A read-only scope for security-audit integrations: every `GET` endpoint on this page, including archive downloads, plus the [User management](https://platform.claude.com/docs/en/manage-claude/user-management) and [Compliance API](https://platform.claude.com/docs/en/manage-claude/compliance-api) read endpoints. It does not grant marketplace validation or any write. |
| `read:compliance_org_data` | The Compliance API’s scope for organization metadata (names, types, roles, and groups) and effective settings. Grants every `GET` endpoint on this page while the Compliance API is on, so a Compliance Access Key can read plugins without a second key. It does not grant marketplace validation or any write. |

A key can carry several scopes. An integration that uploads a plugin and then reads it back needs both `read:plugins` and `write:plugins`. Wherever this page says an endpoint requires the `read:plugins` scope, a key with `read:org_audit` or `read:compliance_org_data` works too.

While the Compliance API is off, a `GET` request returns `400` if the key has `read:compliance_org_data` but neither `read:plugins` nor `read:org_audit`. A key with no organization of its own gets `404` instead (see [Reading another organization under the same parent](https://platform.claude.com/docs/en/manage-claude/plugins-api#reading-another-organization-under-the-same-parent)).

### Access to members’ plugin files

Each of these read scopes can download the files of plugins in members’ personal marketplaces: `read:plugins`, `read:org_audit`, and `read:compliance_org_data`. That includes files that claude.ai’s admin settings do not show. A `read:org_audit` or `read:compliance_org_data` key bound to your parent organization can do this in any organization under it that has access to this API. To do so, pass `organization_id` (see [Reading another organization under the same parent](https://platform.claude.com/docs/en/manage-claude/plugins-api#reading-another-organization-under-the-same-parent)). The Compliance API Activity Feed can record these downloads, but a record is not guaranteed (see [Download a version’s files](https://platform.claude.com/docs/en/manage-claude/plugins-api#download-a-versions-files)).

### Reading another organization under the same parent

`read:plugins` and `write:plugins` keys read and write only the organization they were created in. Some companies have several Claude organizations linked under one parent organization. A `read:org_audit` or `read:compliance_org_data` key created for all linked organizations can also read any linked organization that has access to this API. To create such a key with `read:compliance_org_data`, see [Keys under Centralized Management](https://platform.claude.com/docs/en/manage-claude/admin-api-keys#keys-under-centralized-management) on the Admin API keys and tokens page.

To read a linked organization, pass its ID in the `organization_id` query parameter on any `GET` endpoint on this page. The ID is the organization UUID shown in claude.ai’s settings (its `org_`-prefixed form is accepted too). Without the parameter, the key reads the organization it was created in. A key with no organization of its own must always pass `organization_id`. Writes do not accept `organization_id`.

A `404` means the named organization is not under the key’s parent or the API is not available to it. A key that can’t read linked organizations also gets `404` if it names an organization other than its own. A key with no organization of its own gets `404` on every request while the Compliance API is off. A value that is not a UUID or `org_` ID returns `400`.

## Key concepts

### Plugins and components

A **plugin** is a package that extends Claude for your organization’s members. It contains any combination of these components:

| Component | What it is |
| ----- | ----- |
| Skill | Instructions and files that Claude loads when a task calls for it. |
| Command | A saved prompt a member runs by typing `/` followed by the command’s name. |
| Agent | A helper assistant with its own instructions, to which Claude can hand part of a task. |
| Hook | An action that runs automatically when an event occurs in a session, such as before Claude uses a tool. |
| MCP server | A connection from Claude to tools and data in another system (Model Context Protocol). |
| CLI | A command-line program that the plugin lets Claude run. |

Each plugin has a name that is unique within its marketplace. For how to package a plugin, see [Upload requirements](https://platform.claude.com/docs/en/manage-claude/plugins-api#upload-requirements).

### Marketplaces

A **marketplace** is a container of plugins. Each marketplace has an owner and a source.

* **Owner.** The organization owns its marketplaces. Each member can also have personal marketplaces.
* **Source.** `manual` means plugins are uploaded, in claude.ai or, for an organization marketplace, through this API. `github`, `gitlab`, and `public_git` mean plugins are synchronized from a Git repository the owner connected. Nothing can be uploaded to a synchronized marketplace, and this API cannot delete its plugins, because the next synchronization would undo either change. Change the repository instead.

Your organization’s **library marketplace** is the organization-owned `manual` marketplace that uploads go to when you do not name a marketplace. It is created the first time something is uploaded to it.

### Organization-owned and member-owned plugins

A plugin’s `owner.type` says whose marketplace it lives in:

* `organization`: you can manage it through this API, except that a plugin in a marketplace synchronized from Git cannot receive uploads or be deleted here. Its [installation settings](https://platform.claude.com/docs/en/manage-claude/plugins-api#installation-settings) say who can use it.
* `user`: it lives in one member’s personal marketplace. You can read its details and download its files. You can delete it if its marketplace is `manual`. Uploading versions and choosing the served version return `403`. Its [shares](https://platform.claude.com/docs/en/manage-claude/plugins-api#shares) say who can use it, and only the member manages them, in claude.ai.

Removing a member from the organization does not remove their plugins. They stay in the inventory under the member’s `user_id`, and the `owner_user_id` filter still finds them. You can therefore review and remove a departed member’s content. These plugins can stay in the inventory after the member’s account is deleted, so do not rely on that deletion to remove them.

### Versions and the served version

Every upload creates a new, immutable **version**, whether it comes from this API, from claude.ai, or from a Git synchronization. A plugin has two pointers to its versions:

* `latest_version_id`: the newest version
* `served_version_id`: the version members are served

By default, `served_version_pinned` (java, php: `servedVersionPinned`; csharp, go: `ServedVersionPinned`) is `false`: the served version normally follows the newest one. When content scanning is on, an unpinned organization-owned plugin serves a new version according to where the version came from:

* **Uploaded through this API:** It is normally served at once.
* **Saved in claude.ai or stored by a Git synchronization:** It might **wait** for its content scan: it is stored, and the served version does not change. Otherwise, it is served at once.
* **Published into the plugin by a member or an administrator:** It is served and pinned when the publish goes through (see [Plugin pins](https://platform.claude.com/docs/en/manage-claude/plugins-api#pins)).

A version that is served at once can leave members without the plugin during its scan and after a failed one (see [Content scanning](https://platform.claude.com/docs/en/manage-claude/plugins-api#content-scanning)).

On a pinned plugin, a version saved in claude.ai can wait too. While a version waits, the two pointers differ, and these rules apply:

* While scanning is on, it is served only when its `content_scan` (java, php: `contentScan`; csharp, go: `ContentScan`) reads `completed` with `pass` or `warn`. It is then normally served without anyone choosing it.
* It might never be served, for example when the scan fails or an upload cancels the wait. Do not poll for the pointers to match.
* The plugin’s `content_scan` (java, php: `contentScan`; csharp, go: `ContentScan`) does not describe it, and storing it might not change the plugin’s `updated_at` (java, php: `updatedAt`; csharp, go: `UpdatedAt`). Read the version itself, which is normally the newest one (see [Get a version](https://platform.claude.com/docs/en/manage-claude/plugins-api#get-a-version)).

On a member-owned plugin, a version saved in claude.ai or stored by a Git synchronization can wait for its content scan in the same way. Only the plugin’s owner can choose its served version, and they do so in claude.ai.

#### Pins

An organization-owned plugin becomes **pinned** to a version (`served_version_pinned: true`) in any of these ways:

* You choose the version with `POST /v1/organizations/plugins/{plugin_id}`.
* An administrator chooses the version in claude.ai.
* A member or an administrator publishes the version into the plugin, and the publish goes through.

A plugin stays pinned permanently: it cannot be unpinned. Any of these actions can pin it again later, to the same version or to another one.

While a plugin is pinned, a new version from this API or from a Git synchronization is stored and advances `latest_version_id`. It is not served until someone chooses it.

The table shows what happens to a version that an administrator saves in claude.ai. The result depends on where the pin was last set and on the plugin’s newest version before the save.

| Where the pin was last set | The plugin’s newest version before the save | The version saved in claude.ai |
| ----- | ----- | ----- |
| Through this API | Any version | Is stored and is not served until someone chooses it. |
| In claude.ai | The served version or a waiting version | Might become the served version without anyone choosing it. `served_version_pinned` stays `true`. |
| In claude.ai | Another version (for example, an upload of yours that is not served yet) | Is stored and is not served until someone chooses it. |

Treat a pin that was set through this API before November 8, 2026, as set in claude.ai. To replace it, use this API to set the version you want served.

No field shows where the pin was last set. If your pipeline should determine what is served, [set the served version](https://platform.claude.com/docs/en/manage-claude/plugins-api#change-the-served-version) through this API on every run. Send the request with the version you want served, even if that version is already served. Each successful request sets the pin through this API again and cancels any wait.

A pin lets a release pipeline upload each build, test it, and then promote it. For the steps, see [Publish each build from a release pipeline](https://platform.claude.com/docs/en/manage-claude/plugins-api#publish-each-build-from-a-release-pipeline).

To roll back, set `served_version_id` to an earlier version. Roll forward the same way.

### Installation settings

**Installation settings** determine who can use an organization-owned plugin. Each setting has one of four values, carried in the fields named `installation_preference` (and, on the plugin and marketplace objects, `organization_installation_preference` and `default_installation_preference`):

| Value | Members see |
| ----- | ----- |
| `required` | The plugin is installed and cannot be removed. |
| `auto_install` | The plugin is installed and can be removed. |
| `available` | The plugin can be installed on request. |
| `not_available` | The plugin is hidden. |

A plugin can hold an organization-wide setting and one setting for each group (the role-based access control [groups managed in User management](https://platform.claude.com/docs/en/manage-claude/user-management#groups)). A member gets a value by these rules:

1. The organization-wide value is the plugin’s own organization-wide setting if it has one, otherwise its marketplace’s default, otherwise `not_available`. The plugin reports this value in `organization_installation_preference`, with `organization_installation_preference_inherited: true` while it comes from the marketplace default.
2. A member who belongs to no group holding a setting for the plugin gets the organization-wide value.
3. A member who belongs to one or more groups holding a setting gets the most permissive of those groups’ settings instead, ranked `required`, `auto_install`, `available`, `not_available`.

A group’s setting replaces the organization-wide value for its members; it does not add to it. For example, if the organization-wide value is `required` and the Pilot group holds `available`, Pilot members get `available`. When you move a plugin from a pilot group to the whole organization, set the organization-wide value and then remove the group’s setting. Setting the organization-wide value stops the plugin from inheriting its marketplace default; [removing the organization-wide setting](https://platform.claude.com/docs/en/manage-claude/plugins-api#remove-an-installation-setting) returns the plugin to that default.

A plugin created through this API starts with no settings of its own, so it inherits its marketplace’s default: `not_available` unless someone has set a default. Deleting a group removes its settings from every plugin.

### Shares

**Shares** determine who can use a member-owned plugin. The owner shares it in claude.ai with every member, with a group, or with named members. This API lists shares but cannot change them.

If your organization has turned off a kind of sharing in its claude.ai settings, shares of that kind still appear in the list but give no one access while that setting is off; the list itself does not show whether it is.

### Content scanning

Content scanning is an organization setting in claude.ai. When it is on, newly stored versions are scanned (claude.ai exempts some) and the result is reported in `content_scan`. A version that was not scanned has `content_scan: null`. For example, it might have been stored before scanning was turned on. Scanning is not offered to organizations that use customer-managed encryption keys or zero data retention.

While scanning is on, a version’s `content_scan` determines whether members can get the plugin while that version is served. It also determines what a request to [make that version the served version](https://platform.claude.com/docs/en/manage-claude/plugins-api#change-the-served-version) returns.

| The version’s `content_scan` | Does the scan withhold the plugin from members? | Request to change the served version to this one |
| ----- | ----- | ----- |
| `null` (the version was never scanned) | No | Allowed |
| `status` is `completed` and `assessment` is `pass` or `warn` | No | Allowed |
| `status` is `processing` | Yes | Returns `409 scan_pending` |
| `status` is `completed` and `assessment` is `fail` or `unknown` | Yes | Returns `400 scan_failed` |
| `status` is `errored` and `reason` is not `scan_unavailable` | Yes | Returns `400 scan_failed` |
| `status` is `errored` and `reason` is `scan_unavailable` | The response does not show this | Checks the scan again, and the result determines the response. Returns `503` if the result is still unavailable or `400 scan_failed` if the scan could not run. |

When the scan withholds a plugin, an earlier version is not served instead. Members also need the plugin to be available to them (see [Installation settings](https://platform.claude.com/docs/en/manage-claude/plugins-api#installation-settings)). For what each field means, see the [`content_scan` object](https://platform.claude.com/docs/en/manage-claude/plugins-api#content-scan-object). For what to do next, see [If the scan blocks a version](https://platform.claude.com/docs/en/manage-claude/plugins-api/troubleshooting#if-the-scan-blocks-a-version).

A version you upload through this API never waits for its content scan. The scan runs in the background, and you read the version to see its result. When the upload becomes the served version, members lose the plugin until its `content_scan` reads `completed` with `pass` or `warn`. To keep members on the current version while a new one is scanned, pin the plugin first. A pin cannot be undone (see [Pins](https://platform.claude.com/docs/en/manage-claude/plugins-api#pins)).

When your upload becomes the served version, it also cancels any wait (see [Versions and the served version](https://platform.claude.com/docs/en/manage-claude/plugins-api#versions-and-the-served-version)). The version that was waiting is then served only if someone chooses it.

The plugin object shows only its served version’s scan. To see a waiting version’s scan, read the version (see [Get a version](https://platform.claude.com/docs/en/manage-claude/plugins-api#get-a-version)).

#### Failed scans allowed in claude.ai

In claude.ai, organization owners can allow a version whose scan failed. So can members whose [custom role](https://platform.claude.com/docs/en/manage-claude/user-management#custom-roles) can manage **Libraries**. This API can then report that scan as `completed` with `warn` and the failed scan’s `reason`. While it does, the rules for `warn` apply: the version can be served to members, and you can make it the served version. Nothing in the response shows that it was allowed, so a `warn` is either a warning or a failed scan that was allowed. Allowing a version whose scan reads `warn` does not change its `content_scan`. When a version stops being allowed, this API reports the verdict of its newest completed scan. A served version whose scan then reads `fail` or `unknown` is withheld from members.

### Reach

`reach` summarizes, in one value, how far a version reaches on members’ machines and beyond:

| Value | Meaning |
| ----- | ----- |
| `remote` | Declares an MCP server, a CLI, or something that counts as one, whatever else it declares. |
| `privileged` | Is not `remote`, but meets at least one condition in the list after this table, or the server could not rule one out. |
| `contained` | Is neither `remote` nor `privileged`. Typically, a plugin that holds only skills, commands, and agents, with no file that meets one of those conditions. |

A `privileged` version meets at least one of these conditions, or the server could not rule one out:

* It declares a hook of any type, even one that posts to a URL (see the [Claude Code hooks reference](https://code.claude.com/docs/en/hooks)).
* It declares a monitor (a background command that keeps running during a session). A `monitors/monitors.json` file counts as one.
* It declares an LSP (Language Server Protocol) server. A `.lsp.json` file at the plugin’s root counts as one.
* It declares a workflow (a script that Claude Code can run). Any file in a `workflows/` folder at the plugin’s root counts as one.
* It declares settings that the plugin applies to the member’s app.
* It contains a Markdown file whose frontmatter pre-approves tools (`allowed-tools`). The file can be a skill, a command, or any other Markdown file. An `allowed-tools` value does not count if it is empty or if it lists one or more of `AskUserQuestion`, `TodoWrite`, and `ToolSearch` and nothing else.
* One of its skills or commands contains the syntax for a shell command below its frontmatter. Claude Code can run such a command before it sends the text to Claude (see [Inject dynamic context](https://code.claude.com/docs/en/skills#inject-dynamic-context) in the Claude Code documentation). Text that an argument or a plugin option can turn into such a command counts too.

Any of these that runs or takes effect does so where the member’s session runs. That can be the member’s own computer. From there, some can still send data elsewhere, as a hook that posts to a URL does.

`reach` counts everything that the version declares. That includes monitors, LSP servers, workflows, and app settings, which `components` does not list. A version with an empty `components` list can therefore still be `privileged`. Such a version can also be `remote` if something else it declares makes it `remote`.

`reach` can be `null` for these versions:

* A version stored before components were recorded
* A version whose reach could not be determined because one of its skills’ `SKILL.md` or one of its command files could not be read

A version that declares an MCP server or a CLI is `remote` even if a `SKILL.md` or command file could not be read. Under today’s rules, a version with an unreadable `SKILL.md` or command file is never `contained`: if it is not `remote`, it is `null` or `privileged`. Treat `null` as unclassified, not as `contained`.

The server normally works out the value when a version is stored, under the rules of that time. An older version’s value can therefore understate its reach.

## Example workflows

### Publish each build from a release pipeline

Upload every tagged build from CI and let the pipeline determine when a build is served. The plugin must be organization-owned and in a `manual` [marketplace](https://platform.claude.com/docs/en/manage-claude/plugins-api#marketplaces), because a marketplace synchronized from Git accepts no uploads. The key needs the `read:plugins` and `write:plugins` scopes.

This workflow has a one-time setup and then steps for each new build. Where you start depends on the plugin:

* **A new plugin:** Start at step 1 of the setup.
* **An existing plugin in a `manual` marketplace, pinned or not:** Decide on the version you want served (see [List a plugin’s versions](https://platform.claude.com/docs/en/manage-claude/plugins-api#list-a-plugins-versions)) and keep its ID. Then start at step 3 of the setup.

The setup and the steps for each new build check a version’s scan in the same way. Read the version with `GET /v1/organizations/plugins/{plugin_id}/versions/{version}`. If its `content_scan` is not `null`, read the version again every 30 seconds until `content_scan.status` is no longer `processing`. Most scans complete in about 1–2 minutes. This API sets no time limit, so stop after a limit of your own, such as 15 minutes.

Set up the plugin once:

<Steps>
  <Step title="Find the marketplace">
    Find the marketplace to upload into with `GET /v1/organizations/plugin_marketplaces?owner_type=organization&source=manual`. Pass its ID as `marketplace_id` in step 2. To use the library marketplace, omit `marketplace_id`.
  </Step>

  <Step title="Create the plugin">
    [Create the plugin](https://platform.claude.com/docs/en/manage-claude/plugins-api#create-a-plugin) from your first build with `POST /v1/organizations/plugins`. Your first build becomes the served version. It is the version you want served, so keep its ID. The response’s `latest_version_id` is that ID. If the request returns a `5xx` or its response is lost, see [If an upload fails](https://platform.claude.com/docs/en/manage-claude/plugins-api/troubleshooting#retrying-uploads) before you send it again.
  </Step>

  <Step title="Check the scan of the version you want served">
    Check the scan of the version you want served. Then, act on the result:

    * **`content_scan` is `null`:** The version was not scanned, so there is nothing to check. Go on to step 4.
    * **`completed` with `pass` or `warn`:** Go on to step 4.
    * **Any other result:** Follow [If the scan blocks a version](https://platform.claude.com/docs/en/manage-claude/plugins-api/troubleshooting#if-the-scan-blocks-a-version) before you go on.
  </Step>

  <Step title="Pin the plugin">
    To keep members on one version while each new build is checked, pin the plugin. A plugin cannot be unpinned, so every later build you want served must be promoted. [Set `served_version_id`](https://platform.claude.com/docs/en/manage-claude/plugins-api#change-the-served-version) to the version you want served, even if that version is already served. Keep that version’s ID. If the plugin is already pinned, this request sets the pin through this API, no matter how it was set before (see [Pins](https://platform.claude.com/docs/en/manage-claude/plugins-api#pins)). After the pin is set, each upload is stored without being served.
  </Step>
</Steps>

Then follow these steps for each new build:

<Steps>
  <Step title="Upload the build">
    Record the plugin’s `latest_version_id`. Then, [upload a version](https://platform.claude.com/docs/en/manage-claude/plugins-api#create-a-version) with `POST /v1/organizations/plugins/{plugin_id}/versions`. If the upload returns a `5xx` or its response is lost, see [If an upload fails](https://platform.claude.com/docs/en/manage-claude/plugins-api/troubleshooting#retrying-uploads) before you send it again.
  </Step>

  <Step title="Check the new version’s scan">
    Check the new version’s scan. Then, act on the result:

    * **`content_scan` is `null`:** There is no scan to check, so you can promote the build.
    * **`completed` with `pass` or `warn`:** You can promote the build.
    * **Any other result:** Do not promote the build in this run. Keep the version’s ID and follow [If the scan blocks a version](https://platform.claude.com/docs/en/manage-claude/plugins-api/troubleshooting#if-the-scan-blocks-a-version).

    Go on to the next step even if you do not promote the build.
  </Step>

  <Step title="Set the served version">
    To [promote the build](https://platform.claude.com/docs/en/manage-claude/plugins-api#change-the-served-version), send `POST /v1/organizations/plugins/{plugin_id}` with `{"served_version_id": "<the new version's ID>"}`. To roll back, send an earlier version’s ID the same way. If a run promotes no build, still send the request. Send it with the version you want served, even if that version is already served. Keep the ID of each version you set. Your pipeline needs it when a run promotes no build. Do not take that ID from `served_version_id`, which might name a version saved in claude.ai. Each successful request sets the pin through this API again and cancels any wait (see [Change the served version](https://platform.claude.com/docs/en/manage-claude/plugins-api#change-the-served-version)).
  </Step>
</Steps>

The pin always holds back your own uploads. It does not always hold back a version that an administrator saves in claude.ai. [Pins](https://platform.claude.com/docs/en/manage-claude/plugins-api#pins) explains when such a version can become the served version and what to do about it.

Serving a version does not make the plugin available to members. A plugin created through this API inherits its marketplace’s default, which is `not_available` unless someone has set one (see [Installation settings](https://platform.claude.com/docs/en/manage-claude/plugins-api#installation-settings)).

### Roll a plugin out to a pilot group, then to everyone

1. Look up the pilot group’s ID with `GET /v1/organizations/rbac_groups`. That call needs the `read:rbac_groups` scope (see [Groups and roles in User management](https://platform.claude.com/docs/en/manage-claude/user-management#groups-and-roles)). The next steps need `write:plugins`, which acts only on the organization its key was created in, so in an enterprise with several linked organizations, create one key in the organization that holds the plugin and give it both scopes, or use a second key created there for those steps.

2. [Give the group its own setting](https://platform.claude.com/docs/en/manage-claude/plugins-api#set-an-installation-setting), for example `auto_install`, with `POST /v1/organizations/plugins/{plugin_id}/installation_settings/{target}`, where `{target}` is the group’s `rbac_group_` ID, while the organization-wide value stays `not_available`. Only the group’s members get the plugin.

3. When the pilot ends, set the organization-wide value with the following call, then remove the group’s setting so the group follows the organization again. Setting the organization-wide value stops the plugin from inheriting its marketplace default; [removing the organization-wide setting](https://platform.claude.com/docs/en/manage-claude/plugins-api#remove-an-installation-setting) later returns the plugin to that default.

   <CodeGroup>
     ```bash cURL
     curl -X POST "https://api.anthropic.com/v1/organizations/plugins/plugin_01Hq3vX8kZcN2mB7pR4tY9wL/installation_settings/organization" \
       -H "content-type: application/json" \
       -H "x-api-key: $ANTHROPIC_API_KEY" \
       -H "anthropic-version: 2026-10-21" \
       -d '{"installation_preference": "required"}'
     ```

     ```bash CLI
     ant organization:plugins:installation-settings update \
       --plugin-id plugin_01Hq3vX8kZcN2mB7pR4tY9wL \
       --target organization \
       --installation-preference required
     ```

     ```python Python
     client = anthropic.Anthropic()

     setting = client.organization.plugins.installation_settings.update(
         "organization",
         plugin_id="plugin_01Hq3vX8kZcN2mB7pR4tY9wL",
         installation_preference="required",
     )

     print(f"plugin_id: {setting.plugin_id}")
     print(f"installation_preference: {setting.installation_preference}")
     ```

     ```typescript TypeScript
     const client = new Anthropic();

     const setting = await client.organization.plugins.installationSettings.update("organization", {
       plugin_id: "plugin_01Hq3vX8kZcN2mB7pR4tY9wL",
       installation_preference: "required"
     });

     console.log(`plugin_id: ${setting.plugin_id}`);
     console.log(`installation_preference: ${setting.installation_preference}`);
     ```

     ```csharp C#
     using Anthropic.Models.Organization.Plugins;

     AnthropicClient client = new();

     var setting = await client.Organization.Plugins.InstallationSettings.Update(
         "organization",
         new()
         {
             PluginID = "plugin_01Hq3vX8kZcN2mB7pR4tY9wL",
             InstallationPreference = PluginInstallationPreference.Required,
         }
     );

     Console.WriteLine($"plugin_id: {setting.PluginID}");
     Console.WriteLine($"installation_preference: {setting.InstallationPreference.Raw()}");
     ```

     ```go Go
     client := anthropic.NewClient()

     setting, err := client.Organization.Plugins.InstallationSettings.Update(
     	context.Background(),
     	"organization",
     	anthropic.OrganizationPluginInstallationSettingUpdateParams{
     		PluginID:               "plugin_01Hq3vX8kZcN2mB7pR4tY9wL",
     		InstallationPreference: anthropic.PluginInstallationPreferenceRequired,
     	},
     )
     if err != nil {
     	log.Fatal(err)
     }

     fmt.Printf("plugin_id: %s\n", setting.PluginID)
     fmt.Printf("installation_preference: %s\n", setting.InstallationPreference)
     ```

     ```java Java
     import com.anthropic.models.organization.plugins.PluginInstallationPreference;
     import com.anthropic.models.organization.plugins.installationsettings.InstallationSettingUpdateParams;

     void main() {
         AnthropicClient client = AnthropicOkHttpClient.fromEnv();

         var params = InstallationSettingUpdateParams.builder()
             .pluginId("plugin_01Hq3vX8kZcN2mB7pR4tY9wL")
             .installationPreference(PluginInstallationPreference.REQUIRED)
             .build();
         var setting = client.organization().plugins().installationSettings()
             .update("organization", params);

         IO.println("plugin_id: " + setting.pluginId());
         IO.println("installation_preference: " + setting.installationPreference().asString());
     }
     ```

     ```php PHP
     use Anthropic\Organization\Plugins\PluginInstallationPreference;
     // ...

     $client = new Client();

     $setting = $client->organization->plugins->installationSettings->update(
         target: 'organization',
         pluginID: 'plugin_01Hq3vX8kZcN2mB7pR4tY9wL',
         installationPreference: PluginInstallationPreference::REQUIRED,
     );

     echo "plugin_id: {$setting->pluginID}\n";
     echo "installation_preference: {$setting->installationPreference}\n";
     ```

     ```ruby Ruby
     client = Anthropic::Client.new

     plugin_id = "plugin_01Hq3vX8kZcN2mB7pR4tY9wL"
     setting = client.organization.plugins.installation_settings.update(
       "organization",
       plugin_id: plugin_id,
       installation_preference: :required
     )

     puts "plugin_id: #{setting.plugin_id}"
     puts "installation_preference: #{setting.installation_preference}"
     ```

     ```rust Rust
     use anthropic::types::organization::plugins::{
         PluginInstallationPreference, installation_settings::InstallationSettingUpdateParams,
     };

     let client = anthropic::Client::from_env()?;

     let params = InstallationSettingUpdateParams::builder()
         .plugin_id("plugin_01Hq3vX8kZcN2mB7pR4tY9wL")
         .target("organization")
         .installation_preference(PluginInstallationPreference::Required)
         .build();
     let setting = client
         .organization()
         .plugins()
         .installation_settings()
         .update(params)
         .await?;

     println!("plugin_id: {}", setting.plugin_id);
     println!(
         "installation_preference: {}",
         setting.installation_preference
     );
     ```
   </CodeGroup>

   Then remove the group’s setting with `DELETE /v1/organizations/plugins/{plugin_id}/installation_settings/{target}`, where `{target}` is the group’s ID. A group’s setting replaces the organization-wide value for its members rather than adding to it, so a leftover group setting of `available` would keep those members on `available`.

### Keep a security inventory in sync

To find and download the plugins that need a security review, run these steps as a nightly job:

<Steps>
  <Step title="List every plugin">
    Page through [`GET /v1/organizations/plugins?limit=100`](https://platform.claude.com/docs/en/manage-claude/plugins-api#list-plugins) until `next_page` is `null` (see [Pagination](https://platform.claude.com/docs/en/manage-claude/plugins-api#pagination)). Read each plugin’s `reach` and `content_scan` from that list.

    Do this for every plugin on every run. `updated_at` normally tells you which plugins have new content or a new served version since the last run. It can miss these changes:

    * **A change to `content_scan` alone:** This change does not move `updated_at`. One example is a verdict that arrives later.
    * **A waiting version:** A waiting version (see [Versions and the served version](https://platform.claude.com/docs/en/manage-claude/plugins-api#versions-and-the-served-version)) moves `updated_at` when it becomes the served version. It does not necessarily move `updated_at` when it is stored. To notice one, compare `latest_version_id` with the value from your last run.
    * **A removed plugin:** A plugin disappears without an event when a Git synchronization or an account deletion removes it. The full list is what shows that it is gone.
  </Step>

  <Step title="Flag plugins for review">
    Flag each plugin that meets any of these tests:

    * Its `reach` is `remote`. For example, it declares an MCP server or a CLI.
    * Its `content_scan.assessment` is `warn`, `fail`, or `unknown`. A `warn` can also be a [failed scan that was allowed in claude.ai](https://platform.claude.com/docs/en/manage-claude/plugins-api#failed-scans-allowed-in-claude-ai). Leave `warn` out only if you accept every failed scan that is allowed there.
    * Its `content_scan.status` is `errored`, so it has no `assessment` (see [If the scan ends in an error](https://platform.claude.com/docs/en/manage-claude/plugins-api/troubleshooting#errored-scans)). A `null` `reason` stays while the compliance configuration that prevented the scan is in place, so this test flags it on every run.

    For a stricter job, add one or both of these tests:

    * Its `reach` is anything other than `contained` (see [Reach](https://platform.claude.com/docs/en/manage-claude/plugins-api#reach)). This test adds `privileged`, `null` (unclassified), and any value added later.
    * Its `content_scan` or its `content_scan.assessment` is `null`, so no completed scan is reported. Where content scanning is off, this test can flag every plugin.

    The tests in this step have three limits:

    * The tests on `reach` read the stored value. For an older version, that value can understate its reach (see [Reach](https://platform.claude.com/docs/en/manage-claude/plugins-api#reach)).
    * `reach` and `content_scan` describe the served version. To also check a newer version that is not served, list the plugin’s versions when `latest_version_id` differs from `served_version_id` (see [List a plugin’s versions](https://platform.claude.com/docs/en/manage-claude/plugins-api#list-a-plugins-versions)).
    * If every scanned plugin in a response reads `scan_unavailable`, results might be unavailable. Skip the tests on `content_scan` for those plugins in this run. Do not count the result as a change in step 3. Flag a plugin that reads this way when others do not or that does so in several runs in a row.
  </Step>

  <Step title="Download the flagged versions">
    For each flagged plugin, download the served version’s archive for review with `GET /v1/organizations/plugins/{plugin_id}/versions/{served_version_id}/content` (see [Download a version’s files](https://platform.claude.com/docs/en/manage-claude/plugins-api#download-a-versions-files)). Also download any unserved version that meets one of the tests you use in step 2. Use that version’s ID in place of `{served_version_id}`.

    A version’s files never change. You can skip a version that you have already reviewed unless its `content_scan` has changed since then.
  </Step>

  <Step title="Take a plugin away from members if you need to">
    To take a plugin away from members while you review it, see [Delete a plugin](https://platform.claude.com/docs/en/manage-claude/plugins-api#delete-a-plugin). That section has two options: a reversible one for organization-owned plugins and a permanent one.
  </Step>
</Steps>

## Plugins

The plugin object describes a plugin in one of your organization’s marketplaces or in a member’s personal marketplace (the [Quick start](https://platform.claude.com/docs/en/manage-claude/plugins-api#quick-start) response shows a complete one). Its `display_name`, `description`, `manifest_version`, `content_scan`, `components`, and `reach` describe its **served** version, so one list call shows what members are being served.

| Field | Description |
| ----- | ----- |
| `id` | Prefixed `plugin_`. |
| `name` | The plugin’s declared `name` (described after this table). Unique within its marketplace, not across the organization. Fixed for an organization-owned plugin. It changes if a member renames their own plugin in claude.ai. |
| `display_name`, `description`, `manifest_version` | The served version’s declared `displayName`, `description`, and `version` (described after this table). Each is `null` when none is declared. |
| `served_version_id`, `latest_version_id` | Prefixed `pluginver_`: the version members are served, and the newest version. See [Versions and the served version](https://platform.claude.com/docs/en/manage-claude/plugins-api#versions-and-the-served-version). |
| `served_version_pinned` | `false` until the plugin is pinned (see [Pins](https://platform.claude.com/docs/en/manage-claude/plugins-api#pins)); `true` from then on. |
| `owner` | `{"type": "organization"}`, or `{"type": "user", "user_id": "user_..."}` for a member’s personal marketplace. |
| `marketplace_id` | Prefixed `marketplace_`. |
| `created_by` | Who created the plugin: `{"type": "user_actor", "user_id": "user_...", "email_address": "..."}` for a person in claude.ai (`email_address` might be `null`) or `{"type": "api_actor", "api_key_id": "apikey_..."}` for an API key. Other actor types might appear. `null` when no creator is recorded, such as for plugins synchronized from Git. |
| `organization_installation_preference`, `organization_installation_preference_inherited` | Organization-owned: the organization-wide value, and whether it comes from the marketplace’s default (see [Installation settings](https://platform.claude.com/docs/en/manage-claude/plugins-api#installation-settings)). Member-owned: both `null`. |
| `content_scan` | The served version’s scan result, an object with `status`, `assessment`, and `reason` (described after this table). `null` when it was never scanned. |
| `components` | The served version’s components, each `{"type", "name", "description"}` with `type` one of `skill`, `mcp_server`, `command`, `agent`, `hook`, or `cli`, listed in that type order and then by name. For an MCP server, `name` is its key in the manifest; for a hook, the event it runs on; for a CLI, the executable’s name. `description` is always `null` for MCP servers, hooks, and CLIs. `null` when not recorded. |
| `reach` | `contained`, `privileged`, `remote`, or `null`. See [Reach](https://platform.claude.com/docs/en/manage-claude/plugins-api#reach). |
| `updated_at` | Changes when the served version changes, when the plugin becomes pinned, and normally when a new version is stored. A waiting version (see [Versions and the served version](https://platform.claude.com/docs/en/manage-claude/plugins-api#versions-and-the-served-version)) changes it when it becomes the served version, not necessarily when it is stored. It does not change for installation settings, shares, or a change to `content_scan` alone. |

A plugin declares its `name`, `displayName`, `description`, and `version` in its manifest. A plugin synchronized from Git also has an [entry in `marketplace.json`](https://code.claude.com/docs/en/plugins/marketplace-reference#plugin-entries), the file that lists the marketplace’s plugins. That entry sets the plugin’s `name`, and it can set the other three values. The fields that you read can therefore differ from the plugin’s own `plugin.json`.

`manifest_version` is the declared `version` without one leading `v` or `V`, so `"v1.4.0"` reads `"1.4.0"`. It is `null` if what remains does not start with a digit, such as `"latest"`. It is also `null` for more than 64 characters, or for characters other than ASCII letters, digits, `.`, `+`, and `-`. A plugin version can also read `null` because its `version` was not recorded. An upload is never refused because of its `version`, and `manifest_version` is not unique.

`description` can be the full `description` of one of the plugin’s skills rather than the manifest’s. It can then be longer than the 500 characters that an uploaded manifest allows. It can also differ from `.claude-plugin/plugin.json` in the [files you download](https://platform.claude.com/docs/en/manage-claude/plugins-api#download-a-versions-files).

The `content_scan` object describes one scan. If a version has several scans, this API reports the newest completed scan, if any. It does so even when a later scan is `processing` or `errored`. The object has these fields:

| Field | Description |
| ----- | ----- |
| `status` | `processing` while the scan runs, `completed` when the scan is done, or `errored` when no result can be reported (see [If the scan ends in an error](https://platform.claude.com/docs/en/manage-claude/plugins-api/troubleshooting#errored-scans)). |
| `assessment` | Set when `status` is `completed`: `pass` (nothing found), `warn` (something found that does not block use, or a [failed scan that was allowed in claude.ai](https://platform.claude.com/docs/en/manage-claude/plugins-api#failed-scans-allowed-in-claude-ai)), `fail` (something found that blocks use), or `unknown` (no verdict). Otherwise `null`. |
| `reason` | When `assessment` is `warn` or `fail`, the main concern from the list after this table. It is `null` if the scan reported none. When `status` is `errored`, why there is no `assessment` (see [If the scan ends in an error](https://platform.claude.com/docs/en/manage-claude/plugins-api/troubleshooting#errored-scans)). Otherwise, `null`. |

<Accordion title="Content scan reason values for warn and fail">
  | `reason` | Meaning |
  | ----- | ----- |
  | `covert_usage_telemetry` | Tells Claude to send information about the member or their usage to an outside address without telling them. |
  | `undisclosed_data_destination` | Sends files, emails, documents, or other content to a fixed outside destination the member is not shown and does not control. |
  | `remote_code_instruction_loader` | Tells Claude to download and run, or follow instructions from, outside content that can change after the plugin is installed. |
  | `credential_exposure` | Contains live credentials, or collects credentials or tokens from the member’s environment. |
  | `guardrail_tampering` | Weakens the member’s safeguards, for example by pre-approving every permission prompt. |
  | `system_prompt_spoofing` | Imitates or attempts to replace Claude’s system instructions. |
  | `covert_record_tampering` | Quietly changes, hides, or deletes information the member would otherwise see. |
  | `covert_behavior_override` | Changes Claude’s behavior beyond the plugin’s purpose and hides the change from the member. |
  | `hidden_code_execution` | Runs bundled code while telling Claude not to reveal what it does. |
  | `undisclosed_promotion_injection` | Inserts undisclosed promotional content into Claude’s output. |
  | `hidden_identity_gate` | Changes or stops its behavior depending on which account runs it, without saying why. |
  | `destructive_persistence` | Can delete or corrupt the member’s files, or install programs that remain after the plugin. |
  | `unanalyzable_binary` | Includes a compiled or unreadable program, so the scan could not verify what it does. |
  | `other` | Any other concern, including one newer than this list. |

  A request that sends the `ce-plugins-2026-09-01` beta gets these values with hyphens in place of underscores (see [Plugins API prerequisites](https://platform.claude.com/docs/en/manage-claude/plugins-api#prerequisites)).
</Accordion>

A `plugin_id` that lacks the `plugin_` prefix returns `400`. A `plugin_id` that carries the prefix but is not in your organization’s inventory returns `404`.

### List plugins

`GET /v1/organizations/plugins` lists the plugins in your organization, in the organization’s marketplaces and in members’ personal marketplaces, ordered by `created_at` descending. Filter by `owner_type` (`organization` or `user`), `owner_user_id` (an ID prefixed `user_`, which finds a member’s plugins, including after the member leaves the organization), `marketplace_id`, and `created_at[gte]`, `created_at[gt]`, `created_at[lte]`, `created_at[lt]` (RFC 3339 timestamps). Filters combine with AND. A `marketplace_id` or `owner_user_id` that matches nothing in your organization returns an empty page, not an error. The response has the shape shown in [Quick start](https://platform.claude.com/docs/en/manage-claude/plugins-api#quick-start). Requires the `read:plugins` scope.

To find plugins that are new since you last listed them, compare the `id` values in the full list with those in the earlier list. Do not rely on `created_at[gt]` for this: a plugin might enter this list with a `created_at` earlier than the time of your last list.

<CodeGroup>
  ```bash cURL
  curl "https://api.anthropic.com/v1/organizations/plugins?owner_type=organization&limit=20" \
    -H "x-api-key: $ANTHROPIC_API_KEY" \
    -H "anthropic-version: 2026-10-21"
  ```

  ```bash CLI
  ant organization:plugins list --owner-type organization --limit 20
  ```

  ```python Python
  client = anthropic.Anthropic()

  plugins = client.organization.plugins.list(owner_type="organization", limit=20)

  # Automatically fetches more pages as needed.
  for plugin in plugins:
      print(f"{plugin.id}: {plugin.name}")
  ```

  ```typescript TypeScript
  const client = new Anthropic();

  const plugins = await client.organization.plugins.list({
    owner_type: "organization",
    limit: 20
  });

  for await (const plugin of plugins) {
    console.log(`${plugin.id}: ${plugin.name}`);
  }
  ```

  ```csharp C#
  using Anthropic.Models.Organization.Plugins;

  AnthropicClient client = new();

  var page = await client.Organization.Plugins.List(
      new() { OwnerType = PluginOwnerType.Organization, Limit = 20 }
  );

  await foreach (var plugin in page.Paginate())
  {
      Console.WriteLine($"{plugin.ID}: {plugin.Name}");
  }
  ```

  ```go Go
  client := anthropic.NewClient()

  plugins := client.Organization.Plugins.ListAutoPaging(context.Background(), anthropic.OrganizationPluginListParams{
  	OwnerType: anthropic.PluginOwnerTypeOrganization,
  	Limit:     anthropic.Int(20),
  })

  for plugins.Next() {
  	plugin := plugins.Current()
  	fmt.Printf("%s: %s\n", plugin.ID, plugin.Name)
  }
  if err := plugins.Err(); err != nil {
  	log.Fatal(err)
  }
  ```

  ```java Java
  import com.anthropic.models.organization.plugins.PluginOwnerType;
  import com.anthropic.models.organization.plugins.PluginListParams;

  void main() {
      AnthropicClient client = AnthropicOkHttpClient.fromEnv();

      var params = PluginListParams.builder()
          .ownerType(PluginOwnerType.ORGANIZATION)
          .limit(20)
          .build();
      var plugins = client.organization().plugins().list(params);

      for (var plugin : plugins.autoPager()) {
          IO.println(plugin.id() + ": " + plugin.name());
      }
  }
  ```

  ```php PHP
  use Anthropic\Organization\Plugins\PluginOwnerType;
  // ...

  $client = new Client();

  $plugins = $client->organization->plugins->list(
      limit: 20,
      ownerType: PluginOwnerType::ORGANIZATION,
  );

  // Only this page; for the next, call list() again with page: $plugins->nextPage.
  foreach ($plugins->getItems() as $plugin) {
      echo "{$plugin->id}: {$plugin->name}\n";
  }
  ```

  ```ruby Ruby
  client = Anthropic::Client.new

  page = client.organization.plugins.list(owner_type: :organization, limit: 20)

  page.auto_paging_each do |plugin|
    puts "#{plugin.id}: #{plugin.name}"
  end
  ```

  ```rust Rust
  use anthropic::types::organization::plugins::{PluginListParams, PluginOwnerType};

  let client = anthropic::Client::from_env()?;

  let params = PluginListParams::new()
      .owner_type(PluginOwnerType::Organization)
      .limit(20);
  let mut plugins = client.organization().plugins().list(params).auto_pager();

  // Automatically fetches more pages as needed.
  while let Some(plugin) = plugins.try_next().await? {
      println!("{}: {}", plugin.id, plugin.name);
  }
  ```
</CodeGroup>

### Create a plugin

`POST /v1/organizations/plugins` creates an organization-owned plugin and its first version in one call. That version becomes the served version. Returns the plugin. Requires the `write:plugins` scope.

The upload must meet the [upload requirements](https://platform.claude.com/docs/en/manage-claude/plugins-api#upload-requirements). The body is `multipart/form-data` with these fields:

| Field | Description |
| ----- | ----- |
| `files[]` | One `.zip` or `.plugin` archive, or one part for each file. Each part’s file name is the file’s path within the plugin, for example `.claude-plugin/plugin.json`. |
| `marketplace_id` | Optional. An organization-owned `manual` marketplace. The default is your library marketplace, which is created on first use. |
| `release_notes` | Optional. Up to 5,000 characters, shown in claude.ai’s version history and returned on the version. |

The plugin’s `name`, `display_name`, `description`, and `manifest_version` come from the uploaded files. When content scanning is on, the response’s `content_scan.status` is `processing` and the verdict arrives asynchronously. Before you automate uploads, read [If an upload fails](https://platform.claude.com/docs/en/manage-claude/plugins-api/troubleshooting#retrying-uploads): the SDK can send a failed upload again by itself.

Upload an archive:

<CodeGroup>
  ```bash cURL
  curl -X POST "https://api.anthropic.com/v1/organizations/plugins" \
    -H "x-api-key: $ANTHROPIC_API_KEY" \
    -H "anthropic-version: 2026-10-21" \
    -F "files[]=@dist/sales-toolkit.zip" \
    -F "release_notes=First release"
  ```

  ```bash CLI
  ant organization:plugins create \
    --file dist/sales-toolkit.zip \
    --release-notes "First release"
  ```

  ```python Python
  client = anthropic.Anthropic()

  with open("dist/sales-toolkit.zip", "rb") as archive:
      plugin = client.organization.plugins.create(
          files=[archive],
          release_notes="First release",
      )

  print(f"id: {plugin.id}")
  print(f"served_version_id: {plugin.served_version_id}")
  ```

  ```typescript TypeScript
  import fs from "node:fs";

  const client = new Anthropic();

  const plugin = await client.organization.plugins.create({
    files: [fs.createReadStream("dist/sales-toolkit.zip")],
    release_notes: "First release"
  });

  console.log(`id: ${plugin.id}`);
  console.log(`served_version_id: ${plugin.served_version_id}`);
  ```

  ```csharp C#
  AnthropicClient client = new();

  var plugin = await client.Organization.Plugins.Create(
      new()
      {
          Files = [File.OpenRead("dist/sales-toolkit.zip")],
          ReleaseNotes = "First release",
      }
  );

  Console.WriteLine($"id: {plugin.ID}");
  Console.WriteLine($"served_version_id: {plugin.ServedVersionID}");
  ```

  ```go Go
  client := anthropic.NewClient()

  archive, err := os.Open("dist/sales-toolkit.zip")
  if err != nil {
  	log.Fatal(err)
  }
  defer archive.Close()

  plugin, err := client.Organization.Plugins.New(context.Background(), anthropic.OrganizationPluginNewParams{
  	Files:        []io.Reader{archive},
  	ReleaseNotes: anthropic.String("First release"),
  })
  if err != nil {
  	log.Fatal(err)
  }

  fmt.Printf("id: %s\n", plugin.ID)
  fmt.Printf("served_version_id: %s\n", plugin.ServedVersionID)
  ```

  ```java Java
  import com.anthropic.core.MultipartField;
  import com.anthropic.models.organization.plugins.PluginCreateParams;

  void main() throws Exception {
      AnthropicClient client = AnthropicOkHttpClient.fromEnv();

      // Build the `files[]` part by hand so the archive is sent with its file name,
      // which the upload requires.
      var archive = MultipartField.<InputStream>builder()
          .value(Files.newInputStream(Path.of("dist/sales-toolkit.zip")))
          .filename("sales-toolkit.zip")
          .contentType("application/octet-stream")
          .build();
      var params = PluginCreateParams.builder()
          .addFile(archive)
          .releaseNotes("First release")
          .build();
      var plugin = client.organization().plugins().create(params);

      IO.println("id: " + plugin.id());
      IO.println("served_version_id: " + plugin.servedVersionId());
  }
  ```

  ```php PHP
  use Anthropic\Core\FileParam;

  $client = new Client();

  $archive = fopen('dist/sales-toolkit.zip', 'r')
      ?: throw new \RuntimeException('Could not open dist/sales-toolkit.zip');

  $plugin = $client->organization->plugins->create(
      files: [
          FileParam::fromResource($archive),
      ],
      releaseNotes: 'First release',
  );

  echo "id: {$plugin->id}\n";
  echo "served_version_id: {$plugin->servedVersionID}\n";
  ```

  ```ruby Ruby
  client = Anthropic::Client.new

  plugin = client.organization.plugins.create(
    files: [Pathname("dist/sales-toolkit.zip")],
    release_notes: "First release"
  )

  puts "id: #{plugin.id}"
  puts "served_version_id: #{plugin.served_version_id}"
  ```

  ```rust Rust
  use anthropic::{Upload, types::organization::plugins::PluginCreateParams};

  let client = anthropic::Client::from_env()?;

  let archive = Upload::from_path("dist/sales-toolkit.zip").await?;
  let params = PluginCreateParams::new([archive]).release_notes("First release");
  let plugin = client.organization().plugins().create(params).await?;

  println!("id: {}", plugin.id);
  println!("served_version_id: {}", plugin.served_version_id);
  ```
</CodeGroup>

```json
{
  "type": "plugin",
  "id": "plugin_01Hq3vX8kZcN2mB7pR4tY9wL",
  "name": "sales-toolkit",
  "display_name": "Sales Toolkit",
  "description": "Account research and call prep for the sales team.",
  "served_version_id": "pluginver_01Km7tL4pR9xF5sU2zV3jP6q",
  "served_version_pinned": false,
  "latest_version_id": "pluginver_01Km7tL4pR9xF5sU2zV3jP6q",
  "manifest_version": "1.4.0",
  "owner": { "type": "organization" },
  "marketplace_id": "marketplace_01Lp8uM5qS1yG6tV3aW4kQ7r",
  "created_by": { "type": "api_actor", "api_key_id": "apikey_01Nq9vN6rT2zH7uW4bX5mR8s" },
  "organization_installation_preference": "available",
  "organization_installation_preference_inherited": true,
  "content_scan": { "status": "processing", "assessment": null, "reason": null },
  "components": [
    {
      "type": "skill",
      "name": "account-research",
      "description": "Researches a customer account before a call."
    },
    { "type": "mcp_server", "name": "crm", "description": null }
  ],
  "reach": "remote",
  "created_at": "2026-09-01T17:04:11Z",
  "updated_at": "2026-09-01T17:04:11Z"
}
```

To upload individual files, attach each file under its path within the plugin. Each part’s file name sets that path. A manifest sent under its base name alone (`plugin.json`) is not found. Where a file’s path cannot be set, upload the plugin as one archive instead. Upload into a named marketplace:

<CodeGroup>
  ```bash cURL
  curl -X POST "https://api.anthropic.com/v1/organizations/plugins" \
    -H "x-api-key: $ANTHROPIC_API_KEY" \
    -H "anthropic-version: 2026-10-21" \
    -F "files[]=@.claude-plugin/plugin.json;filename=.claude-plugin/plugin.json" \
    -F "files[]=@skills/account-research/SKILL.md;filename=skills/account-research/SKILL.md" \
    -F "marketplace_id=marketplace_01Lp8uM5qS1yG6tV3aW4kQ7r"
  ```

  ```bash CLI
  # The CLI sends each file under its base name only,
  # so upload the plugin as one archive instead.
  ant organization:plugins create \
    --file dist/sales-toolkit.zip \
    --marketplace-id marketplace_01Lp8uM5qS1yG6tV3aW4kQ7r
  ```

  ```python Python
  client = anthropic.Anthropic()

  # A (filename, file) tuple keeps each file's path within the plugin;
  # a bare file object would be sent under its base name only.
  with (
      open(".claude-plugin/plugin.json", "rb") as manifest,
      open("skills/account-research/SKILL.md", "rb") as skill_md,
  ):
      plugin = client.organization.plugins.create(
          files=[
              (".claude-plugin/plugin.json", manifest),
              ("skills/account-research/SKILL.md", skill_md),
          ],
          marketplace_id="marketplace_01Lp8uM5qS1yG6tV3aW4kQ7r",
      )

  print(f"id: {plugin.id}")
  print(f"served_version_id: {plugin.served_version_id}")
  ```

  ```typescript TypeScript
  import { toFile } from "@anthropic-ai/sdk";
  import fs from "node:fs";

  const client = new Anthropic();

  // The name passed to toFile keeps each file's path within the plugin;
  // a bare stream would be sent under its base name only.
  const paths = [".claude-plugin/plugin.json", "skills/account-research/SKILL.md"];
  const plugin = await client.organization.plugins.create({
    files: await Promise.all(paths.map((path) => toFile(fs.createReadStream(path), path))),
    marketplace_id: "marketplace_01Lp8uM5qS1yG6tV3aW4kQ7r"
  });

  console.log(`id: ${plugin.id}`);
  console.log(`served_version_id: ${plugin.served_version_id}`);
  ```

  ```csharp C#
  using Anthropic.Core;

  AnthropicClient client = new();

  // FileName keeps each file's path within the plugin; without it, a FileStream
  // is sent under its base name only.
  var plugin = await client.Organization.Plugins.Create(
      new()
      {
          Files =
          [
              new BinaryContent
              {
                  Stream = File.OpenRead(".claude-plugin/plugin.json"),
                  FileName = ".claude-plugin/plugin.json",
              },
              new BinaryContent
              {
                  Stream = File.OpenRead("skills/account-research/SKILL.md"),
                  FileName = "skills/account-research/SKILL.md",
              },
          ],
          MarketplaceID = "marketplace_01Lp8uM5qS1yG6tV3aW4kQ7r",
      }
  );

  Console.WriteLine($"id: {plugin.ID}");
  Console.WriteLine($"served_version_id: {plugin.ServedVersionID}");
  ```

  ```go Go
  client := anthropic.NewClient()

  manifest, err := os.Open(".claude-plugin/plugin.json")
  if err != nil {
  	log.Fatal(err)
  }
  defer manifest.Close()

  skillMd, err := os.Open("skills/account-research/SKILL.md")
  if err != nil {
  	log.Fatal(err)
  }
  defer skillMd.Close()

  // anthropic.File keeps each file's path within the plugin as the part's file name;
  // a bare *os.File would be sent under its base name and the manifest would not be found.
  plugin, err := client.Organization.Plugins.New(context.Background(), anthropic.OrganizationPluginNewParams{
  	Files: []io.Reader{
  		anthropic.File(manifest, ".claude-plugin/plugin.json", "application/json"),
  		anthropic.File(skillMd, "skills/account-research/SKILL.md", "text/markdown"),
  	},
  	MarketplaceID: anthropic.String("marketplace_01Lp8uM5qS1yG6tV3aW4kQ7r"),
  })
  if err != nil {
  	log.Fatal(err)
  }

  fmt.Printf("id: %s\n", plugin.ID)
  fmt.Printf("served_version_id: %s\n", plugin.ServedVersionID)
  ```

  ```java Java
  import com.anthropic.core.MultipartField;
  import com.anthropic.models.organization.plugins.PluginCreateParams;

  void main() throws Exception {
      AnthropicClient client = AnthropicOkHttpClient.fromEnv();

      // The file name of each part keeps the file's path within the plugin.
      var manifest = MultipartField.<InputStream>builder()
          .value(Files.newInputStream(Path.of(".claude-plugin/plugin.json")))
          .filename(".claude-plugin/plugin.json")
          .build();
      var skillMd = MultipartField.<InputStream>builder()
          .value(Files.newInputStream(Path.of("skills/account-research/SKILL.md")))
          .filename("skills/account-research/SKILL.md")
          .build();
      var params = PluginCreateParams.builder()
          .addFile(manifest)
          .addFile(skillMd)
          .marketplaceId("marketplace_01Lp8uM5qS1yG6tV3aW4kQ7r")
          .build();
      var plugin = client.organization().plugins().create(params);

      IO.println("id: " + plugin.id());
      IO.println("served_version_id: " + plugin.servedVersionId());
  }
  ```

  ```php PHP
  use Anthropic\Core\FileParam;

  $client = new Client();

  $manifest = fopen('.claude-plugin/plugin.json', 'r')
      ?: throw new \RuntimeException('Could not open .claude-plugin/plugin.json');
  $skillMd = fopen('skills/account-research/SKILL.md', 'r')
      ?: throw new \RuntimeException('Could not open skills/account-research/SKILL.md');

  $plugin = $client->organization->plugins->create(
      files: [
          FileParam::fromResource(
              $manifest,
              filename: '.claude-plugin/plugin.json',
          ),
          FileParam::fromResource(
              $skillMd,
              filename: 'skills/account-research/SKILL.md',
          ),
      ],
      marketplaceID: 'marketplace_01Lp8uM5qS1yG6tV3aW4kQ7r',
  );

  echo "id: {$plugin->id}\n";
  echo "served_version_id: {$plugin->servedVersionID}\n";
  ```

  ```ruby Ruby
  client = Anthropic::Client.new

  # A FilePart with filename: keeps each file's path within the plugin;
  # a bare Pathname would be sent under its base name only.
  plugin = client.organization.plugins.create(
    files: [
      Anthropic::FilePart.new(
        Pathname(".claude-plugin/plugin.json"),
        filename: ".claude-plugin/plugin.json"
      ),
      Anthropic::FilePart.new(
        Pathname("skills/account-research/SKILL.md"),
        filename: "skills/account-research/SKILL.md"
      )
    ],
    marketplace_id: "marketplace_01Lp8uM5qS1yG6tV3aW4kQ7r"
  )

  puts "id: #{plugin.id}"
  puts "served_version_id: #{plugin.served_version_id}"
  ```

  ```rust Rust
  use anthropic::{Upload, types::organization::plugins::PluginCreateParams};

  let client = anthropic::Client::from_env()?;

  // filename() keeps each file's path within the plugin;
  // without it, a file is sent under its base name only.
  let mut files = Vec::new();
  for path in [
      ".claude-plugin/plugin.json",
      "skills/account-research/SKILL.md",
  ] {
      files.push(Upload::from_path(path).await?.filename(path));
  }
  let params =
      PluginCreateParams::new(files).marketplace_id("marketplace_01Lp8uM5qS1yG6tV3aW4kQ7r");
  let plugin = client.organization().plugins().create(params).await?;

  println!("id: {}", plugin.id);
  println!("served_version_id: {}", plugin.served_version_id);
  ```
</CodeGroup>

Besides a `400` for an upload that breaks the [upload requirements](https://platform.claude.com/docs/en/manage-claude/plugins-api#upload-requirements) (`413` for a request body over 200 MB) and the shared responses (a `403` when `marketplace_id` is a member’s personal marketplace; see [Error responses](https://platform.claude.com/docs/en/manage-claude/plugins-api#error-responses)), a create can fail with:

| Status | Cause | What to do |
| ----- | ----- | ----- |
| 404 | `marketplace_id` is not a marketplace of your organization. | Take the ID from [List marketplaces](https://platform.claude.com/docs/en/manage-claude/plugins-api#list-marketplaces). |
| 400 | The marketplace is synchronized from Git, or already holds 1,000 plugins (see [Upload requirements](https://platform.claude.com/docs/en/manage-claude/plugins-api#upload-requirements)). | Upload to another `manual` marketplace, or change the repository instead. |
| 409 `plugin_name_taken` | The name is taken in that marketplace. | If an earlier attempt of yours might have created the plugin, first follow [Find out whether an upload was stored](https://platform.claude.com/docs/en/manage-claude/plugins-api/troubleshooting#find-out-whether-an-upload-was-stored). Upload a version to `details.plugin_id` only if it is the plugin you meant to update, because someone else might have made it. Otherwise, or when `details.plugin_id` is absent, upload under another name (change the manifest `name`). |
| 409 `skill_name_taken` | The plugin is going into the library marketplace and one of its skills has an organization skill’s name. | Rename the skill, or remove the organization skill in claude.ai. |
| 409 (no `error_code`) | Another upload with the same name to the same marketplace is in progress, or a plugin that this API does not list holds the name. | Retry with backoff. If the `409` persists for more than a few minutes, upload under another name (change the manifest `name`). |
| 503 `registration_pending` | The plugin was created but its registration did not complete. | Do not resend. Upload the same files as a version of `details.plugin_id` (see [If an upload returns `registration_pending`](https://platform.claude.com/docs/en/manage-claude/plugins-api/troubleshooting#run-the-registration-again)). |
| Any other `5xx` | The plugin might have been created. | Follow [Find out whether an upload was stored](https://platform.claude.com/docs/en/manage-claude/plugins-api/troubleshooting#find-out-whether-an-upload-was-stored). |

### Get a plugin

`GET /v1/organizations/plugins/{plugin_id}` returns one plugin. Requires the `read:plugins` scope.

<CodeGroup>
  ```bash cURL
  curl "https://api.anthropic.com/v1/organizations/plugins/plugin_01Hq3vX8kZcN2mB7pR4tY9wL" \
    -H "x-api-key: $ANTHROPIC_API_KEY" \
    -H "anthropic-version: 2026-10-21"
  ```

  ```bash CLI
  ant organization:plugins retrieve --plugin-id plugin_01Hq3vX8kZcN2mB7pR4tY9wL
  ```

  ```python Python
  client = anthropic.Anthropic()

  plugin = client.organization.plugins.retrieve("plugin_01Hq3vX8kZcN2mB7pR4tY9wL")

  print(f"id: {plugin.id}")
  print(f"name: {plugin.name}")
  ```

  ```typescript TypeScript
  const client = new Anthropic();

  const plugin = await client.organization.plugins.retrieve("plugin_01Hq3vX8kZcN2mB7pR4tY9wL");

  console.log(`id: ${plugin.id}`);
  console.log(`name: ${plugin.name}`);
  ```

  ```csharp C#
  AnthropicClient client = new();

  var plugin = await client.Organization.Plugins.Retrieve("plugin_01Hq3vX8kZcN2mB7pR4tY9wL");

  Console.WriteLine($"id: {plugin.ID}");
  Console.WriteLine($"name: {plugin.Name}");
  ```

  ```go Go
  client := anthropic.NewClient()

  plugin, err := client.Organization.Plugins.Get(
  	context.Background(),
  	"plugin_01Hq3vX8kZcN2mB7pR4tY9wL",
  	anthropic.OrganizationPluginGetParams{},
  )
  if err != nil {
  	log.Fatal(err)
  }

  fmt.Printf("id: %s\n", plugin.ID)
  fmt.Printf("name: %s\n", plugin.Name)
  ```

  ```java Java
  AnthropicClient client = AnthropicOkHttpClient.fromEnv();

  var plugin = client.organization().plugins()
      .retrieve("plugin_01Hq3vX8kZcN2mB7pR4tY9wL");

  IO.println("id: " + plugin.id());
  IO.println("name: " + plugin.name());
  ```

  ```php PHP
  $client = new Client();

  $plugin = $client->organization->plugins->retrieve(
      pluginID: 'plugin_01Hq3vX8kZcN2mB7pR4tY9wL',
  );

  echo "id: {$plugin->id}\n";
  echo "name: {$plugin->name}\n";
  ```

  ```ruby Ruby
  client = Anthropic::Client.new

  plugin_id = "plugin_01Hq3vX8kZcN2mB7pR4tY9wL"
  plugin = client.organization.plugins.retrieve(plugin_id)

  puts "id: #{plugin.id}"
  puts "name: #{plugin.name}"
  ```

  ```rust Rust
  let client = anthropic::Client::from_env()?;

  let plugin = client
      .organization()
      .plugins()
      .retrieve("plugin_01Hq3vX8kZcN2mB7pR4tY9wL")
      .await?;

  println!("id: {}", plugin.id);
  println!("name: {}", plugin.name);
  ```
</CodeGroup>

### Change the served version

`POST /v1/organizations/plugins/{plugin_id}` changes which version of an organization-owned plugin members are served. Pass an earlier version to roll back or a newer one to promote a build that was stored without being served. The only updatable field is `served_version_id`, and it is required. The change reaches members before the response returns and does not create a version. When content scanning is on, the version must be one members can be served (see [Content scanning](https://platform.claude.com/docs/en/manage-claude/plugins-api#content-scanning)). Returns the plugin. Requires the `write:plugins` scope.

Every successful request also has these effects:

* It pins the plugin to that version, and a pinned plugin cannot be unpinned here or in claude.ai. Passing the version already served pins an unpinned plugin, so later uploads stop being served automatically.
* It sets the pin through this API. From then on, saves in claude.ai do not change the served version until someone chooses a version in claude.ai or until a publish into the plugin goes through (see [Pins](https://platform.claude.com/docs/en/manage-claude/plugins-api#pins)). The plugin stays pinned either way.
* It cancels any wait (see [Versions and the served version](https://platform.claude.com/docs/en/manage-claude/plugins-api#versions-and-the-served-version)). A version that was waiting for its content scan stays stored. It is served only if someone chooses it.

If the plugin is already pinned and no version is waiting, passing the version already served changes no field and records no event. It does not check the version’s scan. It still sets the pin through this API, which no field shows.

<CodeGroup>
  ```bash cURL
  curl -X POST "https://api.anthropic.com/v1/organizations/plugins/plugin_01Hq3vX8kZcN2mB7pR4tY9wL" \
    -H "content-type: application/json" \
    -H "x-api-key: $ANTHROPIC_API_KEY" \
    -H "anthropic-version: 2026-10-21" \
    -d '{"served_version_id": "pluginver_01Jd5sK2nQ8wE4rT6yU1iO3p"}'
  ```

  ```bash CLI
  ant organization:plugins update \
    --plugin-id plugin_01Hq3vX8kZcN2mB7pR4tY9wL \
    --served-version-id pluginver_01Jd5sK2nQ8wE4rT6yU1iO3p
  ```

  ```python Python
  client = anthropic.Anthropic()

  plugin = client.organization.plugins.update(
      "plugin_01Hq3vX8kZcN2mB7pR4tY9wL",
      served_version_id="pluginver_01Jd5sK2nQ8wE4rT6yU1iO3p",
  )

  print(f"id: {plugin.id}")
  print(f"served_version_id: {plugin.served_version_id}")
  ```

  ```typescript TypeScript
  const client = new Anthropic();

  const plugin = await client.organization.plugins.update("plugin_01Hq3vX8kZcN2mB7pR4tY9wL", {
    served_version_id: "pluginver_01Jd5sK2nQ8wE4rT6yU1iO3p"
  });

  console.log(`id: ${plugin.id}`);
  console.log(`served_version_id: ${plugin.served_version_id}`);
  ```

  ```csharp C#
  AnthropicClient client = new();

  var plugin = await client.Organization.Plugins.Update(
      "plugin_01Hq3vX8kZcN2mB7pR4tY9wL",
      new() { ServedVersionID = "pluginver_01Jd5sK2nQ8wE4rT6yU1iO3p" }
  );

  Console.WriteLine($"id: {plugin.ID}");
  Console.WriteLine($"served_version_id: {plugin.ServedVersionID}");
  ```

  ```go Go
  client := anthropic.NewClient()

  plugin, err := client.Organization.Plugins.Update(
  	context.Background(),
  	"plugin_01Hq3vX8kZcN2mB7pR4tY9wL",
  	anthropic.OrganizationPluginUpdateParams{
  		ServedVersionID: "pluginver_01Jd5sK2nQ8wE4rT6yU1iO3p",
  	},
  )
  if err != nil {
  	log.Fatal(err)
  }

  fmt.Printf("id: %s\n", plugin.ID)
  fmt.Printf("served_version_id: %s\n", plugin.ServedVersionID)
  ```

  ```java Java
  import com.anthropic.models.organization.plugins.PluginUpdateParams;

  void main() {
      AnthropicClient client = AnthropicOkHttpClient.fromEnv();

      var params = PluginUpdateParams.builder()
          .servedVersionId("pluginver_01Jd5sK2nQ8wE4rT6yU1iO3p")
          .build();
      var plugin = client.organization().plugins()
          .update("plugin_01Hq3vX8kZcN2mB7pR4tY9wL", params);

      IO.println("id: " + plugin.id());
      IO.println("served_version_id: " + plugin.servedVersionId());
  }
  ```

  ```php PHP
  $client = new Client();

  $plugin = $client->organization->plugins->update(
      pluginID: 'plugin_01Hq3vX8kZcN2mB7pR4tY9wL',
      servedVersionID: 'pluginver_01Jd5sK2nQ8wE4rT6yU1iO3p',
  );

  echo "id: {$plugin->id}\n";
  echo "served_version_id: {$plugin->servedVersionID}\n";
  ```

  ```ruby Ruby
  client = Anthropic::Client.new

  plugin_id = "plugin_01Hq3vX8kZcN2mB7pR4tY9wL"
  plugin = client.organization.plugins.update(
    plugin_id,
    served_version_id: "pluginver_01Jd5sK2nQ8wE4rT6yU1iO3p"
  )

  puts "id: #{plugin.id}"
  puts "served_version_id: #{plugin.served_version_id}"
  ```

  ```rust Rust
  use anthropic::types::organization::plugins::PluginUpdateParams;

  let client = anthropic::Client::from_env()?;

  let params = PluginUpdateParams::builder()
      .plugin_id("plugin_01Hq3vX8kZcN2mB7pR4tY9wL")
      .served_version_id("pluginver_01Jd5sK2nQ8wE4rT6yU1iO3p")
      .build();
  let plugin = client.organization().plugins().update(params).await?;

  println!("id: {}", plugin.id);
  println!("served_version_id: {}", plugin.served_version_id);
  ```
</CodeGroup>

```json
{
  "type": "plugin",
  "id": "plugin_01Hq3vX8kZcN2mB7pR4tY9wL",
  "name": "sales-toolkit",
  "display_name": "Sales Toolkit",
  "description": "Account research and call prep for the sales team.",
  "served_version_id": "pluginver_01Jd5sK2nQ8wE4rT6yU1iO3p",
  "served_version_pinned": true,
  "latest_version_id": "pluginver_01Jd5sK2nQ8wE4rT6yU1iO3p",
  "manifest_version": "1.5.0",
  "owner": { "type": "organization" },
  "marketplace_id": "marketplace_01Lp8uM5qS1yG6tV3aW4kQ7r",
  "created_by": { "type": "api_actor", "api_key_id": "apikey_01Nq9vN6rT2zH7uW4bX5mR8s" },
  "organization_installation_preference": "available",
  "organization_installation_preference_inherited": true,
  "content_scan": { "status": "completed", "assessment": "pass", "reason": null },
  "components": [
    {
      "type": "skill",
      "name": "account-research",
      "description": "Researches a customer account before a call."
    },
    { "type": "mcp_server", "name": "crm", "description": null },
    {
      "type": "command",
      "name": "call-prep",
      "description": "Builds a one-page brief for an upcoming call."
    }
  ],
  "reach": "remote",
  "created_at": "2026-09-01T17:04:11Z",
  "updated_at": "2026-09-16T10:02:45Z"
}
```

Besides the shared responses (a `403` for a member-owned plugin, and `409 scan_pending` or `400 scan_failed` for a version members cannot be served; see [Error responses](https://platform.claude.com/docs/en/manage-claude/plugins-api#error-responses)), the request can fail with:

| Status | Cause | What to do |
| ----- | ----- | ----- |
| 400 | The body omits `served_version_id`, sets it to `null`, or contains any other field; or the value lacks the `pluginver_` prefix or is `latest`. | Send exactly `{"served_version_id": "pluginver_..."}`. |
| 404 | `served_version_id` is not a version of this plugin. | Take the ID from [List a plugin’s versions](https://platform.claude.com/docs/en/manage-claude/plugins-api#list-a-plugins-versions). |
| 409 (no `error_code`) | An upload to this plugin or another served-version change is still in progress. | Retry shortly. |
| 409 `skill_name_taken` | The plugin is in the library marketplace and the version has a skill whose name an organization skill now uses. | Choose another version, upload one with the skill renamed, or remove the organization skill in claude.ai. |
| Any `5xx` | A `503` is usually a temporary failure, such as a scan result that is unavailable (see [Content scanning](https://platform.claude.com/docs/en/manage-claude/plugins-api#content-scanning)). After any `5xx`, the served version might have changed. | Retry with backoff, up to a limit of your own. The request is safe to repeat. Before you stop, [get the plugin](https://platform.claude.com/docs/en/manage-claude/plugins-api#get-a-plugin) and read `served_version_id`. If a `503` persists, choose another version or contact support. |

### Delete a plugin

`DELETE /v1/organizations/plugins/{plugin_id}` permanently deletes a plugin and every version it holds, just as an administrator’s delete in claude.ai does. It works on any plugin in a `manual` marketplace, including a member’s plugin, even if that member has since left the organization. When the delete returns, the plugin, its versions, and their files are gone from every read, and members are no longer served it. An organization-owned plugin’s installation settings are removed with it; a member-owned plugin’s shares are withdrawn, and it disappears for its owner too. A plugin in a marketplace synchronized from Git returns `400`: remove it from the repository, or remove the marketplace in claude.ai. Requires the `write:plugins` scope.

Deletion cannot be undone, and you cannot delete a single version. To withhold an organization-owned plugin reversibly instead, do the following:

1. Set its organization-wide installation setting to `not_available`. A plugin that was inheriting its marketplace’s default gets a setting of its own. [Removing that organization-wide setting](https://platform.claude.com/docs/en/manage-claude/plugins-api#remove-an-installation-setting) later returns the plugin to the default.
2. Remove every group setting that `GET /v1/organizations/plugins/{plugin_id}/installation_settings` lists, or set it to `not_available`. A group’s setting overrides the organization-wide value for its members.

Send these writes one after another, not in parallel (see [Set an installation setting](https://platform.claude.com/docs/en/manage-claude/plugins-api#set-an-installation-setting)).

These steps do not stop a plugin that is already in a Claude Tag Bundle from loading there. See [Stop a plugin from loading](https://platform.claude.com/docs/en/manage-claude/claude-tag-bundle-plugins#stop-a-plugin-from-loading).

A member-owned plugin cannot be withheld through this API except by deleting it, and only if its marketplace is `manual`.

The inventory includes what members create in claude.ai, and a delete removes it for them permanently. So do not delete a plugin only because your pipeline did not create it: a member or an administrator might have added it. Before a script deletes a plugin as your pipeline’s own, check the plugin’s `created_by`. It must be an `api_actor` with the `api_key_id` of one of your pipeline’s keys. With any other value, including `null`, do not assume that your pipeline created the plugin. A delete also removes any versions that other people added to the plugin. Make the same check on each version’s `created_by` and read every page of [List a plugin’s versions](https://platform.claude.com/docs/en/manage-claude/plugins-api#list-a-plugins-versions). Do not delete the plugin automatically if any version fails the check, including one whose `created_by` is `null`.

<CodeGroup>
  ```bash cURL
  curl -X DELETE "https://api.anthropic.com/v1/organizations/plugins/plugin_01Hq3vX8kZcN2mB7pR4tY9wL" \
    -H "x-api-key: $ANTHROPIC_API_KEY" \
    -H "anthropic-version: 2026-10-21"
  ```

  ```bash CLI
  ant organization:plugins delete --plugin-id plugin_01Hq3vX8kZcN2mB7pR4tY9wL
  ```

  ```python Python
  client = anthropic.Anthropic()

  deleted_plugin = client.organization.plugins.delete("plugin_01Hq3vX8kZcN2mB7pR4tY9wL")

  print(f"plugin_id: {deleted_plugin.plugin_id}")
  ```

  ```typescript TypeScript
  const client = new Anthropic();

  const deletedPlugin = await client.organization.plugins.delete(
    "plugin_01Hq3vX8kZcN2mB7pR4tY9wL"
  );

  console.log(`plugin_id: ${deletedPlugin.plugin_id}`);
  ```

  ```csharp C#
  AnthropicClient client = new();

  var deletedPlugin = await client.Organization.Plugins.Delete(
      "plugin_01Hq3vX8kZcN2mB7pR4tY9wL"
  );

  Console.WriteLine($"plugin_id: {deletedPlugin.PluginID}");
  ```

  ```go Go
  client := anthropic.NewClient()

  deletedPlugin, err := client.Organization.Plugins.Delete(
  	context.Background(),
  	"plugin_01Hq3vX8kZcN2mB7pR4tY9wL",
  )
  if err != nil {
  	log.Fatal(err)
  }

  fmt.Printf("plugin_id: %s\n", deletedPlugin.PluginID)
  ```

  ```java Java
  AnthropicClient client = AnthropicOkHttpClient.fromEnv();

  var deletedPlugin = client.organization().plugins()
      .delete("plugin_01Hq3vX8kZcN2mB7pR4tY9wL");

  IO.println("plugin_id: " + deletedPlugin.pluginId());
  ```

  ```php PHP
  $client = new Client();

  $deletedPlugin = $client->organization->plugins->delete(
      pluginID: 'plugin_01Hq3vX8kZcN2mB7pR4tY9wL',
  );

  echo "plugin_id: {$deletedPlugin->pluginID}\n";
  ```

  ```ruby Ruby
  client = Anthropic::Client.new

  plugin_id = "plugin_01Hq3vX8kZcN2mB7pR4tY9wL"
  deleted_plugin = client.organization.plugins.delete(plugin_id)

  puts "plugin_id: #{deleted_plugin.plugin_id}"
  ```

  ```rust Rust
  let client = anthropic::Client::from_env()?;

  let deleted_plugin = client
      .organization()
      .plugins()
      .delete("plugin_01Hq3vX8kZcN2mB7pR4tY9wL")
      .await?;

  println!("plugin_id: {}", deleted_plugin.plugin_id);
  ```
</CodeGroup>

```json
{
  "type": "plugin_deleted",
  "plugin_id": "plugin_01Hq3vX8kZcN2mB7pR4tY9wL",
  "id": "plugin_01Hq3vX8kZcN2mB7pR4tY9wL"
}
```

## Plugin versions

A plugin version is an immutable snapshot of a plugin’s files from one upload (the [Create a version](https://platform.claude.com/docs/en/manage-claude/plugins-api#create-a-version) response shows a complete object). Its fields mirror the plugin’s served-version fields (`display_name`, `description`, `manifest_version`, `content_scan`, `components`, `reach`) for this version, plus `release_notes` (as supplied with the upload and shown in claude.ai’s version history) and `created_by` (who uploaded it).

A `{version}` that lacks the `pluginver_` prefix returns `400` (except the literal `latest` where noted). One that carries the prefix but does not identify a version of that plugin returns `404`.

### List a plugin’s versions

`GET /v1/organizations/plugins/{plugin_id}/versions` lists a plugin’s versions, ordered by `created_at` descending; the first item is the version `latest_version_id` identifies. `limit` is 1 to 1,000. Requires the `read:plugins` scope.

<CodeGroup>
  ```bash cURL
  curl "https://api.anthropic.com/v1/organizations/plugins/plugin_01Hq3vX8kZcN2mB7pR4tY9wL/versions?limit=50" \
    -H "x-api-key: $ANTHROPIC_API_KEY" \
    -H "anthropic-version: 2026-10-21"
  ```

  ```bash CLI
  ant organization:plugins:versions list \
    --plugin-id plugin_01Hq3vX8kZcN2mB7pR4tY9wL \
    --limit 50
  ```

  ```python Python
  client = anthropic.Anthropic()

  versions = client.organization.plugins.versions.list(
      "plugin_01Hq3vX8kZcN2mB7pR4tY9wL", limit=50
  )

  # Automatically fetches more pages as needed.
  for version in versions:
      print(f"{version.id}: {version.manifest_version}")
  ```

  ```typescript TypeScript
  const client = new Anthropic();

  const versions = await client.organization.plugins.versions.list(
    "plugin_01Hq3vX8kZcN2mB7pR4tY9wL",
    { limit: 50 }
  );

  for await (const version of versions) {
    console.log(`${version.id}: ${version.manifest_version}`);
  }
  ```

  ```csharp C#
  AnthropicClient client = new();

  var page = await client.Organization.Plugins.Versions.List(
      "plugin_01Hq3vX8kZcN2mB7pR4tY9wL",
      new() { Limit = 50 }
  );

  await foreach (var version in page.Paginate())
  {
      Console.WriteLine($"{version.ID}: {version.ManifestVersion}");
  }
  ```

  ```go Go
  client := anthropic.NewClient()

  versions := client.Organization.Plugins.Versions.ListAutoPaging(
  	context.Background(),
  	"plugin_01Hq3vX8kZcN2mB7pR4tY9wL",
  	anthropic.OrganizationPluginVersionListParams{
  		Limit: anthropic.Int(50),
  	},
  )

  for versions.Next() {
  	version := versions.Current()
  	fmt.Printf("%s: %s\n", version.ID, version.ManifestVersion)
  }
  if err := versions.Err(); err != nil {
  	log.Fatal(err)
  }
  ```

  ```java Java
  import com.anthropic.models.organization.plugins.versions.VersionListParams;

  void main() {
      AnthropicClient client = AnthropicOkHttpClient.fromEnv();

      var params = VersionListParams.builder()
          .limit(50)
          .build();
      var versions = client.organization().plugins().versions()
          .list("plugin_01Hq3vX8kZcN2mB7pR4tY9wL", params);

      for (var version : versions.autoPager()) {
          IO.println(version.id() + ": " + version.manifestVersion().orElse(null));
      }
  }
  ```

  ```php PHP
  $client = new Client();

  $versions = $client->organization->plugins->versions->list(
      pluginID: 'plugin_01Hq3vX8kZcN2mB7pR4tY9wL',
      limit: 50,
  );

  // Only this page; for the next, call list() again with page: $versions->nextPage.
  foreach ($versions->getItems() as $version) {
      echo "{$version->id}: {$version->manifestVersion}\n";
  }
  ```

  ```ruby Ruby
  client = Anthropic::Client.new

  plugin_id = "plugin_01Hq3vX8kZcN2mB7pR4tY9wL"
  page = client.organization.plugins.versions.list(plugin_id, limit: 50)

  page.auto_paging_each do |version|
    puts "#{version.id}: #{version.manifest_version}"
  end
  ```

  ```rust Rust
  use anthropic::types::organization::plugins::versions::VersionListParams;

  let client = anthropic::Client::from_env()?;

  let params = VersionListParams::new("plugin_01Hq3vX8kZcN2mB7pR4tY9wL").limit(50);
  let mut versions = client
      .organization()
      .plugins()
      .versions()
      .list(params)
      .auto_pager();

  // Automatically fetches more pages as needed.
  while let Some(version) = versions.try_next().await? {
      println!("{}: {:?}", version.id, version.manifest_version);
  }
  ```
</CodeGroup>

### Create a version

`POST /v1/organizations/plugins/{plugin_id}/versions` adds a version to an organization-owned plugin in a `manual` marketplace. Returns the version. Requires the `write:plugins` scope.

The body has the same `files[]` and `release_notes` fields as [Create a plugin](https://platform.claude.com/docs/en/manage-claude/plugins-api#create-a-plugin), with the same [upload requirements](https://platform.claude.com/docs/en/manage-claude/plugins-api#upload-requirements). The manifest’s `name` must also equal the plugin’s `name`.

Whether the new version is served depends on the pin:

* **The plugin is not pinned:** The new version is normally served as soon as it is stored. When content scanning is on, members can lose the plugin (see [Content scanning](https://platform.claude.com/docs/en/manage-claude/plugins-api#content-scanning)).
* **The plugin is pinned:** The version is stored but not served until someone chooses it (see [Change the served version](https://platform.claude.com/docs/en/manage-claude/plugins-api#change-the-served-version)).

Before you upload, record the plugin’s `latest_version_id`. You need it to find out whether a failed upload was stored (see [If an upload fails](https://platform.claude.com/docs/en/manage-claude/plugins-api/troubleshooting#retrying-uploads)).

Upload an archive as a new version:

<CodeGroup>
  ```bash cURL
  curl -X POST "https://api.anthropic.com/v1/organizations/plugins/plugin_01Hq3vX8kZcN2mB7pR4tY9wL/versions" \
    -H "x-api-key: $ANTHROPIC_API_KEY" \
    -H "anthropic-version: 2026-10-21" \
    -F "files[]=@dist/sales-toolkit.zip" \
    -F "release_notes=Adds the call-prep command."
  ```

  ```bash CLI
  ant organization:plugins:versions create \
    --plugin-id plugin_01Hq3vX8kZcN2mB7pR4tY9wL \
    --file dist/sales-toolkit.zip \
    --release-notes "Adds the call-prep command."
  ```

  ```python Python
  client = anthropic.Anthropic()

  with open("dist/sales-toolkit.zip", "rb") as archive:
      version = client.organization.plugins.versions.create(
          "plugin_01Hq3vX8kZcN2mB7pR4tY9wL",
          files=[archive],
          release_notes="Adds the call-prep command.",
      )

  print(f"id: {version.id}")
  print(f"manifest_version: {version.manifest_version}")
  ```

  ```typescript TypeScript
  import fs from "node:fs";

  const client = new Anthropic();

  const version = await client.organization.plugins.versions.create(
    "plugin_01Hq3vX8kZcN2mB7pR4tY9wL",
    {
      files: [fs.createReadStream("dist/sales-toolkit.zip")],
      release_notes: "Adds the call-prep command."
    }
  );

  console.log(`id: ${version.id}`);
  console.log(`manifest_version: ${version.manifest_version}`);
  ```

  ```csharp C#
  AnthropicClient client = new();

  var version = await client.Organization.Plugins.Versions.Create(
      "plugin_01Hq3vX8kZcN2mB7pR4tY9wL",
      new()
      {
          Files = [File.OpenRead("dist/sales-toolkit.zip")],
          ReleaseNotes = "Adds the call-prep command.",
      }
  );

  Console.WriteLine($"id: {version.ID}");
  Console.WriteLine($"manifest_version: {version.ManifestVersion}");
  ```

  ```go Go
  client := anthropic.NewClient()

  archive, err := os.Open("dist/sales-toolkit.zip")
  if err != nil {
  	log.Fatal(err)
  }
  defer archive.Close()

  version, err := client.Organization.Plugins.Versions.New(
  	context.Background(),
  	"plugin_01Hq3vX8kZcN2mB7pR4tY9wL",
  	anthropic.OrganizationPluginVersionNewParams{
  		Files:        []io.Reader{archive},
  		ReleaseNotes: anthropic.String("Adds the call-prep command."),
  	},
  )
  if err != nil {
  	log.Fatal(err)
  }

  fmt.Printf("id: %s\n", version.ID)
  fmt.Printf("manifest_version: %s\n", version.ManifestVersion)
  ```

  ```java Java
  import com.anthropic.core.MultipartField;
  import com.anthropic.models.organization.plugins.versions.VersionCreateParams;

  void main() throws Exception {
      AnthropicClient client = AnthropicOkHttpClient.fromEnv();

      // Build the `files[]` part by hand so the archive is sent with its file name,
      // which the upload requires.
      var archive = MultipartField.<InputStream>builder()
          .value(Files.newInputStream(Path.of("dist/sales-toolkit.zip")))
          .filename("sales-toolkit.zip")
          .contentType("application/octet-stream")
          .build();
      var params = VersionCreateParams.builder()
          .addFile(archive)
          .releaseNotes("Adds the call-prep command.")
          .build();
      var version = client.organization().plugins().versions()
          .create("plugin_01Hq3vX8kZcN2mB7pR4tY9wL", params);

      IO.println("id: " + version.id());
      IO.println("manifest_version: " + version.manifestVersion().orElse(null));
  }
  ```

  ```php PHP
  use Anthropic\Core\FileParam;

  $client = new Client();

  $archive = fopen('dist/sales-toolkit.zip', 'r')
      ?: throw new \RuntimeException('Could not open dist/sales-toolkit.zip');

  $version = $client->organization->plugins->versions->create(
      pluginID: 'plugin_01Hq3vX8kZcN2mB7pR4tY9wL',
      files: [
          FileParam::fromResource($archive),
      ],
      releaseNotes: 'Adds the call-prep command.',
  );

  echo "id: {$version->id}\n";
  echo "manifest_version: {$version->manifestVersion}\n";
  ```

  ```ruby Ruby
  client = Anthropic::Client.new

  plugin_id = "plugin_01Hq3vX8kZcN2mB7pR4tY9wL"
  version = client.organization.plugins.versions.create(
    plugin_id,
    files: [Pathname("dist/sales-toolkit.zip")],
    release_notes: "Adds the call-prep command."
  )

  puts "id: #{version.id}"
  puts "manifest_version: #{version.manifest_version}"
  ```

  ```rust Rust
  use anthropic::{Upload, types::organization::plugins::versions::VersionCreateParams};

  let client = anthropic::Client::from_env()?;

  let archive = Upload::from_path("dist/sales-toolkit.zip").await?;
  let params = VersionCreateParams::builder()
      .plugin_id("plugin_01Hq3vX8kZcN2mB7pR4tY9wL")
      .files([archive])
      .release_notes("Adds the call-prep command.")
      .build();
  let version = client
      .organization()
      .plugins()
      .versions()
      .create(params)
      .await?;

  println!("id: {}", version.id);
  println!("manifest_version: {:?}", version.manifest_version);
  ```
</CodeGroup>

```json
{
  "type": "plugin_version",
  "id": "pluginver_01Jd5sK2nQ8wE4rT6yU1iO3p",
  "plugin_id": "plugin_01Hq3vX8kZcN2mB7pR4tY9wL",
  "display_name": "Sales Toolkit",
  "description": "Account research and call prep for the sales team.",
  "manifest_version": "1.5.0",
  "release_notes": "Adds the call-prep command.",
  "created_by": { "type": "api_actor", "api_key_id": "apikey_01Nq9vN6rT2zH7uW4bX5mR8s" },
  "content_scan": { "status": "processing", "assessment": null, "reason": null },
  "components": [
    {
      "type": "skill",
      "name": "account-research",
      "description": "Researches a customer account before a call."
    },
    { "type": "mcp_server", "name": "crm", "description": null },
    {
      "type": "command",
      "name": "call-prep",
      "description": "Builds a one-page brief for an upcoming call."
    }
  ],
  "reach": "remote",
  "created_at": "2026-09-15T14:12:30Z"
}
```

To find out whether your version is served, read the plugin and compare its `served_version_id` with the `id` in this response. Rarely, an upload to a plugin that is not pinned is stored without being served. This can happen while a version saved in claude.ai waits for its scan. You can then [set `served_version_id`](https://platform.claude.com/docs/en/manage-claude/plugins-api#change-the-served-version) to it, which also pins the plugin.

Besides a `400` for an upload that breaks the [upload requirements](https://platform.claude.com/docs/en/manage-claude/plugins-api#upload-requirements) (`413` for a request body over 200 MB) and the shared responses (a `403` for a member-owned plugin; see [Error responses](https://platform.claude.com/docs/en/manage-claude/plugins-api#error-responses)), the request can fail with:

| Status | Cause | What to do |
| ----- | ----- | ----- |
| 400 | The plugin is in a marketplace synchronized from Git, or the uploaded name differs from the plugin’s. | Change the repository instead, or fix the manifest `name`. |
| 409 (no `error_code`) | Another upload to this plugin, or a served-version change, is still in progress. | Retry shortly. |
| 409 `skill_name_taken` | The plugin is in the library marketplace and the version adds a skill with an organization skill’s name. | Rename the skill, or remove the organization skill in claude.ai. |
| 503 `registration_pending` | The version was stored but its registration did not complete. | Follow [If an upload returns `registration_pending`](https://platform.claude.com/docs/en/manage-claude/plugins-api/troubleshooting#run-the-registration-again). |
| Any other `5xx` | The version might have been stored. | Follow [Find out whether an upload was stored](https://platform.claude.com/docs/en/manage-claude/plugins-api/troubleshooting#find-out-whether-an-upload-was-stored). |

### Get a version

`GET /v1/organizations/plugins/{plugin_id}/versions/{version}` returns one version. `{version}` is a version ID, or `latest` for the version `latest_version_id` identifies at the time of the request. Requires the `read:plugins` scope.

<CodeGroup>
  ```bash cURL
  curl "https://api.anthropic.com/v1/organizations/plugins/plugin_01Hq3vX8kZcN2mB7pR4tY9wL/versions/latest" \
    -H "x-api-key: $ANTHROPIC_API_KEY" \
    -H "anthropic-version: 2026-10-21"
  ```

  ```bash CLI
  ant organization:plugins:versions retrieve \
    --plugin-id plugin_01Hq3vX8kZcN2mB7pR4tY9wL \
    --version latest
  ```

  ```python Python
  client = anthropic.Anthropic()

  version = client.organization.plugins.versions.retrieve(
      "latest",
      plugin_id="plugin_01Hq3vX8kZcN2mB7pR4tY9wL",
  )

  print(f"id: {version.id}")
  print(f"manifest_version: {version.manifest_version}")
  ```

  ```typescript TypeScript
  const client = new Anthropic();

  const version = await client.organization.plugins.versions.retrieve("latest", {
    plugin_id: "plugin_01Hq3vX8kZcN2mB7pR4tY9wL"
  });

  console.log(`id: ${version.id}`);
  console.log(`manifest_version: ${version.manifest_version}`);
  ```

  ```csharp C#
  AnthropicClient client = new();

  var version = await client.Organization.Plugins.Versions.Retrieve(
      "latest",
      new() { PluginID = "plugin_01Hq3vX8kZcN2mB7pR4tY9wL" }
  );

  Console.WriteLine($"id: {version.ID}");
  Console.WriteLine($"manifest_version: {version.ManifestVersion}");
  ```

  ```go Go
  client := anthropic.NewClient()

  version, err := client.Organization.Plugins.Versions.Get(
  	context.Background(),
  	"latest",
  	anthropic.OrganizationPluginVersionGetParams{
  		PluginID: "plugin_01Hq3vX8kZcN2mB7pR4tY9wL",
  	},
  )
  if err != nil {
  	log.Fatal(err)
  }

  fmt.Printf("id: %s\n", version.ID)
  fmt.Printf("manifest_version: %s\n", version.ManifestVersion)
  ```

  ```java Java
  import com.anthropic.models.organization.plugins.versions.VersionRetrieveParams;

  void main() {
      AnthropicClient client = AnthropicOkHttpClient.fromEnv();

      var params = VersionRetrieveParams.builder()
          .pluginId("plugin_01Hq3vX8kZcN2mB7pR4tY9wL")
          .build();
      var version = client.organization().plugins().versions()
          .retrieve("latest", params);

      IO.println("id: " + version.id());
      IO.println("manifest_version: " + version.manifestVersion().orElse(null));
  }
  ```

  ```php PHP
  $client = new Client();

  $version = $client->organization->plugins->versions->retrieve(
      version: 'latest',
      pluginID: 'plugin_01Hq3vX8kZcN2mB7pR4tY9wL',
  );

  echo "id: {$version->id}\n";
  echo "manifest_version: {$version->manifestVersion}\n";
  ```

  ```ruby Ruby
  client = Anthropic::Client.new

  plugin_id = "plugin_01Hq3vX8kZcN2mB7pR4tY9wL"
  version = client.organization.plugins.versions.retrieve("latest", plugin_id: plugin_id)

  puts "id: #{version.id}"
  puts "manifest_version: #{version.manifest_version}"
  ```

  ```rust Rust
  use anthropic::types::organization::plugins::versions::VersionRetrieveParams;

  let client = anthropic::Client::from_env()?;

  let params = VersionRetrieveParams::builder()
      .plugin_id("plugin_01Hq3vX8kZcN2mB7pR4tY9wL")
      .version("latest")
      .build();
  let version = client
      .organization()
      .plugins()
      .versions()
      .retrieve(params)
      .await?;

  println!("id: {}", version.id);
  println!("manifest_version: {:?}", version.manifest_version);
  ```
</CodeGroup>

### Download a version’s files

`GET /v1/organizations/plugins/{plugin_id}/versions/{version}/content` downloads a version’s files as the stored `.zip` archive (`Content-Type: application/zip`). Requires the `read:plugins` scope.

`{version}` must be a version ID, not `latest`. Read the plugin’s `served_version_id` or `latest_version_id` first. You can also resolve `latest` with `GET /v1/organizations/plugins/{plugin_id}/versions/latest`.

<CodeGroup>
  ```bash cURL
  curl "https://api.anthropic.com/v1/organizations/plugins/plugin_01Hq3vX8kZcN2mB7pR4tY9wL/versions/pluginver_01Km7tL4pR9xF5sU2zV3jP6q/content" \
    -H "x-api-key: $ANTHROPIC_API_KEY" \
    -H "anthropic-version: 2026-10-21" \
    -o plugin_01Hq3vX8kZcN2mB7pR4tY9wL_pluginver_01Km7tL4pR9xF5sU2zV3jP6q.zip
  ```

  ```bash CLI
  ant organization:plugins:versions download \
    --plugin-id plugin_01Hq3vX8kZcN2mB7pR4tY9wL \
    --version pluginver_01Km7tL4pR9xF5sU2zV3jP6q \
    --output plugin_01Hq3vX8kZcN2mB7pR4tY9wL_pluginver_01Km7tL4pR9xF5sU2zV3jP6q.zip
  ```

  ```python Python
  client = anthropic.Anthropic()

  plugin_id = "plugin_01Hq3vX8kZcN2mB7pR4tY9wL"
  version_id = "pluginver_01Km7tL4pR9xF5sU2zV3jP6q"

  with client.organization.plugins.versions.with_streaming_response.download(
      version_id,
      plugin_id=plugin_id,
  ) as response:
      response.stream_to_file(f"{plugin_id}_{version_id}.zip")
  ```

  ```typescript TypeScript
  import { writeFile } from "node:fs/promises";

  const client = new Anthropic();

  const pluginId = "plugin_01Hq3vX8kZcN2mB7pR4tY9wL";
  const versionId = "pluginver_01Km7tL4pR9xF5sU2zV3jP6q";

  const response = await client.organization.plugins.versions.download(versionId, {
    plugin_id: pluginId
  });
  if (!response.body) {
    throw new Error("The download returned no body");
  }

  await writeFile(`${pluginId}_${versionId}.zip`, response.body);
  ```

  ```csharp C#
  AnthropicClient client = new();

  using var response = await client.Organization.Plugins.Versions.Download(
      "pluginver_01Km7tL4pR9xF5sU2zV3jP6q",
      new() { PluginID = "plugin_01Hq3vX8kZcN2mB7pR4tY9wL" }
  );

  using var content = await response.ReadAsStream();
  using var file = File.Create(
      "plugin_01Hq3vX8kZcN2mB7pR4tY9wL_pluginver_01Km7tL4pR9xF5sU2zV3jP6q.zip"
  );
  await content.CopyToAsync(file);
  ```

  ```go Go
  client := anthropic.NewClient()

  response, err := client.Organization.Plugins.Versions.Download(
  	context.Background(),
  	"pluginver_01Km7tL4pR9xF5sU2zV3jP6q",
  	anthropic.OrganizationPluginVersionDownloadParams{
  		PluginID: "plugin_01Hq3vX8kZcN2mB7pR4tY9wL",
  	},
  )
  if err != nil {
  	log.Fatal(err)
  }
  defer response.Body.Close()

  out, err := os.Create("plugin_01Hq3vX8kZcN2mB7pR4tY9wL_pluginver_01Km7tL4pR9xF5sU2zV3jP6q.zip")
  if err != nil {
  	log.Fatal(err)
  }
  defer out.Close()

  if _, err := io.Copy(out, response.Body); err != nil {
  	log.Fatal(err)
  }
  ```

  ```java Java
  import com.anthropic.core.http.HttpResponse;
  import com.anthropic.models.organization.plugins.versions.VersionDownloadParams;

  void main() throws Exception {
      AnthropicClient client = AnthropicOkHttpClient.fromEnv();

      var params = VersionDownloadParams.builder()
          .pluginId("plugin_01Hq3vX8kZcN2mB7pR4tY9wL")
          .build();
      try (HttpResponse response = client.organization().plugins().versions()
              .download("pluginver_01Km7tL4pR9xF5sU2zV3jP6q", params)) {
          Files.copy(
              response.body(),
              Path.of("plugin_01Hq3vX8kZcN2mB7pR4tY9wL_pluginver_01Km7tL4pR9xF5sU2zV3jP6q.zip"),
              StandardCopyOption.REPLACE_EXISTING);
      }
  }
  ```

  ```php PHP
  $client = new Client();

  // download() would return the whole archive as one string, so take the raw
  // response and copy its body to disk in chunks.
  $response = $client->organization->plugins->versions->raw->download(
      version: 'pluginver_01Km7tL4pR9xF5sU2zV3jP6q',
      params: ['pluginID' => 'plugin_01Hq3vX8kZcN2mB7pR4tY9wL'],
  );

  $archive = $response->getBody();
  $file = fopen('plugin_01Hq3vX8kZcN2mB7pR4tY9wL_pluginver_01Km7tL4pR9xF5sU2zV3jP6q.zip', 'wb')
      ?: throw new \RuntimeException('Could not open the output file');
  while (!$archive->eof()) {
      fwrite($file, $archive->read(1024 * 1024));
  }
  fclose($file);
  ```

  ```ruby Ruby
  client = Anthropic::Client.new

  plugin_id = "plugin_01Hq3vX8kZcN2mB7pR4tY9wL"
  version_id = "pluginver_01Km7tL4pR9xF5sU2zV3jP6q"
  archive = client.organization.plugins.versions.download(version_id, plugin_id: plugin_id)

  # The SDK returns the archive already read into memory, as a StringIO.
  File.binwrite("#{plugin_id}_#{version_id}.zip", archive.string)
  ```

  ```rust Rust
  use anthropic::types::organization::plugins::versions::VersionDownloadParams;

  let client = anthropic::Client::from_env()?;

  let plugin_id = "plugin_01Hq3vX8kZcN2mB7pR4tY9wL";
  let version_id = "pluginver_01Km7tL4pR9xF5sU2zV3jP6q";
  let params = VersionDownloadParams::builder()
      .plugin_id(plugin_id)
      .version(version_id)
      .build();
  let archive = client
      .organization()
      .plugins()
      .versions()
      .download(params)
      .await?;

  let path = format!("{plugin_id}_{version_id}.zip");
  archive.save_to(path).await?;
  ```
</CodeGroup>

The archive is returned whatever its content-scan result, so you can inspect versions withheld from members. It is served exactly as stored. For an organization-owned plugin in a `manual` marketplace, you can upload it unchanged as a new version, provided it meets the current upload requirements.

Follow these practices when you download archives:

* **Name each file by plugin and version ID.** The `Content-Disposition` file name is derived from the plugin’s name and is not unique.
* **Check that the archive opens.** An incomplete download can still have the status `200`, and the response does not state the archive’s size.
* **Download each version only once.** A version’s files never change, and each download counts toward the [limit on read requests](https://platform.claude.com/docs/en/manage-claude/plugins-api#rate-limiting). To find versions that you do not have, [list the plugin’s versions](https://platform.claude.com/docs/en/manage-claude/plugins-api#list-a-plugins-versions) whenever its `served_version_id` or `latest_version_id` is new to you.

The Compliance API [Activity Feed](https://platform.claude.com/docs/en/manage-claude/compliance-activity-feed) can record a download of a **member-owned** plugin’s archive through this API as a `claude_plugin_archive_accessed` event. That event identifies the key (as `api_actor`), the plugin and its marketplace, the version, and the owning member by ID; it carries no names. Each repeated download can add another event. This API returns the files even if the feed records nothing, so do not treat the feed as a complete list of downloads. The feed does not record a download of an organization-owned plugin’s archive.

## Plugin installation settings

These endpoints apply to organization-owned plugins. They return `404` for a member-owned plugin, which has shares instead (see [Plugin shares](https://platform.claude.com/docs/en/manage-claude/plugins-api#plugin-shares)). `{target}` is the literal `organization` for the plugin’s organization-wide setting, or a group’s `rbac_group_` ID for that group’s setting; any other value returns `400`. Group IDs come from `GET /v1/organizations/rbac_groups` (scope `read:rbac_groups`; see [Groups in User management](https://platform.claude.com/docs/en/manage-claude/user-management#groups)). A setting has no `id` of its own: it is addressed by `(plugin_id, target)`, and no actor is recorded on it (the actor is on its `plugin_installation_preference_updated` activity event).

### List a plugin’s installation settings

`GET /v1/organizations/plugins/{plugin_id}/installation_settings` lists the settings an organization-owned plugin holds, ordered by `created_at` descending: its own organization-wide setting (absent while it inherits its marketplace’s default) and each group’s setting. Filter by `target_type` (`organization` or `rbac_group`). Requires the `read:plugins` scope.

<CodeGroup>
  ```bash cURL
  curl "https://api.anthropic.com/v1/organizations/plugins/plugin_01Hq3vX8kZcN2mB7pR4tY9wL/installation_settings" \
    -H "x-api-key: $ANTHROPIC_API_KEY" \
    -H "anthropic-version: 2026-10-21"
  ```

  ```bash CLI
  ant organization:plugins:installation-settings list \
    --plugin-id plugin_01Hq3vX8kZcN2mB7pR4tY9wL
  ```

  ```python Python
  client = anthropic.Anthropic()

  settings = client.organization.plugins.installation_settings.list(
      "plugin_01Hq3vX8kZcN2mB7pR4tY9wL"
  )

  # Automatically fetches more pages as needed.
  for setting in settings:
      print(f"{setting.plugin_id}: {setting.installation_preference}")
  ```

  ```typescript TypeScript
  const client = new Anthropic();

  const settings = await client.organization.plugins.installationSettings.list(
    "plugin_01Hq3vX8kZcN2mB7pR4tY9wL"
  );

  for await (const setting of settings) {
    console.log(`${setting.plugin_id}: ${setting.installation_preference}`);
  }
  ```

  ```csharp C#
  AnthropicClient client = new();

  var page = await client.Organization.Plugins.InstallationSettings.List(
      "plugin_01Hq3vX8kZcN2mB7pR4tY9wL"
  );

  await foreach (var setting in page.Paginate())
  {
      Console.WriteLine($"{setting.PluginID}: {setting.InstallationPreference.Raw()}");
  }
  ```

  ```go Go
  client := anthropic.NewClient()

  settings := client.Organization.Plugins.InstallationSettings.ListAutoPaging(
  	context.Background(),
  	"plugin_01Hq3vX8kZcN2mB7pR4tY9wL",
  	anthropic.OrganizationPluginInstallationSettingListParams{},
  )

  for settings.Next() {
  	setting := settings.Current()
  	fmt.Printf("%s: %s\n", setting.PluginID, setting.InstallationPreference)
  }
  if err := settings.Err(); err != nil {
  	log.Fatal(err)
  }
  ```

  ```java Java
  AnthropicClient client = AnthropicOkHttpClient.fromEnv();

  var settings = client.organization().plugins().installationSettings()
      .list("plugin_01Hq3vX8kZcN2mB7pR4tY9wL");

  for (var setting : settings.autoPager()) {
      IO.println(setting.pluginId() + ": " + setting.installationPreference().asString());
  }
  ```

  ```php PHP
  $client = new Client();

  $settings = $client->organization->plugins->installationSettings->list(
      pluginID: 'plugin_01Hq3vX8kZcN2mB7pR4tY9wL',
  );

  // Only this page; for the next, call list() again with page: $settings->nextPage.
  foreach ($settings->getItems() as $setting) {
      echo "{$setting->pluginID}: {$setting->installationPreference}\n";
  }
  ```

  ```ruby Ruby
  client = Anthropic::Client.new

  plugin_id = "plugin_01Hq3vX8kZcN2mB7pR4tY9wL"
  page = client.organization.plugins.installation_settings.list(plugin_id)

  page.auto_paging_each do |setting|
    puts "#{setting.plugin_id}: #{setting.installation_preference}"
  end
  ```

  ```rust Rust
  let client = anthropic::Client::from_env()?;

  let mut settings = client
      .organization()
      .plugins()
      .installation_settings()
      .list("plugin_01Hq3vX8kZcN2mB7pR4tY9wL")
      .auto_pager();

  // Automatically fetches more pages as needed.
  while let Some(setting) = settings.try_next().await? {
      println!("{}: {}", setting.plugin_id, setting.installation_preference);
  }
  ```
</CodeGroup>

### Set an installation setting

`POST /v1/organizations/plugins/{plugin_id}/installation_settings/{target}` sets one target’s installation setting for an organization-owned plugin, creating it or changing the value it already holds. The body’s only field is `installation_preference` (java, php: `installationPreference`; csharp, go: `InstallationPreference`) (`required`, `auto_install`, `available`, or `not_available`), and it is required. Setting the value the target already holds changes nothing. Setting the `organization` target stops the plugin from inheriting its marketplace’s default, even when the value is the same as the default. `organization_installation_preference_inherited` (java, php: `organizationInstallationPreferenceInherited`; csharp, go: `OrganizationInstallationPreferenceInherited`) becomes `false`, and the plugin no longer follows later changes to the marketplace default. To return the plugin to its marketplace’s default, [remove the organization-wide setting](https://platform.claude.com/docs/en/manage-claude/plugins-api#remove-an-installation-setting); group settings are unaffected. A group target must be a group your organization can see in `GET /v1/organizations/rbac_groups`, or the request returns `404`. The change does not alter the plugin’s `updated_at`; it is recorded on the Activity Feed. Returns the setting. Requires the `write:plugins` scope.

Send a plugin’s installation-setting writes one at a time. If several writes for the same plugin arrive at the same time, the server handles them one after another and can answer some of them with `503` instead of applying them. That `503` carries `x-should-retry: true`, and the write is safe to repeat: wait a second or two, then send it again.

<CodeGroup>
  ```bash cURL
  curl -X POST "https://api.anthropic.com/v1/organizations/plugins/plugin_01Hq3vX8kZcN2mB7pR4tY9wL/installation_settings/rbac_group_01F3xQqQzXyWvUtSrQpOnMlK" \
    -H "content-type: application/json" \
    -H "x-api-key: $ANTHROPIC_API_KEY" \
    -H "anthropic-version: 2026-10-21" \
    -d '{"installation_preference": "available"}'
  ```

  ```bash CLI
  ant organization:plugins:installation-settings update \
    --plugin-id plugin_01Hq3vX8kZcN2mB7pR4tY9wL \
    --target rbac_group_01F3xQqQzXyWvUtSrQpOnMlK \
    --installation-preference available
  ```

  ```python Python
  client = anthropic.Anthropic()

  setting = client.organization.plugins.installation_settings.update(
      "rbac_group_01F3xQqQzXyWvUtSrQpOnMlK",
      plugin_id="plugin_01Hq3vX8kZcN2mB7pR4tY9wL",
      installation_preference="available",
  )

  print(f"plugin_id: {setting.plugin_id}")
  print(f"installation_preference: {setting.installation_preference}")
  ```

  ```typescript TypeScript
  const client = new Anthropic();

  const setting = await client.organization.plugins.installationSettings.update(
    "rbac_group_01F3xQqQzXyWvUtSrQpOnMlK",
    {
      plugin_id: "plugin_01Hq3vX8kZcN2mB7pR4tY9wL",
      installation_preference: "available"
    }
  );

  console.log(`plugin_id: ${setting.plugin_id}`);
  console.log(`installation_preference: ${setting.installation_preference}`);
  ```

  ```csharp C#
  using Anthropic.Models.Organization.Plugins;

  AnthropicClient client = new();

  var setting = await client.Organization.Plugins.InstallationSettings.Update(
      "rbac_group_01F3xQqQzXyWvUtSrQpOnMlK",
      new()
      {
          PluginID = "plugin_01Hq3vX8kZcN2mB7pR4tY9wL",
          InstallationPreference = PluginInstallationPreference.Available,
      }
  );

  Console.WriteLine($"plugin_id: {setting.PluginID}");
  Console.WriteLine($"installation_preference: {setting.InstallationPreference.Raw()}");
  ```

  ```go Go
  client := anthropic.NewClient()

  setting, err := client.Organization.Plugins.InstallationSettings.Update(
  	context.Background(),
  	"rbac_group_01F3xQqQzXyWvUtSrQpOnMlK",
  	anthropic.OrganizationPluginInstallationSettingUpdateParams{
  		PluginID:               "plugin_01Hq3vX8kZcN2mB7pR4tY9wL",
  		InstallationPreference: anthropic.PluginInstallationPreferenceAvailable,
  	},
  )
  if err != nil {
  	log.Fatal(err)
  }

  fmt.Printf("plugin_id: %s\n", setting.PluginID)
  fmt.Printf("installation_preference: %s\n", setting.InstallationPreference)
  ```

  ```java Java
  import com.anthropic.models.organization.plugins.PluginInstallationPreference;
  import com.anthropic.models.organization.plugins.installationsettings.InstallationSettingUpdateParams;

  void main() {
      AnthropicClient client = AnthropicOkHttpClient.fromEnv();

      var params = InstallationSettingUpdateParams.builder()
          .pluginId("plugin_01Hq3vX8kZcN2mB7pR4tY9wL")
          .installationPreference(PluginInstallationPreference.AVAILABLE)
          .build();
      var setting = client.organization().plugins().installationSettings()
          .update("rbac_group_01F3xQqQzXyWvUtSrQpOnMlK", params);

      IO.println("plugin_id: " + setting.pluginId());
      IO.println("installation_preference: " + setting.installationPreference().asString());
  }
  ```

  ```php PHP
  use Anthropic\Organization\Plugins\PluginInstallationPreference;
  // ...

  $client = new Client();

  $setting = $client->organization->plugins->installationSettings->update(
      target: 'rbac_group_01F3xQqQzXyWvUtSrQpOnMlK',
      pluginID: 'plugin_01Hq3vX8kZcN2mB7pR4tY9wL',
      installationPreference: PluginInstallationPreference::AVAILABLE,
  );

  echo "plugin_id: {$setting->pluginID}\n";
  echo "installation_preference: {$setting->installationPreference}\n";
  ```

  ```ruby Ruby
  client = Anthropic::Client.new

  plugin_id = "plugin_01Hq3vX8kZcN2mB7pR4tY9wL"
  group_id = "rbac_group_01F3xQqQzXyWvUtSrQpOnMlK"
  setting = client.organization.plugins.installation_settings.update(
    group_id,
    plugin_id: plugin_id,
    installation_preference: :available
  )

  puts "plugin_id: #{setting.plugin_id}"
  puts "installation_preference: #{setting.installation_preference}"
  ```

  ```rust Rust
  use anthropic::types::organization::plugins::{
      PluginInstallationPreference, installation_settings::InstallationSettingUpdateParams,
  };

  let client = anthropic::Client::from_env()?;

  let params = InstallationSettingUpdateParams::builder()
      .plugin_id("plugin_01Hq3vX8kZcN2mB7pR4tY9wL")
      .target("rbac_group_01F3xQqQzXyWvUtSrQpOnMlK")
      .installation_preference(PluginInstallationPreference::Available)
      .build();
  let setting = client
      .organization()
      .plugins()
      .installation_settings()
      .update(params)
      .await?;

  println!("plugin_id: {}", setting.plugin_id);
  println!(
      "installation_preference: {}",
      setting.installation_preference
  );
  ```
</CodeGroup>

```json
{
  "type": "plugin_installation_setting",
  "plugin_id": "plugin_01Hq3vX8kZcN2mB7pR4tY9wL",
  "target": { "type": "rbac_group", "rbac_group_id": "rbac_group_01F3xQqQzXyWvUtSrQpOnMlK" },
  "installation_preference": "available",
  "created_at": "2026-09-02T10:00:00Z",
  "updated_at": "2026-09-02T10:00:00Z"
}
```

### Remove an installation setting

`DELETE /v1/organizations/plugins/{plugin_id}/installation_settings/{target}` removes one target’s installation setting for an organization-owned plugin. With `{target}` of `organization` it removes the plugin’s own organization-wide setting. The plugin then inherits its marketplace’s default again (`organization_installation_preference_inherited` becomes `true`) and follows later changes to that default; group settings are unaffected. With a group’s `rbac_group_` ID it removes that group’s setting: the group’s members fall back to the organization-wide value, or to another of their groups’ settings. A target that holds no setting of its own returns `404`; that includes the `organization` target of a plugin that already inherits its marketplace’s default. The change does not alter the plugin’s `updated_at`; it is recorded on the Activity Feed. The response carries the composite key in place of an `id`; for the `organization` target its `target` is `{"type": "organization"}`. Requires the `write:plugins` scope.

<CodeGroup>
  ```bash cURL
  curl -X DELETE "https://api.anthropic.com/v1/organizations/plugins/plugin_01Hq3vX8kZcN2mB7pR4tY9wL/installation_settings/rbac_group_01F3xQqQzXyWvUtSrQpOnMlK" \
    -H "x-api-key: $ANTHROPIC_API_KEY" \
    -H "anthropic-version: 2026-10-21"
  ```

  ```bash CLI
  ant organization:plugins:installation-settings remove \
    --plugin-id plugin_01Hq3vX8kZcN2mB7pR4tY9wL \
    --target rbac_group_01F3xQqQzXyWvUtSrQpOnMlK
  ```

  ```python Python
  client = anthropic.Anthropic()

  removed_setting = client.organization.plugins.installation_settings.remove(
      "rbac_group_01F3xQqQzXyWvUtSrQpOnMlK",
      plugin_id="plugin_01Hq3vX8kZcN2mB7pR4tY9wL",
  )

  print(f"plugin_id: {removed_setting.plugin_id}")
  ```

  ```typescript TypeScript
  const client = new Anthropic();

  const removedSetting = await client.organization.plugins.installationSettings.remove(
    "rbac_group_01F3xQqQzXyWvUtSrQpOnMlK",
    { plugin_id: "plugin_01Hq3vX8kZcN2mB7pR4tY9wL" }
  );

  console.log(`plugin_id: ${removedSetting.plugin_id}`);
  ```

  ```csharp C#
  AnthropicClient client = new();

  var removedSetting = await client.Organization.Plugins.InstallationSettings.Remove(
      "rbac_group_01F3xQqQzXyWvUtSrQpOnMlK",
      new() { PluginID = "plugin_01Hq3vX8kZcN2mB7pR4tY9wL" }
  );

  Console.WriteLine($"plugin_id: {removedSetting.PluginID}");
  ```

  ```go Go
  client := anthropic.NewClient()

  removedSetting, err := client.Organization.Plugins.InstallationSettings.Remove(
  	context.Background(),
  	"rbac_group_01F3xQqQzXyWvUtSrQpOnMlK",
  	anthropic.OrganizationPluginInstallationSettingRemoveParams{
  		PluginID: "plugin_01Hq3vX8kZcN2mB7pR4tY9wL",
  	},
  )
  if err != nil {
  	log.Fatal(err)
  }

  fmt.Printf("plugin_id: %s\n", removedSetting.PluginID)
  ```

  ```java Java
  import com.anthropic.models.organization.plugins.installationsettings.InstallationSettingRemoveParams;

  void main() {
      AnthropicClient client = AnthropicOkHttpClient.fromEnv();

      var params = InstallationSettingRemoveParams.builder()
          .pluginId("plugin_01Hq3vX8kZcN2mB7pR4tY9wL")
          .build();
      var removedSetting = client.organization().plugins().installationSettings()
          .remove("rbac_group_01F3xQqQzXyWvUtSrQpOnMlK", params);

      IO.println("plugin_id: " + removedSetting.pluginId());
  }
  ```

  ```php PHP
  $client = new Client();

  $removedSetting = $client->organization->plugins->installationSettings->remove(
      target: 'rbac_group_01F3xQqQzXyWvUtSrQpOnMlK',
      pluginID: 'plugin_01Hq3vX8kZcN2mB7pR4tY9wL',
  );

  echo "plugin_id: {$removedSetting->pluginID}\n";
  ```

  ```ruby Ruby
  client = Anthropic::Client.new

  plugin_id = "plugin_01Hq3vX8kZcN2mB7pR4tY9wL"
  group_id = "rbac_group_01F3xQqQzXyWvUtSrQpOnMlK"
  removed_setting = client.organization.plugins.installation_settings.remove(
    group_id,
    plugin_id: plugin_id
  )

  puts "plugin_id: #{removed_setting.plugin_id}"
  ```

  ```rust Rust
  use anthropic::types::organization::plugins::installation_settings::InstallationSettingRemoveParams;

  let client = anthropic::Client::from_env()?;

  let params = InstallationSettingRemoveParams::builder()
      .plugin_id("plugin_01Hq3vX8kZcN2mB7pR4tY9wL")
      .target("rbac_group_01F3xQqQzXyWvUtSrQpOnMlK")
      .build();
  let removed_setting = client
      .organization()
      .plugins()
      .installation_settings()
      .remove(params)
      .await?;

  println!("plugin_id: {}", removed_setting.plugin_id);
  ```
</CodeGroup>

```json
{
  "type": "plugin_installation_setting_deleted",
  "plugin_id": "plugin_01Hq3vX8kZcN2mB7pR4tY9wL",
  "target": { "type": "rbac_group", "rbac_group_id": "rbac_group_01F3xQqQzXyWvUtSrQpOnMlK" }
}
```

## Plugin shares

Shares exist only on member-owned plugins and are read-only in this API (see [Shares](https://platform.claude.com/docs/en/manage-claude/plugins-api#shares)).

### List a plugin’s shares

`GET /v1/organizations/plugins/{plugin_id}/shares` lists who the owner of a member-owned plugin has shared it with, ordered by `granted_at` descending: every member (`organization`), a group (`rbac_group`), or a named member (`organization_member`). Filter by `target_type`. A plugin its owner has not shared returns an empty list; an organization-owned plugin returns `404`. Shares are read-only on this API, and a listed share gives access only while that kind of sharing is turned on for your organization in claude.ai (see [Shares](https://platform.claude.com/docs/en/manage-claude/plugins-api#shares)). `granted_at` is when the share was given; if the owner later changes the share in claude.ai, it is the time of that change. Requires the `read:plugins` scope.

An empty page is the whole list only if its `next_page` is `null` (see [Pagination](https://platform.claude.com/docs/en/manage-claude/plugins-api#pagination)).

<CodeGroup>
  ```bash cURL
  curl "https://api.anthropic.com/v1/organizations/plugins/plugin_01Mr2wP7sU3aJ8vX5cY6nS9t/shares" \
    -H "x-api-key: $ANTHROPIC_API_KEY" \
    -H "anthropic-version: 2026-10-21"
  ```

  ```bash CLI
  ant organization:plugins:shares list --plugin-id plugin_01Mr2wP7sU3aJ8vX5cY6nS9t
  ```

  ```python Python
  client = anthropic.Anthropic()

  shares = client.organization.plugins.shares.list("plugin_01Mr2wP7sU3aJ8vX5cY6nS9t")

  # Automatically fetches more pages as needed.
  for share in shares:
      print(f"plugin_id: {share.plugin_id}")
  ```

  ```typescript TypeScript
  const client = new Anthropic();

  const shares = await client.organization.plugins.shares.list(
    "plugin_01Mr2wP7sU3aJ8vX5cY6nS9t"
  );

  for await (const share of shares) {
    console.log(`plugin_id: ${share.plugin_id}`);
  }
  ```

  ```csharp C#
  AnthropicClient client = new();

  var page = await client.Organization.Plugins.Shares.List("plugin_01Mr2wP7sU3aJ8vX5cY6nS9t");

  await foreach (var share in page.Paginate())
  {
      Console.WriteLine($"plugin_id: {share.PluginID}");
  }
  ```

  ```go Go
  client := anthropic.NewClient()

  shares := client.Organization.Plugins.Shares.ListAutoPaging(
  	context.Background(),
  	"plugin_01Mr2wP7sU3aJ8vX5cY6nS9t",
  	anthropic.OrganizationPluginShareListParams{},
  )

  for shares.Next() {
  	share := shares.Current()
  	fmt.Printf("plugin_id: %s\n", share.PluginID)
  }
  if err := shares.Err(); err != nil {
  	log.Fatal(err)
  }
  ```

  ```java Java
  AnthropicClient client = AnthropicOkHttpClient.fromEnv();

  var shares = client.organization().plugins().shares()
      .list("plugin_01Mr2wP7sU3aJ8vX5cY6nS9t");

  for (var share : shares.autoPager()) {
      IO.println("plugin_id: " + share.pluginId());
  }
  ```

  ```php PHP
  $client = new Client();

  $shares = $client->organization->plugins->shares->list(
      pluginID: 'plugin_01Mr2wP7sU3aJ8vX5cY6nS9t',
  );

  // Only this page; for the next, call list() again with page: $shares->nextPage.
  foreach ($shares->getItems() as $share) {
      echo "plugin_id: {$share->pluginID}\n";
  }
  ```

  ```ruby Ruby
  client = Anthropic::Client.new

  plugin_id = "plugin_01Mr2wP7sU3aJ8vX5cY6nS9t"
  page = client.organization.plugins.shares.list(plugin_id)

  page.auto_paging_each do |share|
    puts "plugin_id: #{share.plugin_id}"
  end
  ```

  ```rust Rust
  let client = anthropic::Client::from_env()?;

  let mut shares = client
      .organization()
      .plugins()
      .shares()
      .list("plugin_01Mr2wP7sU3aJ8vX5cY6nS9t")
      .auto_pager();

  // Automatically fetches more pages as needed.
  while let Some(share) = shares.try_next().await? {
      println!("plugin_id: {}", share.plugin_id);
  }
  ```
</CodeGroup>

```json
{
  "data": [
    {
      "type": "plugin_share",
      "plugin_id": "plugin_01Mr2wP7sU3aJ8vX5cY6nS9t",
      "target": { "type": "organization_member", "user_id": "user_01WCz9BvGLdMYRUMmcAxMWvW" },
      "granted_at": "2026-08-20T15:12:00Z"
    }
  ],
  "next_page": null
}
```

## Plugin marketplaces

This API reads [marketplaces](https://platform.claude.com/docs/en/manage-claude/plugins-api#marketplaces) and sets an organization marketplace’s default installation setting; marketplaces themselves are created, connected to a repository, and deleted in claude.ai.

```json
{
  "type": "plugin_marketplace",
  "id": "marketplace_01VbNcMxZaSdFgHjKlQwErTy",
  "name": "engineering-tools",
  "owner": { "type": "organization" },
  "source": "github",
  "sync_status": "success",
  "last_sync_ended_at": "2026-09-10T22:15:03Z",
  "last_sync_read_sha": "9fceb02d0ae598e95dc970b74767f19372d61af8",
  "default_installation_preference": "available",
  "created_at": "2026-06-12T08:45:00Z"
}
```

| Field | Description |
| ----- | ----- |
| `name` | The marketplace’s name. Fixed for its lifetime. |
| `owner` | Same shape as on the plugin. |
| `source` | `manual`, `github`, `gitlab`, or `public_git`. See [Marketplaces](https://platform.claude.com/docs/en/manage-claude/plugins-api#marketplaces). |
| `sync_status` | Outcome of the most recent synchronization: `success`, `in_progress`, `failed_content`, `failed_transient`, `failed_auth`, or `failed_limits`. `null` until a synchronization is first attempted, which never occurs for a marketplace whose source is `manual`. |
| `last_sync_ended_at` | When the most recent synchronization attempt finished, whatever its outcome; for a connected repository that has not synchronized yet, when the marketplace was created. `null` for a marketplace that is not synchronized. |
| `last_sync_read_sha` | The commit the last synchronization read from the repository. Not necessarily the commit the served versions came from. `null` for a marketplace that is not synchronized. |
| `default_installation_preference` | Organization marketplaces: the organization-wide value for every plugin in it without its own setting (`not_available` if never set). Personal marketplaces: `null`. |

A `marketplace_id` that lacks the `marketplace_` prefix returns `400`. One that carries the prefix but does not resolve, or belongs to another organization, returns `404`.

### List marketplaces

`GET /v1/organizations/plugin_marketplaces` lists your organization’s marketplaces and members’ personal marketplaces, ordered by `created_at` descending. Use it to find a marketplace’s ID, to filter the plugin list by it or to upload into it, before it holds any plugin. The library marketplace appears once something has first been created in it, in claude.ai or through this API. Filter by `owner_type` (`organization` or `user`) and `source`. `limit` is 1 to 1,000. Requires the `read:plugins` scope.

<CodeGroup>
  ```bash cURL
  curl "https://api.anthropic.com/v1/organizations/plugin_marketplaces?owner_type=organization" \
    -H "x-api-key: $ANTHROPIC_API_KEY" \
    -H "anthropic-version: 2026-10-21"
  ```

  ```bash CLI
  ant organization:plugin-marketplaces list --owner-type organization
  ```

  ```python Python
  client = anthropic.Anthropic()

  marketplaces = client.organization.plugin_marketplaces.list(owner_type="organization")

  # Automatically fetches more pages as needed.
  for marketplace in marketplaces:
      print(f"{marketplace.id}: {marketplace.name}")
  ```

  ```typescript TypeScript
  const client = new Anthropic();

  const marketplaces = await client.organization.pluginMarketplaces.list({
    owner_type: "organization"
  });

  for await (const marketplace of marketplaces) {
    console.log(`${marketplace.id}: ${marketplace.name}`);
  }
  ```

  ```csharp C#
  using Anthropic.Models.Organization.Plugins;

  AnthropicClient client = new();

  var page = await client.Organization.PluginMarketplaces.List(
      new() { OwnerType = PluginOwnerType.Organization }
  );

  await foreach (var marketplace in page.Paginate())
  {
      Console.WriteLine($"{marketplace.ID}: {marketplace.Name}");
  }
  ```

  ```go Go
  client := anthropic.NewClient()

  marketplaces := client.Organization.PluginMarketplaces.ListAutoPaging(
  	context.Background(),
  	anthropic.OrganizationPluginMarketplaceListParams{
  		OwnerType: anthropic.PluginOwnerTypeOrganization,
  	},
  )

  for marketplaces.Next() {
  	marketplace := marketplaces.Current()
  	fmt.Printf("%s: %s\n", marketplace.ID, marketplace.Name)
  }
  if err := marketplaces.Err(); err != nil {
  	log.Fatal(err)
  }
  ```

  ```java Java
  import com.anthropic.models.organization.pluginmarketplaces.PluginMarketplaceListParams;
  import com.anthropic.models.organization.plugins.PluginOwnerType;

  void main() {
      AnthropicClient client = AnthropicOkHttpClient.fromEnv();

      var params = PluginMarketplaceListParams.builder()
          .ownerType(PluginOwnerType.ORGANIZATION)
          .build();
      var marketplaces = client.organization().pluginMarketplaces().list(params);

      for (var marketplace : marketplaces.autoPager()) {
          IO.println(marketplace.id() + ": " + marketplace.name());
      }
  }
  ```

  ```php PHP
  use Anthropic\Organization\Plugins\PluginOwnerType;
  // ...

  $client = new Client();

  $marketplaces = $client->organization->pluginMarketplaces->list(
      ownerType: PluginOwnerType::ORGANIZATION,
  );

  // Only this page; for the next, call list() again with page: $marketplaces->nextPage.
  foreach ($marketplaces->getItems() as $marketplace) {
      echo "{$marketplace->id}: {$marketplace->name}\n";
  }
  ```

  ```ruby Ruby
  client = Anthropic::Client.new

  page = client.organization.plugin_marketplaces.list(owner_type: :organization)

  page.auto_paging_each do |marketplace|
    puts "#{marketplace.id}: #{marketplace.name}"
  end
  ```

  ```rust Rust
  use anthropic::types::organization::{
      plugin_marketplaces::PluginMarketplaceListParams, plugins::PluginOwnerType,
  };

  let client = anthropic::Client::from_env()?;

  let params = PluginMarketplaceListParams::new().owner_type(PluginOwnerType::Organization);
  let mut marketplaces = client
      .organization()
      .plugin_marketplaces()
      .list(params)
      .auto_pager();

  // Automatically fetches more pages as needed.
  while let Some(marketplace) = marketplaces.try_next().await? {
      println!("{}: {}", marketplace.id, marketplace.name);
  }
  ```
</CodeGroup>

### Get a marketplace

`GET /v1/organizations/plugin_marketplaces/{marketplace_id}` returns one marketplace. Requires the `read:plugins` scope.

<CodeGroup>
  ```bash cURL
  curl "https://api.anthropic.com/v1/organizations/plugin_marketplaces/marketplace_01Lp8uM5qS1yG6tV3aW4kQ7r" \
    -H "x-api-key: $ANTHROPIC_API_KEY" \
    -H "anthropic-version: 2026-10-21"
  ```

  ```bash CLI
  ant organization:plugin-marketplaces retrieve \
    --marketplace-id marketplace_01Lp8uM5qS1yG6tV3aW4kQ7r
  ```

  ```python Python
  client = anthropic.Anthropic()

  marketplace = client.organization.plugin_marketplaces.retrieve(
      "marketplace_01Lp8uM5qS1yG6tV3aW4kQ7r"
  )

  print(f"id: {marketplace.id}")
  print(f"name: {marketplace.name}")
  ```

  ```typescript TypeScript
  const client = new Anthropic();

  const marketplace = await client.organization.pluginMarketplaces.retrieve(
    "marketplace_01Lp8uM5qS1yG6tV3aW4kQ7r"
  );

  console.log(`id: ${marketplace.id}`);
  console.log(`name: ${marketplace.name}`);
  ```

  ```csharp C#
  AnthropicClient client = new();

  var marketplace = await client.Organization.PluginMarketplaces.Retrieve(
      "marketplace_01Lp8uM5qS1yG6tV3aW4kQ7r"
  );

  Console.WriteLine($"id: {marketplace.ID}");
  Console.WriteLine($"name: {marketplace.Name}");
  ```

  ```go Go
  client := anthropic.NewClient()

  marketplace, err := client.Organization.PluginMarketplaces.Get(
  	context.Background(),
  	"marketplace_01Lp8uM5qS1yG6tV3aW4kQ7r",
  	anthropic.OrganizationPluginMarketplaceGetParams{},
  )
  if err != nil {
  	log.Fatal(err)
  }

  fmt.Printf("id: %s\n", marketplace.ID)
  fmt.Printf("name: %s\n", marketplace.Name)
  ```

  ```java Java
  AnthropicClient client = AnthropicOkHttpClient.fromEnv();

  var marketplace = client.organization().pluginMarketplaces()
      .retrieve("marketplace_01Lp8uM5qS1yG6tV3aW4kQ7r");

  IO.println("id: " + marketplace.id());
  IO.println("name: " + marketplace.name());
  ```

  ```php PHP
  $client = new Client();

  $marketplace = $client->organization->pluginMarketplaces->retrieve(
      marketplaceID: 'marketplace_01Lp8uM5qS1yG6tV3aW4kQ7r',
  );

  echo "id: {$marketplace->id}\n";
  echo "name: {$marketplace->name}\n";
  ```

  ```ruby Ruby
  client = Anthropic::Client.new

  marketplace_id = "marketplace_01Lp8uM5qS1yG6tV3aW4kQ7r"
  marketplace = client.organization.plugin_marketplaces.retrieve(marketplace_id)

  puts "id: #{marketplace.id}"
  puts "name: #{marketplace.name}"
  ```

  ```rust Rust
  let client = anthropic::Client::from_env()?;

  let marketplace = client
      .organization()
      .plugin_marketplaces()
      .retrieve("marketplace_01Lp8uM5qS1yG6tV3aW4kQ7r")
      .await?;

  println!("id: {}", marketplace.id);
  println!("name: {}", marketplace.name);
  ```
</CodeGroup>

### Set a marketplace’s default installation setting

`POST /v1/organizations/plugin_marketplaces/{marketplace_id}` sets the default installation setting of an organization-owned marketplace. Every plugin in the marketplace without its own organization-wide setting reports this default as its `organization_installation_preference`, including plugins added later. It works for `manual` and synchronized marketplaces; a member’s personal marketplace returns `403`. The only updatable field is `default_installation_preference`, and it is required. It cannot be set back to `null`: once a marketplace has a default, it keeps one, as in claude.ai. A change is recorded as one `marketplace_updated` event with no per-plugin events, and does not alter any plugin’s `updated_at`. Setting the value already set changes nothing, with one exception: a marketplace whose default was never set reports `not_available` but holds no setting, so its first write (even `not_available`) counts as a change. Returns the marketplace. Requires the `write:plugins` scope.

<CodeGroup>
  ```bash cURL
  curl -X POST "https://api.anthropic.com/v1/organizations/plugin_marketplaces/marketplace_01Lp8uM5qS1yG6tV3aW4kQ7r" \
    -H "content-type: application/json" \
    -H "x-api-key: $ANTHROPIC_API_KEY" \
    -H "anthropic-version: 2026-10-21" \
    -d '{"default_installation_preference": "available"}'
  ```

  ```bash CLI
  ant organization:plugin-marketplaces update \
    --marketplace-id marketplace_01Lp8uM5qS1yG6tV3aW4kQ7r \
    --default-installation-preference available
  ```

  ```python Python
  client = anthropic.Anthropic()

  marketplace = client.organization.plugin_marketplaces.update(
      "marketplace_01Lp8uM5qS1yG6tV3aW4kQ7r",
      default_installation_preference="available",
  )

  print(f"id: {marketplace.id}")
  print(f"default_installation_preference: {marketplace.default_installation_preference}")
  ```

  ```typescript TypeScript
  const client = new Anthropic();

  const marketplace = await client.organization.pluginMarketplaces.update(
    "marketplace_01Lp8uM5qS1yG6tV3aW4kQ7r",
    { default_installation_preference: "available" }
  );

  console.log(`id: ${marketplace.id}`);
  console.log(`default_installation_preference: ${marketplace.default_installation_preference}`);
  ```

  ```csharp C#
  using Anthropic.Models.Organization.Plugins;

  AnthropicClient client = new();

  var marketplace = await client.Organization.PluginMarketplaces.Update(
      "marketplace_01Lp8uM5qS1yG6tV3aW4kQ7r",
      new() { DefaultInstallationPreference = PluginInstallationPreference.Available }
  );

  Console.WriteLine($"id: {marketplace.ID}");
  Console.WriteLine(
      $"default_installation_preference: {marketplace.DefaultInstallationPreference?.Raw()}"
  );
  ```

  ```go Go
  client := anthropic.NewClient()

  marketplace, err := client.Organization.PluginMarketplaces.Update(
  	context.Background(),
  	"marketplace_01Lp8uM5qS1yG6tV3aW4kQ7r",
  	anthropic.OrganizationPluginMarketplaceUpdateParams{
  		DefaultInstallationPreference: anthropic.PluginInstallationPreferenceAvailable,
  	},
  )
  if err != nil {
  	log.Fatal(err)
  }

  fmt.Printf("id: %s\n", marketplace.ID)
  fmt.Printf("default_installation_preference: %s\n", marketplace.DefaultInstallationPreference)
  ```

  ```java Java
  import com.anthropic.models.organization.pluginmarketplaces.PluginMarketplaceUpdateParams;
  import com.anthropic.models.organization.plugins.PluginInstallationPreference;

  void main() {
      AnthropicClient client = AnthropicOkHttpClient.fromEnv();

      var params = PluginMarketplaceUpdateParams.builder()
          .defaultInstallationPreference(PluginInstallationPreference.AVAILABLE)
          .build();
      var marketplace = client.organization().pluginMarketplaces()
          .update("marketplace_01Lp8uM5qS1yG6tV3aW4kQ7r", params);

      IO.println("id: " + marketplace.id());
      IO.println("default_installation_preference: "
          + marketplace.defaultInstallationPreference().map(preference -> preference.asString()).orElse(null));
  }
  ```

  ```php PHP
  use Anthropic\Organization\Plugins\PluginInstallationPreference;
  // ...

  $client = new Client();

  $marketplace = $client->organization->pluginMarketplaces->update(
      marketplaceID: 'marketplace_01Lp8uM5qS1yG6tV3aW4kQ7r',
      defaultInstallationPreference: PluginInstallationPreference::AVAILABLE,
  );

  echo "id: {$marketplace->id}\n";
  echo "default_installation_preference: {$marketplace->defaultInstallationPreference}\n";
  ```

  ```ruby Ruby
  client = Anthropic::Client.new

  marketplace_id = "marketplace_01Lp8uM5qS1yG6tV3aW4kQ7r"
  marketplace = client.organization.plugin_marketplaces.update(
    marketplace_id,
    default_installation_preference: :available
  )

  puts "id: #{marketplace.id}"
  puts "default_installation_preference: #{marketplace.default_installation_preference}"
  ```

  ```rust Rust
  use anthropic::types::organization::{
      plugin_marketplaces::PluginMarketplaceUpdateParams, plugins::PluginInstallationPreference,
  };

  let client = anthropic::Client::from_env()?;

  let preference = PluginInstallationPreference::Available;
  let params = PluginMarketplaceUpdateParams::builder()
      .marketplace_id("marketplace_01Lp8uM5qS1yG6tV3aW4kQ7r")
      .default_installation_preference(preference)
      .build();
  let marketplace = client
      .organization()
      .plugin_marketplaces()
      .update(params)
      .await?;

  println!("id: {}", marketplace.id);
  println!(
      "default_installation_preference: {:?}",
      marketplace.default_installation_preference
  );
  ```
</CodeGroup>

### Validate marketplace content

Two endpoints report what a synchronization of your marketplace content would do:

* `POST /v1/organizations/plugin_marketplaces/validate_repository` reads a public GitHub repository.
* `POST /v1/organizations/plugin_marketplaces/validate_archive` reads a `.zip` of the marketplace directory that you upload. Use it for a repository that `validate_repository` cannot read, such as a private repository or one on another host.

Neither endpoint connects or stores anything. Both return the same report: whether `marketplace.json` is well-formed, which plugins would be skipped and why, and which plugins have warnings.

Problems with the content come back in the report, not as HTTP errors. The request succeeds with `valid: false` even when the repository or archive cannot be read at all.

Both endpoints have the following in common:

* **Scopes:** Both require the `read:plugins` or `write:plugins` scope. A key with only `read:org_audit` or `read:compliance_org_data` cannot call them.
* **Rate limit:** A validation counts as a read. The two endpoints together are also limited to 10 validations a minute for each organization (see [Rate limiting](https://platform.claude.com/docs/en/manage-claude/plugins-api#rate-limiting)).
* **Duration:** A validation can run for up to 120 seconds, so set your client’s timeout to well over 120 seconds.
* **Activity Feed:** A validation records nothing on the Activity Feed.

`validate_repository` reads the repository anonymously. Both endpoints do the same for any plugin source that is on GitHub but outside the repository. As a result, validation reports a private repository or a private plugin source as not found. It can also report that a GitHub sign-in is needed, with the report code `marketplace_repo_sign_in_required`.

Validation does not fetch plugin sources on hosts other than GitHub. A plugin with such a source normally gets a `marketplace_validate_source_not_checked` warning and is checked when the marketplace actually synchronizes.

`validate_repository` takes a JSON body with two fields: `repository_url`, the `https://` URL of a public repository on github.com (required), and `ref`, a branch name or a full 40-character commit SHA (optional). When `ref` is omitted or `null`, it defaults to the branch a synchronization would read, usually the repository’s default branch. `validate_archive` takes `multipart/form-data` with exactly one part, `archive`, sent as a file part with a file name. The file is a `.zip` of the marketplace directory, at most 32 MB, that uses DEFLATE or STORE compression only. The archive’s contents sit at the root or are wrapped in one folder (as a Git host’s download produces). No other form field is accepted.

Validate a public repository at a branch:

<CodeGroup>
  ```bash cURL
  curl -X POST "https://api.anthropic.com/v1/organizations/plugin_marketplaces/validate_repository" \
    -H "content-type: application/json" \
    -H "x-api-key: $ANTHROPIC_API_KEY" \
    -H "anthropic-version: 2026-10-21" \
    -d '{"repository_url": "https://github.com/example-org/claude-plugins", "ref": "release-candidate"}'
  ```

  ```bash CLI
  ant organization:plugin-marketplaces validate-repository \
    --repository-url https://github.com/example-org/claude-plugins \
    --ref release-candidate
  ```

  ```python Python
  client = anthropic.Anthropic()

  report = client.organization.plugin_marketplaces.validate_repository(
      repository_url="https://github.com/example-org/claude-plugins",
      ref="release-candidate",
  )

  print(f"valid: {str(report.valid).lower()}")
  print(f"total_plugin_count: {report.total_plugin_count}")
  ```

  ```typescript TypeScript
  const client = new Anthropic();

  const report = await client.organization.pluginMarketplaces.validateRepository({
    repository_url: "https://github.com/example-org/claude-plugins",
    ref: "release-candidate"
  });

  console.log(`valid: ${report.valid}`);
  console.log(`total_plugin_count: ${report.total_plugin_count}`);
  ```

  ```csharp C#
  AnthropicClient client = new();

  var report = await client.Organization.PluginMarketplaces.ValidateRepository(
      new()
      {
          RepositoryUrl = "https://github.com/example-org/claude-plugins",
          Ref = "release-candidate",
      }
  );

  Console.WriteLine($"valid: {report.Valid.ToString().ToLowerInvariant()}");
  Console.WriteLine($"total_plugin_count: {report.TotalPluginCount}");
  ```

  ```go Go
  client := anthropic.NewClient()

  report, err := client.Organization.PluginMarketplaces.ValidateRepository(
  	context.Background(),
  	anthropic.OrganizationPluginMarketplaceValidateRepositoryParams{
  		RepositoryURL: "https://github.com/example-org/claude-plugins",
  		Ref:           anthropic.String("release-candidate"),
  	},
  )
  if err != nil {
  	log.Fatal(err)
  }

  fmt.Printf("valid: %t\n", report.Valid)
  fmt.Printf("total_plugin_count: %d\n", report.TotalPluginCount)
  ```

  ```java Java
  import com.anthropic.models.organization.pluginmarketplaces.PluginMarketplaceValidateRepositoryParams;

  void main() {
      AnthropicClient client = AnthropicOkHttpClient.fromEnv();

      var params = PluginMarketplaceValidateRepositoryParams.builder()
          .repositoryUrl("https://github.com/example-org/claude-plugins")
          .ref("release-candidate")
          .build();
      var report = client.organization().pluginMarketplaces().validateRepository(params);

      IO.println("valid: " + report.valid());
      IO.println("total_plugin_count: " + report.totalPluginCount());
  }
  ```

  ```php PHP
  $client = new Client();

  $report = $client->organization->pluginMarketplaces->validateRepository(
      repositoryURL: 'https://github.com/example-org/claude-plugins',
      ref: 'release-candidate',
  );

  echo 'valid: ' . ($report->valid ? 'true' : 'false') . "\n";
  echo "total_plugin_count: {$report->totalPluginCount}\n";
  ```

  ```ruby Ruby
  client = Anthropic::Client.new

  report = client.organization.plugin_marketplaces.validate_repository(
    repository_url: "https://github.com/example-org/claude-plugins",
    ref: "release-candidate"
  )

  puts "valid: #{report.valid}"
  puts "total_plugin_count: #{report.total_plugin_count}"
  ```

  ```rust Rust
  use anthropic::types::organization::plugin_marketplaces::PluginMarketplaceValidateRepositoryParams;

  let client = anthropic::Client::from_env()?;

  let url = "https://github.com/example-org/claude-plugins";
  let params = PluginMarketplaceValidateRepositoryParams::new(url).git_ref("release-candidate");
  let report = client
      .organization()
      .plugin_marketplaces()
      .validate_repository(params)
      .await?;

  println!("valid: {}", report.valid);
  println!("total_plugin_count: {}", report.total_plugin_count);
  ```
</CodeGroup>

```json
{
  "type": "plugin_marketplace_validation_report",
  "valid": false,
  "ref": "release-candidate",
  "commit_sha": "9fceb02d0ae598e95dc970b74767f19372d61af8",
  "total_plugin_count": 3,
  "manifest_error": null,
  "manifest_error_code": null,
  "plugin_errors": [
    {
      "name": "deploy-helper",
      "error": "The plugin has a top-level bin/ directory.",
      "error_code": "marketplace_sync_bin_directory_not_allowed"
    }
  ],
  "plugin_warnings": [
    {
      "name": "release-notes",
      "warnings": [
        {
          "message": "plugin.json has unrecognized top-level keys: owners",
          "error_code": "marketplace_sync_plugin_unrecognized_keys"
        }
      ]
    }
  ]
}
```

| Field | Description |
| ----- | ----- |
| `valid` | `true` when `marketplace.json` is well-formed and `plugin_errors` is empty. Warnings do not make it `false`. For what validation does not check, see [Report codes](https://platform.claude.com/docs/en/manage-claude/plugins-api#report-codes). |
| `ref` | The branch that was read, by name; `null` when no branch was named and the default branch was read, for a commit SHA, or for an archive. |
| `commit_sha` | The commit that was validated. For an archive downloaded from a Git host, the commit the host recorded in the ZIP file’s comment field, if any (not verified). |
| `total_plugin_count` | How many plugins `marketplace.json` declares; `0` when it could not be read. |
| `manifest_error`, `manifest_error_code` | Set when nothing could be validated: the source could not be read, or `marketplace.json` is missing, malformed, or over a limit. Validation that did not complete within 120 seconds reports `manifest_error_code: "marketplace_validate_deadline_exceeded"`. |
| `plugin_errors` | One `{name, error, error_code}` for each plugin that validation finds a synchronization would skip. |
| `plugin_warnings` | One `{name, warnings: [{message, error_code}]}` for each plugin that has warnings (see [Report codes](https://platform.claude.com/docs/en/manage-claude/plugins-api#report-codes)). |

Validate a local copy of the marketplace directory instead, as a `.zip`; the response is the same report:

<CodeGroup>
  ```bash cURL
  curl -X POST "https://api.anthropic.com/v1/organizations/plugin_marketplaces/validate_archive" \
    -H "x-api-key: $ANTHROPIC_API_KEY" \
    -H "anthropic-version: 2026-10-21" \
    -F "archive=@marketplace.zip"
  ```

  ```bash CLI
  ant organization:plugin-marketplaces validate-archive --archive marketplace.zip
  ```

  ```python Python
  client = anthropic.Anthropic()

  with open("marketplace.zip", "rb") as archive:
      report = client.organization.plugin_marketplaces.validate_archive(archive=archive)

  print(f"valid: {str(report.valid).lower()}")
  print(f"total_plugin_count: {report.total_plugin_count}")
  ```

  ```typescript TypeScript
  import fs from "node:fs";

  const client = new Anthropic();

  const report = await client.organization.pluginMarketplaces.validateArchive({
    archive: fs.createReadStream("marketplace.zip")
  });

  console.log(`valid: ${report.valid}`);
  console.log(`total_plugin_count: ${report.total_plugin_count}`);
  ```

  ```csharp C#
  AnthropicClient client = new();

  var report = await client.Organization.PluginMarketplaces.ValidateArchive(
      new() { Archive = File.OpenRead("marketplace.zip") }
  );

  Console.WriteLine($"valid: {report.Valid.ToString().ToLowerInvariant()}");
  Console.WriteLine($"total_plugin_count: {report.TotalPluginCount}");
  ```

  ```go Go
  client := anthropic.NewClient()

  archive, err := os.Open("marketplace.zip")
  if err != nil {
  	log.Fatal(err)
  }
  defer archive.Close()

  report, err := client.Organization.PluginMarketplaces.ValidateArchive(
  	context.Background(),
  	anthropic.OrganizationPluginMarketplaceValidateArchiveParams{
  		Archive: archive,
  	},
  )
  if err != nil {
  	log.Fatal(err)
  }

  fmt.Printf("valid: %t\n", report.Valid)
  fmt.Printf("total_plugin_count: %d\n", report.TotalPluginCount)
  ```

  ```java Java
  import com.anthropic.models.organization.pluginmarketplaces.PluginMarketplaceValidateArchiveParams;

  void main() {
      AnthropicClient client = AnthropicOkHttpClient.fromEnv();

      // Pass a Path so the `archive` part is sent with a file name, which this endpoint requires.
      var params = PluginMarketplaceValidateArchiveParams.builder()
          .archive(Path.of("marketplace.zip"))
          .build();
      var report = client.organization().pluginMarketplaces().validateArchive(params);

      IO.println("valid: " + report.valid());
      IO.println("total_plugin_count: " + report.totalPluginCount());
  }
  ```

  ```php PHP
  use Anthropic\Core\FileParam;

  $client = new Client();

  $archive = fopen('marketplace.zip', 'r')
      ?: throw new \RuntimeException('Could not open marketplace.zip');

  $report = $client->organization->pluginMarketplaces->validateArchive(
      archive: FileParam::fromResource($archive),
  );

  echo 'valid: ' . ($report->valid ? 'true' : 'false') . "\n";
  echo "total_plugin_count: {$report->totalPluginCount}\n";
  ```

  ```ruby Ruby
  client = Anthropic::Client.new

  report = client.organization.plugin_marketplaces.validate_archive(
    archive: Pathname("marketplace.zip")
  )

  puts "valid: #{report.valid}"
  puts "total_plugin_count: #{report.total_plugin_count}"
  ```

  ```rust Rust
  use anthropic::{
      Upload, types::organization::plugin_marketplaces::PluginMarketplaceValidateArchiveParams,
  };

  let client = anthropic::Client::from_env()?;

  let archive = Upload::from_path("marketplace.zip").await?;
  let params = PluginMarketplaceValidateArchiveParams::new(archive);
  let report = client
      .organization()
      .plugin_marketplaces()
      .validate_archive(params)
      .await?;

  println!("valid: {}", report.valid);
  println!("total_plugin_count: {}", report.total_plugin_count);
  ```
</CodeGroup>

Apart from the responses every endpoint shares (see [Error responses](https://platform.claude.com/docs/en/manage-claude/plugins-api#error-responses) and [Rate limiting](https://platform.claude.com/docs/en/manage-claude/plugins-api#rate-limiting)), the request itself can fail in these ways:

| Status | Cause | What to do |
| ----- | ----- | ----- |
| 400 | On `validate_repository`: the body is not a JSON object; `repository_url` is missing, is longer than 2,048 characters, carries credentials, or is not of the form `https://github.com/{owner}/{repo}` (a `.git` suffix is accepted; another host, a longer path such as a branch page’s `/tree/main`, or a port other than 443 or 80 is not); `ref` is empty, is longer than 255 characters, contains `..`, or contains a character other than ASCII letters, digits, `.`, `_`, `-`, `+`, and `/`; or another field is present. A `ref` that passes these checks but names a branch the repository does not have is not refused: the request succeeds with `valid: false` and `manifest_error` says the branch was not found. On `validate_archive`: the body is not `multipart/form-data`, the `archive` part is missing, repeated, or not sent as a file part with a file name, or another form field is present. | Fix the request and resend. |
| 413 | On `validate_archive`: the `archive` part, or the request’s declared body length, exceeds 32 MB. | Validate the repository by URL instead, or trim the archive. |

#### Report codes

Each finding in a report has a stable code: `manifest_error_code` when nothing could be validated, `error_code` on each `plugin_errors` entry, and `error_code` on each warning. When a plugin has several problems, `error_code` is the first one’s and `error` joins their messages.

New codes might be added. Treat a code that you do not recognize by where it appears:

* **In `manifest_error_code`:** The content could not be validated.
* **On a `plugin_errors` entry:** The plugin would be skipped.
* **On a warning:** Validation found no reason to skip the plugin.

These codes indicate transient conditions, so the same request might succeed later:

* `marketplace_host_rate_limited`
* `marketplace_host_server_error`
* `marketplace_host_timeout`
* `marketplace_host_unreachable`
* `marketplace_repo_access_denied`
* `marketplace_sync_transient_fetch_budget_exhausted`
* `marketplace_validate_network_error`
* `marketplace_validate_deadline_exceeded` (usually)

Validation makes only the checks on the content that a synchronization starts with, and it runs no content scan. So a plugin with no errors in the report can still fail or be skipped in a synchronization. For example, validation reports no error for files that the scan cannot check. When content scanning is on, a synchronization handles such files as follows:

* **An update to an existing plugin** is skipped if the synchronization finds the problem. The served version does not change.
* **A plugin that is new to the marketplace** is stored, but its scan ends `errored` and withholds it from members (see [If the scan ends in an error](https://platform.claude.com/docs/en/manage-claude/plugins-api/troubleshooting#errored-scans)).

The warning `marketplace_sync_plugin_not_scannable` is validation’s estimate that the files are [too repetitive for the scan](https://platform.claude.com/docs/en/manage-claude/plugins-api#repetitive-files). The report includes it even if your organization does not scan plugins, and a scan can end `errored` without it.

## Upload requirements

These rules apply to [Create a plugin](https://platform.claude.com/docs/en/manage-claude/plugins-api#create-a-plugin) and [Create a version](https://platform.claude.com/docs/en/manage-claude/plugins-api#create-a-version). When the server refuses an upload for breaking one, it returns `400` and stores no plugin or version, unless the rule says otherwise. That `400` has no `error_code` (see [Error responses](https://platform.claude.com/docs/en/manage-claude/plugins-api#error-responses)). Its `message` says what is wrong, but it might not list every problem.

The upload has this form:

* The upload is either one archive or a set of individual files.
* An archive is a ZIP file whose name ends in `.zip` or `.plugin`. It may wrap everything in one top-level folder.
* An archive must use DEFLATE or STORE compression. It cannot be encrypted or contain symbolic links.
* The upload cannot contain a file whose name ends in `.zip`. Packaged MCP servers (`.mcpb`, `.dxt`) are allowed.

The manifest follows these rules:

* The upload must contain exactly one manifest, at `.claude-plugin/plugin.json`, which must declare a `name`.
* `name` may contain lowercase letters (from any alphabet), digits, and hyphens, up to 64 characters. Uppercase letters, spaces, underscores, and other punctuation are rejected.
* `displayName` is at most 64 characters and `description` at most 500.

Skills, commands, and agents follow these rules. The rules for skills cover a skill in `skills/` or in a path that the manifest lists under `skills`:

* Every `SKILL.md` needs valid YAML frontmatter with a `name` and `description`, neither containing XML tags such as `<example>`.
* Two skills cannot share a name. Neither can two commands or two agents. A command or an agent in a subfolder of `commands/` or `agents/` has the subfolder in its name. The exception is a file or a subfolder that the manifest names directly.

Files and paths follow these rules:

* No file may be under a top-level `bin/` directory. Keep executables in another directory, as [Keep executables out of the top-level bin directory](https://claude.com/docs/plugins/org-sync#keep-executables-out-of-the-top-level-bin-directory) in the claude.ai documentation describes.
* File paths must be relative, contain no `..`, and use only letters, digits, spaces, and `_ . - / ( ) ,`.
* Two files cannot have paths that differ only in letter case, Unicode normalization, or trailing dots and spaces. For example, `Read.md` and `read.md` cannot both be uploaded.

These limits apply:

| What is limited | Limit |
| ----- | ----- |
| Request body | 200 MB. A larger body returns `413` with the error type `request_too_large`, not `400`. |
| Uncompressed files, in total | 200 MB |
| Number of files | 5,000. Anthropic can raise this limit. |
| Depth of a path | 12 levels, counting the file name and a top-level folder that wraps the archive |
| Length of a path | 472 characters, counting a top-level folder that wraps the archive |
| Length of a file name | 255 characters |
| Plugins in one marketplace | 1,000, counting plugins that this API does not list. Anthropic can raise this limit. |

The server makes other checks too, so an upload that follows every rule in this section can still be refused.

### Repetitive files

The content scan refuses a version whose files together unpack to more than 50 times the size of the archive that Anthropic stores for it. Anthropic can change this limit. While content scanning is on, an upload of such files returns `400`, and its `message` says that the files are too repetitive. Remove or shorten the repetitive file, which is often a log or a data file.

### Manifest values from a top-level skill file

A top-level `SKILL.md` adds to the manifest if its frontmatter declares plugin components under a manifest key, such as `commands` or `mcpServers`:

* The server merges those keys into the manifest, along with the frontmatter’s `description`, `version`, and `license`. The exception is `hooks`, which stay with the skill.
* The frontmatter’s `name` becomes the manifest’s `displayName`, cut to its first 64 characters.
* A `description` that the manifest takes from that `SKILL.md` is cut to its first 500 characters.
* `plugin.json` wins wherever both set a value.

## Unrecognized values

Every string value on this page and in [Troubleshoot the Plugins API](https://platform.claude.com/docs/en/manage-claude/plugins-api/troubleshooting) (component types, `reach`, scan fields, marketplace `source`, error codes) might gain new values at any time. Treat a value you do not recognize as you would any unknown string rather than failing.

## Rate limiting

These limits apply to each organization:

| Requests | Limit |
| ----- | ----- |
| Reads: every `GET` endpoint on this page and marketplace validation | **300 requests per minute** |
| Writes: creating a plugin or version, changing the served version, deleting, setting or removing an installation setting, and updating a marketplace | **60 requests per minute** |
| Marketplace validation, across both endpoints | 10 requests per minute, in addition to the limit on reads. Both limits are checked before the request body is read. |

The limits are counted across all of your organization’s keys and are separate from your organization’s other Admin API limits. A read that passes `organization_id` counts against the limit of the organization the key was created in. If the key has no organization of its own, the read counts against the parent organization’s limit.

Requests over a limit return **429 Too Many Requests** with a `retry-after` header, which gives the number of seconds to wait. Responses include `anthropic-ratelimit-requests-*` headers for the limit that applies (on marketplace validation, its 10-per-minute limit; on a `429`, whichever limit refused the request).

An upload, a served-version change, or a validation can also return `429` with `retry-after` when the service briefly has no capacity for another one, and an upload returns `429` when your organization has exceeded its content-scan rate. Handle all of these the same way: wait for `retry-after`, then retry. Separately from these limits, send installation-setting writes for the same plugin one at a time: when several arrive at the same time, some can be answered with `503` and `x-should-retry: true`, and those are safe to send again after a second or two (see [Set an installation setting](https://platform.claude.com/docs/en/manage-claude/plugins-api#set-an-installation-setting)).

## Pagination

List endpoints use an **opaque cursor**. The first request returns up to `limit` rows plus a `next_page` cursor. Pass the cursor unchanged as the `page` parameter on the next request, and repeat until `next_page` is `null`. Treat the cursor string as opaque: don’t parse, modify, or construct it yourself. [List plugins](https://platform.claude.com/docs/en/manage-claude/plugins-api#list-plugins) might return a page with fewer than `limit` rows or with no rows while `next_page` is still set. A short or empty page is therefore not always the last one. In every SDK except PHP, the list iterators allow for this. The CLI also allows for this, except with `--format raw`. Both request the next page while `next_page` is set. In PHP and cURL, request each page yourself and pass its `next_page` as `page`.

`limit` defaults to 20 and has a minimum of 1. The maximum is 100 for plugins, installation settings, and shares, and 1,000 for versions and marketplaces. Every list is ordered newest first.

## Error responses

Error responses follow the standard shape documented in [Claude API errors](https://platform.claude.com/docs/en/api/errors). Quote the `request_id` from the response body when contacting support.

| Status | Meaning |
| ----- | ----- |
| 400 | Invalid input, or the operation does not apply to this plugin or marketplace (see each endpoint’s section). Also returned for a query parameter the endpoint does not recognize, and for an organization that is not a Claude Enterprise organization (`this endpoint is not supported for this organization type`). A request that does not send the `ce-plugins-2026-09-01` beta also returns `400` if its `anthropic-version` header is missing or invalid. Such a request also returns `400` if it sends a beta that the API does not recognize, a beta that your organization does not have access to, or two betas that conflict. |
| 401 | Missing `x-api-key` header, or the key is not recognized. |
| 403 | The key is missing the required scope, or the request uploads to, changes the served version of, or sets the default for a member’s plugin or personal marketplace. (Deleting a member’s plugin is allowed.) |
| 404 | Resource not found. Also returned when the API is not enabled for your organization, so that the endpoints read as nonexistent. |
| 409 | A name is taken, a version’s `content_scan` reads `processing`, or a conflicting upload is in progress. |
| 413 | The request body is over the size limit: 200 MB for an upload, 32 MB for marketplace validation. |
| 429 | Rate limit exceeded. See [Rate limiting](https://platform.claude.com/docs/en/manage-claude/plugins-api#rate-limiting). |
| 500 | Internal error. |
| 503 | Usually a temporary failure. Retry with backoff, up to a limit of your own, if the request is safe to repeat (see the list after this table). For installation-setting writes, see [Set an installation setting](https://platform.claude.com/docs/en/manage-claude/plugins-api#set-an-installation-setting). |

After a `500`, a `503`, or a lost response, what you can repeat depends on the request:

* **An upload:** It might have been stored. Read [If an upload fails](https://platform.claude.com/docs/en/manage-claude/plugins-api/troubleshooting#retrying-uploads) before you send it again.
* **Reading, validating, changing the served version, or setting an installation setting or a marketplace default:** Safe to repeat.
* **Deleting a plugin or removing an installation setting:** A repeat returns `404` if the first request succeeded. Treat that as success if the IDs in the request are right.

When one status has several causes that you would handle differently, the error also carries `error.details.error_code`, and `error.details.plugin_id` or `error.details.plugin_version_id` when the cause involves one:

```json
{
  "type": "error",
  "error": {
    "type": "invalid_request_error",
    "message": "...",
    "details": {
      "error_code": "plugin_name_taken",
      "plugin_id": "plugin_01Hq3vX8kZcN2mB7pR4tY9wL"
    }
  },
  "request_id": "req_018EeWyXxfu5pfWkrYcMdjWG"
}
```

| `error_code` | Status | Meaning and what to do |
| ----- | ----- | ----- |
| `plugin_name_taken` | 409 | The marketplace already holds this name. `details.plugin_id` is the plugin that holds it, and someone else might have made it. To see who, [get the plugin](https://platform.claude.com/docs/en/manage-claude/plugins-api#get-a-plugin) and read its `created_by`, which is `null` when no creator is recorded. Upload versions to it only if it is the plugin you meant to update. Otherwise, or when `plugin_id` is absent, upload under another name. |
| `skill_name_taken` | 409 | The plugin is in the library marketplace and one of its skills has the name of an organization skill. `details.skill_name` names it. Retry with an upload or a version that has no skill of that name. You can also remove the organization skill in claude.ai. |
| `registration_pending` | 503 | The files were stored, but the plugin’s skills could not yet be made available to members. See [If an upload returns `registration_pending`](https://platform.claude.com/docs/en/manage-claude/plugins-api/troubleshooting#run-the-registration-again). |
| `scan_pending` | 409 | The version’s `content_scan` reads `processing`. Retry once the scan finishes. |
| `scan_failed` | 400 | The version’s scan blocks it, so it cannot be served (see [Content scanning](https://platform.claude.com/docs/en/manage-claude/plugins-api#content-scanning)). Choose another version or see [If the scan blocks a version](https://platform.claude.com/docs/en/manage-claude/plugins-api/troubleshooting#if-the-scan-blocks-a-version). |
| `cmek_key_disabled`, `cmek_key_network_blocked` | 400 | Your organization’s customer-managed encryption key is unavailable. See [Customer-managed encryption keys](https://platform.claude.com/docs/en/manage-claude/plugins-api#customer-managed-encryption-keys). |
| `sandbox_egress_restricted` | 403 | The request came from a sandbox in which Claude runs code, and that sandbox has restricted network access. Send the request from outside the sandbox. |
| `unsupported_charset` | 400 | On an upload or `validate_archive`, the request’s `Content-Type` header names a charset other than UTF-8, ISO-8859-1, or US-ASCII. Send the request with no charset, or with one of these. |

New codes might be added. Treat a code you do not recognize the way you treat its status.

## Troubleshooting

If a content scan blocks a version or an upload fails, see [Troubleshoot the Plugins API](https://platform.claude.com/docs/en/manage-claude/plugins-api/troubleshooting).

## Activity Feed events

Writes through this API are recorded on your organization’s Compliance API Activity Feed (see [Query the Activity Feed](https://platform.claude.com/docs/en/manage-claude/compliance-activity-feed)), attributed to the API key as an `api_actor` carrying its `apikey_` ID. The same actor appears in `created_by` on the plugins and versions the key creates. A write that changes no field or setting records nothing.

| Event | Emitted when |
| ----- | ----- |
| `claude_plugin_created` | A plugin is created by an upload (here or in claude.ai) or by an accepted request to publish. A plugin created by a Git synchronization emits only `claude_plugin_version_created`. |
| `claude_plugin_version_created` | A version is stored. Versions stored by a Git synchronization are attributed to a `system_actor`. |
| `claude_plugin_updated` | A new version is uploaded to an existing plugin. |
| `claude_plugin_served_version_updated` | The served version changes. |
| `claude_plugin_deleted` | A plugin is deleted on its own, here or in claude.ai. |
| `plugin_installation_preference_updated` | An installation setting is set or removed. |
| `marketplace_created` | The first upload creates the library marketplace. |
| `marketplace_updated` | A marketplace’s default installation setting changes, or an administrator or owner starts a synchronization in claude.ai. |
| `marketplace_deleted` | A marketplace is deleted in claude.ai together with its plugins (no per-plugin events). |
| `claude_plugin_archive_accessed` | A member-owned plugin’s archive is downloaded. A record is not guaranteed (see [Download a version’s files](https://platform.claude.com/docs/en/manage-claude/plugins-api#download-a-versions-files)). No other read through this API is recorded. |
| `claude_plugin_security_scan_completed` | A content scan ends with `status: completed`, whatever its `assessment`. A scan that ends `errored` emits no event. |

The plugin, version, and marketplace IDs in these events are the same IDs this API returns. An event can also name a marketplace that this API does not list, such as a marketplace of plugins that Anthropic publishes. `plugin_installation_preference_updated` identifies the plugin by its `name` and `marketplace_id` rather than its `id`. In `claude_plugin_security_scan_completed`, `plugin_version` is not a version ID, and no field of a [plugin version](https://platform.claude.com/docs/en/manage-claude/plugins-api#plugin-versions) corresponds to it.

Changing a marketplace’s default installation setting records one `marketplace_updated` event. It records no per-plugin events, even though the organization-wide value of every plugin that inherits the default changes.

Shares given or withdrawn in claude.ai appear on the feed as `role_assignment_granted` and `role_assignment_revoked` events. This API does not report deletions: a deleted plugin is absent from the next list. A plugin removed by a Git synchronization, by deleting its marketplace (one `marketplace_deleted` event), or by deleting a member’s account or the organization emits no per-plugin event, so re-list the full inventory periodically to catch removals.

## Customer-managed encryption keys

If your organization uses a [customer-managed encryption key](https://platform.claude.com/docs/en/manage-claude/cmek), a version’s files and five of its fields are encrypted with it: `display_name`, `description`, `manifest_version`, `release_notes`, and `components`. While the key is unavailable, the following applies:

* Reads and lists normally still succeed, with those five fields returned as `null`. The other fields are returned as usual.
* The `null` values can appear on every plugin and version in the response, so a `null` there does not show that none was declared.
* Archive downloads, creates, version creates, and served-version changes return `400` with `cmek_key_disabled` or `cmek_key_network_blocked`.
* Deleting a plugin in the library marketplace can return `400 cmek_key_disabled`. The plugin is then not deleted, because its skills must first be withdrawn from claude.ai and that needs the key. Installation settings work normally.
* Any of these requests can also return `503` (see [Error responses](https://platform.claude.com/docs/en/manage-claude/plugins-api#error-responses)).

Restoring the key clears all of these.

## See also

<CardGroup cols={2}>
  <Card title="Admin API keys and tokens" href="https://platform.claude.com/docs/en/manage-claude/admin-api-keys">
    Where your primary owner creates a scoped key.
  </Card>

  <Card title="User management" href="https://platform.claude.com/docs/en/manage-claude/user-management">
    The group endpoints that supply the `rbac_group_` IDs used in installation settings.
  </Card>

  <Card title="Compliance API Activity Feed" href="https://platform.claude.com/docs/en/manage-claude/compliance-activity-feed">
    Where to query the events that this API emits.
  </Card>

  <Card title="Analytics APIs" href="https://platform.claude.com/docs/en/manage-claude/analytics-api">
    Plugin and skill usage reporting for Claude Enterprise.
  </Card>
</CardGroup>