---
title: Manage a Claude Tag Bundle's plugins
url: https://platform.claude.com/docs/en/manage-claude/claude-tag-bundle-plugins
description: Read, add, and remove the plugins that a Bundle loads, or stop a plugin from loading in Slack.
featureMetadata:
  status: beta
  betaHeader: experimental-claude-tag-2026-10-21
---

> **Beta:** The Claude Tag API is available to Claude Enterprise organizations only.

A [Claude Tag Bundle](https://platform.claude.com/docs/en/manage-claude/claude-tag-api/bundles) gives Claude tools in the Slack channels and workspaces that it’s attached to. It can load plugins into [Claude’s sessions](https://claude.com/docs/claude-tag/concepts/glossary#session), adding [plugin components](https://platform.claude.com/docs/en/manage-claude/plugins-api#plugins-and-components) such as skills, hooks, and MCP servers. Manage a Bundle’s plugins from your own systems so that Claude has each team’s workflows in Slack.

## When to use Bundle plugins

Use Bundle plugins when you:

* Keep a version-controlled list of the plugins that Claude should load in Slack
* Give a team a plugin from a pipeline
* Need a plugin to stop loading in Slack

To upload a plugin or change its contents, use the [Plugins API](https://platform.claude.com/docs/en/manage-claude/plugins-api).

## Before you begin

In addition to the [Claude Tag API prerequisites](https://platform.claude.com/docs/en/manage-claude/claude-tag-api#prerequisites), you need the following:

* **An Enterprise Admin API key:** Put it in `ANTHROPIC_API_KEY`. It needs these scopes:

  * `read:claude_tag`, to read a Bundle’s plugins
  * `write:claude_tag`, to change them
  * `read:plugins`, to find your organization’s plugin IDs

* **A Bundle ID:** [Find a Bundle](https://platform.claude.com/docs/en/manage-claude/claude-tag-api/bundles#list-bundles) to get its `capp_` ID.

## Read a Bundle’s plugins

Send the Bundle’s ID to get its list of plugins:

<CodeGroup>
  ```bash cURL
  curl "https://api.anthropic.com/v1/organizations/claude_tag/bundles/capp_011CZkZjLP1cWxj5EtMmdgbq/plugins" \
    -H "x-api-key: $ANTHROPIC_API_KEY" \
    -H "anthropic-version: 2026-10-21" \
    -H "anthropic-beta: experimental-claude-tag-2026-10-21"
  ```

  ```bash CLI
  ant beta:organization:claude-tag:bundles:plugins retrieve \
    --bundle-id capp_011CZkZjLP1cWxj5EtMmdgbq
  ```

  ```python Python
  client = anthropic.Anthropic()

  result = client.beta.organization.claude_tag.bundles.plugins.retrieve(
      "capp_011CZkZjLP1cWxj5EtMmdgbq"
  )

  for plugin_id in result.plugin_ids:
      print(plugin_id)
  ```

  ```typescript TypeScript
  const client = new Anthropic();

  const result = await client.beta.organization.claudeTag.bundles.plugins.retrieve(
    "capp_011CZkZjLP1cWxj5EtMmdgbq"
  );

  for (const pluginId of result.plugin_ids) {
    console.log(pluginId);
  }
  ```

  ```csharp C#
  AnthropicClient client = new();

  var result = await client.Beta.Organization.ClaudeTag.Bundles.Plugins.Retrieve(
      "capp_011CZkZjLP1cWxj5EtMmdgbq"
  );

  foreach (var pluginId in result.PluginIds)
  {
      Console.WriteLine(pluginId);
  }
  ```

  ```go Go
  client := anthropic.NewClient()

  result, err := client.Beta.Organization.ClaudeTag.Bundles.Plugins.Get(
  	context.Background(),
  	"capp_011CZkZjLP1cWxj5EtMmdgbq",
  	anthropic.BetaOrganizationClaudeTagBundlePluginGetParams{},
  )
  if err != nil {
  	log.Fatal(err)
  }

  for _, pluginID := range result.PluginIDs {
  	fmt.Println(pluginID)
  }
  ```

  ```java Java
  AnthropicClient client = AnthropicOkHttpClient.fromEnv();

  var result = client.beta().organization().claudeTag().bundles().plugins()
      .retrieve("capp_011CZkZjLP1cWxj5EtMmdgbq");

  result.pluginIds().forEach(IO::println);
  ```

  ```php PHP
  $client = new Client();

  $result = $client->beta->organization->claudeTag->bundles->plugins->retrieve(
      bundleID: 'capp_011CZkZjLP1cWxj5EtMmdgbq',
  );

  foreach ($result->pluginIDs as $pluginID) {
      echo "{$pluginID}\n";
  }
  ```

  ```ruby Ruby
  client = Anthropic::Client.new

  bundle_id = "capp_011CZkZjLP1cWxj5EtMmdgbq"
  result = client.beta.organization.claude_tag.bundles.plugins.retrieve(bundle_id)

  puts result.plugin_ids
  ```

  ```rust Rust
  // cargo add anthropic --features admin
  let client = Client::from_env()?;

  let result = client
      .beta()
      .organization()
      .claude_tag()
      .bundles()
      .plugins()
      .retrieve("capp_011CZkZjLP1cWxj5EtMmdgbq")
      .await?;

  for plugin_id in result.plugin_ids {
      println!("{plugin_id}");
  }
  ```
</CodeGroup>

The JSON response lists each plugin’s ID in `plugin_ids`:

```json Response
{
  "type": "bundle_plugins",
  "bundle_id": "capp_011CZkZjLP1cWxj5EtMmdgbq",
  "plugin_ids": ["plugin_01Hq3vX8kZcN2mB7pR4tY9wL"]
}
```

The list can hold [plugins that don’t load](https://platform.claude.com/docs/en/manage-claude/claude-tag-api/bundle-rules-and-limits#plugin-reads), such as deleted ones.

## Find plugin IDs

To add a plugin, you need its ID, which starts with `plugin_`. Where you find it depends on who published the plugin:

* **Your organization:** [List plugins](https://platform.claude.com/docs/en/manage-claude/plugins-api#list-plugins) with the Plugins API, filtered by `owner_type=organization`, and take each plugin’s `id`.
* **Anthropic:** The Plugins API doesn’t list these plugins. [Read the plugins](https://platform.claude.com/docs/en/manage-claude/claude-tag-bundle-plugins#read) of a Bundle that should run the plugin, and then add it to that Bundle in claude.ai. Read them again to find the new ID, which also works with other Bundles.

The API refuses to add a plugin that doesn’t meet the [conditions for adding plugins](https://platform.claude.com/docs/en/manage-claude/claude-tag-api/bundle-rules-and-limits#plugins-you-can-add).

## Add or remove a plugin

An update replaces the Bundle’s whole list of plugins. It also has these effects:

* **Added plugins run code:** Their hooks and MCP servers run in the sessions that use the Bundle.
* **Work can be interrupted:** An update can end a running session in a channel that uses the Bundle and start a new one in its place.
* **A removal can be hard to undo:** The API can’t add some [removed plugins](https://platform.claude.com/docs/en/manage-claude/claude-tag-api/bundle-rules-and-limits#removed-plugins) back, such as one that’s limited to a group of members. [Organizations with restricted changes](https://platform.claude.com/docs/en/manage-claude/claude-tag-api/bundle-rules-and-limits#restricted-organizations) might be unable to add any back.

<Warning>
  An update removes every plugin that you leave out, including one added in claude.ai after you read the list.
</Warning>

Send the full list from a fresh read with an ID added or left out. You can send back entries that don’t load. This request adds a second plugin to the list from the previous response:

<CodeGroup>
  ```bash cURL
  curl -X POST "https://api.anthropic.com/v1/organizations/claude_tag/bundles/capp_011CZkZjLP1cWxj5EtMmdgbq/plugins" \
    -H "content-type: application/json" \
    -H "x-api-key: $ANTHROPIC_API_KEY" \
    -H "anthropic-version: 2026-10-21" \
    -H "anthropic-beta: experimental-claude-tag-2026-10-21" \
    -d '{
      "plugin_ids": [
        "plugin_01Hq3vX8kZcN2mB7pR4tY9wL",
        "plugin_01Mr2wP7sU3aJ8vX5cY6nS9t"
      ]
    }'
  ```

  ```bash CLI
  ant beta:organization:claude-tag:bundles:plugins update \
    --bundle-id capp_011CZkZjLP1cWxj5EtMmdgbq \
    --plugin-id plugin_01Hq3vX8kZcN2mB7pR4tY9wL \
    --plugin-id plugin_01Mr2wP7sU3aJ8vX5cY6nS9t
  ```

  ```python Python
  client = anthropic.Anthropic()

  result = client.beta.organization.claude_tag.bundles.plugins.update(
      "capp_011CZkZjLP1cWxj5EtMmdgbq",
      plugin_ids=["plugin_01Hq3vX8kZcN2mB7pR4tY9wL", "plugin_01Mr2wP7sU3aJ8vX5cY6nS9t"],
  )

  for plugin_id in result.plugin_ids:
      print(plugin_id)
  ```

  ```typescript TypeScript
  const client = new Anthropic();

  const result = await client.beta.organization.claudeTag.bundles.plugins.update(
    "capp_011CZkZjLP1cWxj5EtMmdgbq",
    { plugin_ids: ["plugin_01Hq3vX8kZcN2mB7pR4tY9wL", "plugin_01Mr2wP7sU3aJ8vX5cY6nS9t"] }
  );

  for (const pluginId of result.plugin_ids) {
    console.log(pluginId);
  }
  ```

  ```csharp C#
  AnthropicClient client = new();

  var result = await client.Beta.Organization.ClaudeTag.Bundles.Plugins.Update(
      "capp_011CZkZjLP1cWxj5EtMmdgbq",
      new() { PluginIds = ["plugin_01Hq3vX8kZcN2mB7pR4tY9wL", "plugin_01Mr2wP7sU3aJ8vX5cY6nS9t"] }
  );

  foreach (var pluginId in result.PluginIds)
  {
      Console.WriteLine(pluginId);
  }
  ```

  ```go Go
  client := anthropic.NewClient()

  result, err := client.Beta.Organization.ClaudeTag.Bundles.Plugins.Update(
  	context.Background(),
  	"capp_011CZkZjLP1cWxj5EtMmdgbq",
  	anthropic.BetaOrganizationClaudeTagBundlePluginUpdateParams{
  		// To clear the list, use []string{}. A nil slice is left out, which changes nothing.
  		PluginIDs: []string{"plugin_01Hq3vX8kZcN2mB7pR4tY9wL", "plugin_01Mr2wP7sU3aJ8vX5cY6nS9t"},
  	},
  )
  if err != nil {
  	log.Fatal(err)
  }

  for _, pluginID := range result.PluginIDs {
  	fmt.Println(pluginID)
  }
  ```

  ```java Java
  import com.anthropic.models.beta.organization.claudetag.bundles.plugins.PluginUpdateParams;

  void main() {
      AnthropicClient client = AnthropicOkHttpClient.fromEnv();

      var params = PluginUpdateParams.builder()
          .pluginIds(List.of("plugin_01Hq3vX8kZcN2mB7pR4tY9wL", "plugin_01Mr2wP7sU3aJ8vX5cY6nS9t"))
          .build();
      var result = client.beta().organization().claudeTag().bundles().plugins()
          .update("capp_011CZkZjLP1cWxj5EtMmdgbq", params);

      result.pluginIds().forEach(IO::println);
  }
  ```

  ```php PHP
  $client = new Client();

  $result = $client->beta->organization->claudeTag->bundles->plugins->update(
      bundleID: 'capp_011CZkZjLP1cWxj5EtMmdgbq',
      pluginIDs: ['plugin_01Hq3vX8kZcN2mB7pR4tY9wL', 'plugin_01Mr2wP7sU3aJ8vX5cY6nS9t'],
  );

  foreach ($result->pluginIDs as $pluginID) {
      echo "{$pluginID}\n";
  }
  ```

  ```ruby Ruby
  client = Anthropic::Client.new

  bundle_id = "capp_011CZkZjLP1cWxj5EtMmdgbq"
  result = client.beta.organization.claude_tag.bundles.plugins.update(
    bundle_id,
    plugin_ids: ["plugin_01Hq3vX8kZcN2mB7pR4tY9wL", "plugin_01Mr2wP7sU3aJ8vX5cY6nS9t"]
  )

  puts result.plugin_ids
  ```

  ```rust Rust
  let client = Client::from_env()?;

  let params = PluginUpdateParams::new("capp_011CZkZjLP1cWxj5EtMmdgbq").plugin_ids([
      "plugin_01Hq3vX8kZcN2mB7pR4tY9wL",
      "plugin_01Mr2wP7sU3aJ8vX5cY6nS9t",
  ]);
  let result = client
      .beta()
      .organization()
      .claude_tag()
      .bundles()
      .plugins()
      .update(params)
      .await?;

  for plugin_id in result.plugin_ids {
      println!("{plugin_id}");
  }
  ```
</CodeGroup>

The response holds the new list:

```json Response
{
  "type": "bundle_plugins",
  "bundle_id": "capp_011CZkZjLP1cWxj5EtMmdgbq",
  "plugin_ids": ["plugin_01Hq3vX8kZcN2mB7pR4tY9wL", "plugin_01Mr2wP7sU3aJ8vX5cY6nS9t"]
}
```

An empty list removes every plugin, and the [rules for plugin updates](https://platform.claude.com/docs/en/manage-claude/claude-tag-api/bundle-rules-and-limits#plugin-updates) show how to send one.

If a request fails, find the fix in [Claude Tag API troubleshooting](https://platform.claude.com/docs/en/manage-claude/claude-tag-api/troubleshooting).

## Stop a plugin from loading

A plugin in a Bundle can keep loading even if its [installation settings](https://platform.claude.com/docs/en/manage-claude/plugins-api#installation-settings) make it `not_available` or limit it to a group of members.

These steps remove the plugin everywhere it was added, although a session that’s already running might keep it:

1. Remove the plugin from any list that your pipeline sends, so it isn’t added back.

2. [List your Bundles](https://platform.claude.com/docs/en/manage-claude/claude-tag-api/bundles#list-bundles) and read each one’s plugins. Note which Bundles hold the plugin.

3. [Remove the plugin](https://platform.claude.com/docs/en/manage-claude/claude-tag-bundle-plugins#replace) from each of those Bundles.

4. If the API refuses one of the [Bundles that it can’t change](https://platform.claude.com/docs/en/manage-claude/claude-tag-api/bundle-rules-and-limits#claude-ai-only), remove the plugin from that Bundle in claude.ai.

5. In claude.ai, remove it from the other [places where plugins are attached](https://claude.com/docs/claude-tag/admins/add-connections#attach-plugins), which step 2 can miss. They include these:

   * All of Slack
   * A Slack workspace
   * A Slack channel where an admin or a member added it

## Considerations

Plan for the following:

* **A key can add code to sessions:** The `write:claude_tag` scope alone is enough to add a plugin, so limit who holds such a key.
* **Some organizations can’t add plugins:** [Organizations with restricted changes](https://platform.claude.com/docs/en/manage-claude/claude-tag-api/bundle-rules-and-limits#restricted-organizations) include ones that store data outside the US.

## Reference

<CardGroup cols={2}>
  <Card title="Bundle plugins endpoints" icon="code-brackets" href="https://platform.claude.com/docs/en/api/beta/organization/claude_tag/bundles/plugins">
    Get and update a Bundle’s plugins
  </Card>

  <Card title="Claude Tag Bundle rules and limits" icon="stack" href="https://platform.claude.com/docs/en/manage-claude/claude-tag-api/bundle-rules-and-limits">
    Look up which plugins you can add, entry rules, and limits
  </Card>

  <Card title="Claude Tag Activity Feed events" icon="clock" href="https://platform.claude.com/docs/en/manage-claude/claude-tag-api/activity-feed-events">
    Look up the event that a plugin change records
  </Card>
</CardGroup>