---
title: Send an end customer a link to the Verification Portal
url: https://platform.claude.com/docs/en/manage-claude/user-profiles-verification-portal
description: Send an end customer a Verification Portal link so a program they're approved for, such as the Cyber Verification Program, can apply through your platform.
---

Anthropic runs programs that give approved organizations more access. For example, the [Cyber Verification Program](https://support.claude.com/en/articles/14604842) lets vetted security teams work with reduced cyber safeguards. An end customer can use a program through your platform if their own organization is approved. You create an enrollment link for their user profile and give it to them. They then link the user profile to their own Anthropic organization in the Verification Portal, where organizations apply to programs. On some cloud platforms, you also have to [link your cloud accounts](https://platform.claude.com/docs/en/manage-claude/user-profiles-verification-portal#link-an-aws-account-or-google-cloud-project).

[User profiles](https://platform.claude.com/docs/en/manage-claude/user-profiles) let Anthropic tell each end customer’s traffic apart from your own and from your other end customers’ traffic. A restriction or a ban can then apply to one user profile. You send a user profile’s ID on every request you make for its end customer. The user profile must exist before you can create a link for it. To create one, see [Create user profiles and attribute requests](https://platform.claude.com/docs/en/manage-claude/user-profiles/attribute-requests).

You can skip creating an enrollment link if none of your end customers needs an Anthropic program through your platform. You can also skip it if creating enrollment links isn’t enabled for your organization.

If Anthropic told you that your end customers apply for zero data retention (ZDR) from this link, start at [Let end customers apply for zero data retention](https://platform.claude.com/docs/en/manage-claude/user-profiles/end-customer-applications). ZDR has its own conditions and status field.

## Create the link

To create an enrollment link for a user profile, call [`POST /v1/user_profiles/{id}/action_urls`](https://platform.claude.com/docs/en/api/user_profiles/action_urls/create) with the user profile’s ID in the path. In the request body, set `action.type` to `enroll_end_user`.

<CodeGroup>
  ```bash cURL
  curl https://api.anthropic.com/v1/user_profiles/uprof_011CZkZCu8hGbp5mYRQgUmz9/action_urls \
    -H "x-api-key: $ANTHROPIC_API_KEY" \
    -H "anthropic-version: 2026-10-21" \
    -H "content-type: application/json" \
    -d '{"action": {"type": "enroll_end_user"}}'
  ```

  ```bash CLI
  ant user-profiles:action-urls create \
    --user-profile-id uprof_011CZkZCu8hGbp5mYRQgUmz9 \
    --action '{type: enroll_end_user}'
  ```

  ```python Python
  client = anthropic.Anthropic()

  action_url = client.user_profiles.action_urls.create(
      "uprof_011CZkZCu8hGbp5mYRQgUmz9",
      action={"type": "enroll_end_user"},
  )

  print(action_url.url)
  ```

  ```typescript TypeScript
  const client = new Anthropic();

  const actionURL = await client.userProfiles.actionURLs.create(
    "uprof_011CZkZCu8hGbp5mYRQgUmz9",
    { action: { type: "enroll_end_user" } }
  );

  console.log(actionURL.url);
  ```

  ```csharp C#
  using Anthropic.Models.UserProfiles.ActionUrls;

  AnthropicClient client = new();

  var actionUrl = await client.UserProfiles.ActionUrls.Create(
      "uprof_011CZkZCu8hGbp5mYRQgUmz9",
      new() { Action = new UserProfileEnrollEndUserAction() }
  );

  Console.WriteLine(actionUrl.Url);
  ```

  ```go Go
  client := anthropic.NewClient()

  actionURL, err := client.UserProfiles.ActionURLs.New(
  	context.Background(),
  	"uprof_011CZkZCu8hGbp5mYRQgUmz9",
  	anthropic.UserProfileActionURLNewParams{
  		Action: anthropic.UserProfileActionUnionParam{
  			OfEnrollEndUser: &anthropic.UserProfileEnrollEndUserActionParam{},
  		},
  	},
  )
  if err != nil {
  	log.Fatal(err)
  }

  fmt.Println(actionURL.URL)
  ```

  ```java Java
  import com.anthropic.models.userprofiles.actionurls.ActionUrlCreateParams;
  import com.anthropic.models.userprofiles.actionurls.UserProfileEnrollEndUserAction;

  void main() {
      AnthropicClient client = AnthropicOkHttpClient.fromEnv();

      var params = ActionUrlCreateParams.builder()
          .userProfileId("uprof_011CZkZCu8hGbp5mYRQgUmz9")
          .action(UserProfileEnrollEndUserAction.builder().build())
          .build();
      var actionUrl = client.userProfiles().actionUrls().create(params);

      IO.println(actionUrl.url());
  }
  ```

  ```php PHP
  $client = new Client();

  $actionURL = $client->userProfiles->actionURLs->create(
      'uprof_011CZkZCu8hGbp5mYRQgUmz9',
      action: ['type' => 'enroll_end_user'],
  );

  echo $actionURL->url, PHP_EOL;
  ```

  ```ruby Ruby
  client = Anthropic::Client.new

  action_url = client.user_profiles.action_urls.create(
    "uprof_011CZkZCu8hGbp5mYRQgUmz9",
    action: { type: :enroll_end_user }
  )

  puts action_url.url
  ```

  ```rust Rust
  use anthropic::{
      Client,
      types::user_profiles::action_urls::{ActionUrlCreateParams, UserProfileAction},
  };

  #[tokio::main]
  async fn main() -> anthropic::Result<()> {
      let client = Client::from_env()?;

      let params = ActionUrlCreateParams::builder()
          .user_profile_id("uprof_011CZkZCu8hGbp5mYRQgUmz9")
          .action(UserProfileAction::enroll_end_user())
          .build();
      let action_url = client.user_profiles().action_urls().create(params).await?;

      println!("{}", action_url.url);
      Ok(())
  }
  ```
</CodeGroup>

The response contains the link and the time it stops working:

```json
{
  "type": "user_profile_action_url",
  "url": "https://portal.anthropic.com/enroll?enrollment_token=...",
  "expires_at": "2026-03-15T11:00:00Z"
}
```

The link works until the time in `expires_at`, about an hour after you create it. Create it when the end customer asks for it, such as when they click a button in your product. Don’t create it ahead of time and send it in an email they might read later. They can open the link more than once until it expires. If it has expired, create a new one: each call returns a fresh link. Creating a new link doesn’t cancel earlier ones.

Anyone who has the link can use it until it expires, so give it only to the end customer it’s for. Send it to an admin or owner of the end customer’s Anthropic organization, because only an admin or owner can link a user profile. Don’t parse the URL or build one yourself. Its format can change.

The call returns a `404` if creating enrollment links isn’t enabled for your organization. That’s the same status as for a user profile ID it can’t find, so check the ID first.

If you’re using Claude Platform on AWS, create the link with `POST /v1/user_profiles/{id}/enrollment_url` instead, and send the `anthropic-beta: user-profiles-2026-08-18` header. That request takes no body, and the response has the same `url` and `expires_at` fields. In the SDK and the CLI, that call is in the beta namespace: `client.beta.user_profiles.create_enrollment_url()` (typescript: `client.beta.userProfiles.createEnrollmentURL()`; csharp: `client.Beta.UserProfiles.CreateEnrollmentUrl()`; go: `client.Beta.UserProfiles.NewEnrollmentURL()`; java: `client.beta().userProfiles().createEnrollmentUrl()`; php: `$client->beta->userProfiles->createEnrollmentURL()`; cli: `ant beta:user-profiles create-enrollment-url`; rust: `client.beta().user_profiles().create_enrollment_url()`).

If you use a Microsoft Foundry deployment hosted on Anthropic, create the link from the Claude API organization that created the user profile. `POST /v1/user_profiles/{id}/action_urls` is not available on Microsoft Foundry.

## What the end customer sees

The link opens Anthropic’s Verification Portal at `portal.anthropic.com`. After the end customer logs in, the portal shows them the name of your Anthropic organization and the user profile’s ID.

<Steps>
  <Step title="Log in">
    The end customer logs in with an Anthropic account. If they don’t already have one for the Claude Console or claude.ai, they create one at this step. The portal keeps its own login session, separate from the Claude Console and claude.ai. If they belong to more than one organization, they pick the one to link.

    <Frame caption="Before logging in, the end customer sees why they were sent to the portal.">
      ![Verification Portal card titled Link your account to apply for trusted access, with a Continue to log in button.](https://platform.claude.com/docs/images/user-profiles/portal-log-in.png)
    </Frame>
  </Step>

  <Step title="Link the user profile">
    The portal shows a card titled **Link your partner profile**. It names your platform, the user profile’s ID, the end customer’s organization, and when the invitation expires. The end customer selects **Link profile** to accept or **Skip for now** to continue to the portal without linking.

    <Frame caption="The end customer confirms which organization the user profile links to.">
      ![Verification Portal card titled Link your partner profile, with the partner, profile ID, organization, and expiry shown.](https://platform.claude.com/docs/images/user-profiles/portal-link-profile.png)
    </Frame>

    Only an admin or owner of the organization can link a user profile. Anyone else sees **Admin access needed** and can’t link it. They can switch to an organization where they are an admin or owner. Otherwise, tell the end customer that an admin or owner of their Anthropic organization has to open the link.
  </Step>

  <Step title="See the confirmation">
    The portal confirms with **Profile linked**. The end customer stays in the portal, where they can view the programs available to their organization and apply for them.

    <Frame caption="After linking, the end customer stays in the portal.">
      ![Verification Portal confirmation titled Profile linked, with View programs and View linked accounts buttons.](https://platform.claude.com/docs/images/user-profiles/portal-profile-linked.png)
    </Frame>
  </Step>
</Steps>

If the link expires before an admin or owner opens it and logs in, the portal shows **This invitation has expired**. It also tells them to ask you for a new one.

A user profile links to one organization. If it’s already linked to a different one, the portal says **This partner profile is already linked to a different organization** and doesn’t link it. An admin or owner of the organization it’s linked to can unlink it under **Linked accounts** in the portal. After that, create a new link and send it to the end customer.

## After the end customer links the user profile

The portal doesn’t send the end customer back to your product, and Anthropic doesn’t tell you that the user profile was linked. Tell the end customer in your own interface to return when they have finished.

Linking doesn’t approve anything by itself. It connects the user profile to the end customer’s organization. Programs the organization is approved for then apply to requests that carry the user profile’s ID. The exception is Cyber Verification Program access levels. The end customer turns them on for each linked user profile on the program’s page in the portal. A level applies only where Anthropic allows it for your platform. The user profile has no field that says it is linked.

To see which programs apply to a user profile, [retrieve the user profile](https://platform.claude.com/docs/en/api/user_profiles/retrieve) and read `programs` (csharp, go: `Programs`). It has a key for each program, such as `cyber` (csharp, go: `Cyber`) or `efs` (csharp, go: `Efs`) (Enterprise Frontier Safeguards), and every user profile has every key. Each key’s value is one of the following:

* `null`: Anthropic has no status to report for that program. Every key is `null` if Anthropic hasn’t enabled programs for your organization.
* An object: Its `status` is `active` when the program applies to the user profile, otherwise `pending` or `rejected`.

Before you give zero data retention to an end customer who applied for it, [check that their data retention exemption is `active`](https://platform.claude.com/docs/en/manage-claude/user-profiles/end-customer-applications#check-approval).

The end customer can see the linked user profile under **Linked accounts** in the portal.

## Link an AWS account or Google Cloud project

If you send user profile IDs to Claude Models on Google Cloud (Google managed) or Amazon Bedrock, you have to link your cloud accounts too. If an account or project isn’t linked, Anthropic can’t tie the user profile IDs on its requests to your user profiles. The [programs that apply to a user profile](https://platform.claude.com/docs/en/manage-claude/user-profiles-verification-portal#after-the-end-customer-links-the-profile) don’t take effect on those requests.

Link each account or project that sends requests with user profile IDs. Keep your own usage in a separate account or project, which you don’t need to link.

<Warning>
  You can’t unlink an account or project yourself, and linking can change its access:

  * It can end access that Anthropic already gave it, such as a data retention exemption.
  * On Claude Models on Google Cloud (Google managed), it can give every end customer in the project ZDR once your company accepts ZDR terms: see [Keep ZDR off a Google Cloud project](https://platform.claude.com/docs/en/manage-claude/user-profiles/check-eligibility#keep-zdr-off-a-google-cloud-project).
</Warning>

Link only to the organization that creates your user profiles. If the account or project already has access of its own, ask your Anthropic account team before you link it. If you want [Enterprise Frontier Safeguards](https://platform.claude.com/docs/en/manage-claude/enterprise-frontier-safeguards/overview) or ZDR for an AWS account, always start its link from AWS instead, and ask your account team how.

Linking an account or project has these steps:

<Steps>
  <Step title="Start the link">
    Have an admin or owner of the organization that creates your user profiles go to **Linked accounts** in Anthropic’s Verification Portal at `portal.anthropic.com`. Then, they start linking the account or project.

    If that organization is on Claude Platform on AWS, they open the portal from the Claude Console instead. They [sign in from AWS](https://platform.claude.com/docs/en/build-with-claude/claude-platform-on-aws#signing-in) with the **Admin** role and click **Open Verification Portal** on the [Grants or Programs](https://platform.claude.com/settings/grants) page.
  </Step>

  <Step title="Follow the portal’s instructions">
    Have someone who can manage IAM in the AWS account or Google Cloud project follow the instructions that the portal provides.
  </Step>

  <Step title="Complete the verification">
    Have the person who started the link return to the portal. It might ask what the account or project is used for. Changing the answer later might require [Anthropic support](https://support.claude.com/en/articles/9015913-how-to-get-support). If the account or project serves end customers, they select **Customer use**.
  </Step>

  <Step title="Check the link">
    The link is complete when the portal shows the account or project as **Linked**.
  </Step>
</Steps>

## Next steps

For each field that a retrieved user profile contains, see the [Retrieve a user profile](https://platform.claude.com/docs/en/api/user_profiles/retrieve) reference.

To create user profiles and send their IDs on your requests, see [Create user profiles and attribute requests](https://platform.claude.com/docs/en/manage-claude/user-profiles/attribute-requests). To keep them current, see [Manage user profiles](https://platform.claude.com/docs/en/manage-claude/user-profiles/manage-profiles). On a cloud platform, see [Use user profiles on a cloud platform](https://platform.claude.com/docs/en/manage-claude/user-profiles/platforms).