---
title: Analytics APIs
url: https://platform.claude.com/docs/en/manage-claude/analytics-api
description: Understand which analytics API and API key your organization needs, then provision access to Claude Code productivity metrics or Claude Enterprise engagement and adoption data.
---

Anthropic provides two product analytics APIs, and which one you use depends on which Claude product your organization manages:

* The **Claude Code Analytics API** reports daily Claude Code productivity metrics for organizations that use the Claude Platform. It is part of the [Admin API](https://platform.claude.com/docs/en/manage-claude/admin-api) and uses a Console Admin API key.
* The **Claude Enterprise Analytics API** reports organization-wide engagement, adoption, and cost data across Claude products (chat, projects, Claude Code, and more) for Claude Enterprise organizations. It uses an Analytics API key created in claude.ai.

The two APIs use different key types, created in different places by different roles. This page describes which API fits your organization and how to create the right key.

## Which API do you need?

| API | Key type | Created in | Who can create it | What it covers |
| ----- | ----- | ----- | ----- | ----- |
| **Claude Code Analytics API** | Console Admin API key | [Admin keys](https://platform.claude.com/keys/admin-keys) page in the Claude Console | Organization admin | Daily Claude Code metrics for each user: sessions, lines of code, commits, pull requests, tool acceptance, and estimated cost by model |
| **Claude Enterprise Analytics API** | Analytics API key | [API settings](https://claude.ai/admin-settings/api-access) page in claude.ai (**API** under **Organization settings**) | Primary owner | Organization-wide engagement and adoption (user activity, active-user summaries, project, skill, and connector usage), plus cost and usage reports |

The two key types differ in what they can call:

* A **Console Admin API key** (`sk-ant-admin01-...`) cannot call the Claude Enterprise Analytics API.
* An **Analytics API key** is an Enterprise Admin API key, created in claude.ai, with the `read:analytics` scope. Besides the Claude Enterprise Analytics API, it works with the [Usage and Cost Analytics API](https://platform.claude.com/docs/en/manage-claude/usage-cost-analytics-api). To call Admin API endpoints, such as those for members and invites, an Enterprise Admin API key needs other scopes. See the [Enterprise Admin API key scopes](https://platform.claude.com/docs/en/manage-claude/enterprise-admin-api-key-scopes) page.

The Claude Code Analytics API and the Claude Enterprise Analytics API both appear under the [Admin API reference](https://platform.claude.com/docs/en/api/beta/organization), but they are separate APIs. If your organization uses both the Claude Platform and Claude Enterprise, you can provision both keys and use each API for its own data.

<Note>
  Looking for token usage and cost data rather than product analytics? See the [Usage and Cost Analytics API](https://platform.claude.com/docs/en/manage-claude/usage-cost-analytics-api), which serves both Claude Console and Claude Enterprise organizations.
</Note>

If you want to view engagement and adoption data in the product rather than programmatically, use the [Analytics dashboard](https://claude.ai/analytics/activity) in claude.ai. For governance and auditing use cases (individual user actions, raw activity events, conversation content), see the [Compliance API](https://platform.claude.com/docs/en/manage-claude/compliance-api).

## Get access to the Claude Code Analytics API

The Claude Code Analytics API is free for Claude Console organizations on the Claude API. Your organization needs [access to the Admin API](https://platform.claude.com/docs/en/manage-claude/admin-api#availability), and an organization admin creates the key.

<Steps>
  <Step title="Create a Console Admin API key">
    Follow the steps in [Create a key for a Claude Console organization](https://platform.claude.com/docs/en/manage-claude/admin-api-keys#create-a-key-for-a-claude-console-organization) on the Admin API keys and tokens page.
  </Step>

  <Step title="Call the API">
    Pass the key in the `x-api-key` header:

    ```bash
    curl "https://api.anthropic.com/v1/organizations/usage_report/claude_code?starting_at=2025-09-08" \
      -H "anthropic-version: 2026-10-21" \
      -H "x-api-key: $ANTHROPIC_ADMIN_KEY"
    ```
  </Step>
</Steps>

For the available metrics, request parameters, and response schema, see the [Claude Code Analytics API](https://platform.claude.com/docs/en/manage-claude/claude-code-analytics-api) guide and the [API reference](https://platform.claude.com/docs/en/api/beta/organization/usage_report/retrieve_claude_code).

## Get access to the Claude Enterprise Analytics API

The Claude Enterprise Analytics API is available to Claude Enterprise organizations. Engagement and adoption data is available on all Enterprise plans. The cost and usage endpoints apply to usage-based Enterprise plans; for seat-based Enterprise plans, they reflect usage credits only.

<Steps>
  <Step title="Sign in as the primary owner">
    Only the primary owner of the organization can turn on the Analytics API and create Analytics API keys.
  </Step>

  <Step title="Turn on the Analytics API and create a key">
    Go to the [API settings](https://claude.ai/admin-settings/api-access) page in claude.ai (**API** under **Organization settings**) and turn on the **Analytics API** toggle. Then, in the **Keys** section, click **Create key**, name the key, select the `read:analytics` scope, and click **Create**. Copy the displayed secret and store it in your secrets manager.
  </Step>

  <Step title="Call the API">
    In a cURL request, pass the key in the `x-api-key` header and include the `anthropic-version` header ([API versions](https://platform.claude.com/docs/en/api/versioning)). Endpoints live under `https://api.anthropic.com/v1/organizations/analytics/`. For request examples, parameters, and response schemas, see the [Claude Enterprise Analytics API reference](https://platform.claude.com/docs/en/api/beta/organization/analytics).
  </Step>
</Steps>

The Claude Enterprise Analytics API provides:

* **User activity:** per-user daily metrics across chat (conversations, messages, projects, files, artifacts), Claude Code (sessions, commits, pull requests, lines of code, tool actions), Chat and Cowork unified (chat activity and Cowork sessions), and other Claude products
* **Activity summaries:** organization-level daily, weekly, and monthly active users, seat counts, and pending invites
* **Project, skill, and connector usage:** adoption breakdowns for classic projects, the new projects experience, skills, and connectors
* **Cost and usage reports:** per-user and organization-level token usage and cost over time (usage-based Enterprise plans)

<Note>
  The cost and usage report endpoints under `/v1/organizations/analytics/` (`usage_report`, `cost_report`, `user_usage_report`, and `user_cost_report`) are legacy and remain supported. For new integrations, use the [Usage and Cost Analytics API](https://platform.claude.com/docs/en/manage-claude/usage-cost-analytics-api). To move an existing integration, see [Migrate from the Claude Enterprise usage and cost reports](https://platform.claude.com/docs/en/manage-claude/usage-cost-analytics-api#migrate-from-enterprise-analytics-reports). The other Claude Enterprise Analytics API endpoints are not legacy.
</Note>

For endpoint details, parameters, and response schemas, see the [Claude Enterprise Analytics API reference](https://platform.claude.com/docs/en/api/beta/organization/analytics). The following sections cover data freshness, metric definitions, and operational guidance that apply across those endpoints.

## Data availability and freshness

Claude Enterprise Analytics API data is available for dates on or after January 1, 2026.

**Engagement and adoption endpoints** (user activity, summaries, projects, skills, connectors) return a per-day snapshot for the date you specify. Data for a given day is typically available by about 13:00–13:30 UTC the following day (a 1-day lag). Until then, the most recent available day is usually 2 days before the current UTC date. Data arrives later on days when an upstream data pipeline runs late, and exact freshness varies by query. Rather than assuming a fixed time, check the error response: requesting a date that is not yet available returns a 400 error naming the most recent available day. If data is not available well past the typical lag, it usually indicates a data pipeline failure on Anthropic’s side; contact support if the gap persists.

**Cost and usage endpoints** follow a different freshness model. Data is typically available within 4 hours of the underlying usage but might take up to 24 hours. Values can change later, and there’s no fixed date after which a month’s values are final. See [Data freshness](https://platform.claude.com/docs/en/manage-claude/usage-cost-analytics-api#data-freshness).

<Note>
  Cost and usage responses include a `data_refreshed_at` timestamp. If you omit `ending_at`, it defaults to the earlier of the current time and 31 days after `starting_at`. That range can run past `data_refreshed_at`, and data after that time is incomplete. Earlier data might be too.
</Note>

## How metrics are defined

**Active users.** A user counts as active for a day if any of the following is true:

* They sent at least one chat message in Claude.
* They had at least one Claude Code session (local or remote) associated with your Claude Enterprise organization that included tool use or git activity.
* They had at least one Cowork session with tool use or message activity.

**Chat and Cowork unified.** Chat and Cowork unified brings Cowork’s features into claude.ai chat. Most activity in Chat and Cowork unified is reported under the `chat_cowork_unified` product value, not `chat` or `cowork`.

In user activity and in skill, connector, and plugin usage, this usage appears in the `chat_cowork_unified_metrics` object. In activity summaries, it is counted in `chat_cowork_unified_daily_active_user_count`, `chat_cowork_unified_weekly_active_user_count`, and `chat_cowork_unified_monthly_active_user_count`.

When a user starts using Chat and Cowork unified, their usage moves out of your chat and Cowork figures and into the Chat and Cowork unified figures. Usage from days before a user starts using Chat and Cowork unified stays under chat or Cowork. Organization-wide figures, such as total token usage, total cost, and overall active user counts, do not change. Cost and usage reports filtered by product leave Chat and Cowork unified usage out unless `products[]` includes `chat_cowork_unified`.

Some activity from users of Chat and Cowork unified, such as voice mode, can still be reported under chat or Cowork. A user’s activity can also be split between products on the day they start using Chat and Cowork unified. The same is true on the day it is turned off for them. How the activity splits is not guaranteed.

A user can appear in both the chat or Cowork counts and the Chat and Cowork unified counts. This can occur on a day when they use Chat and Cowork unified and some of their activity is still reported under chat or Cowork. Weekly and monthly counts can include them in both when the window has activity of both kinds, even on different days. For example, the window might cover days before and after they started using Chat and Cowork unified.

When you filter user activity by project, each day’s project activity is counted in one place only. The filter takes the IDs of classic projects only. An ID that starts with `chan_` returns a 400 error. If a user sent a chat message in Chat and Cowork unified that day, all their project activity is counted in `chat_cowork_unified_metrics.chat`. Otherwise, it is counted in `chat_metrics`.

**The new projects experience.** In the new projects experience, a project is one ongoing conversation in which Claude coordinates related work and starts a thread for each task. See [Let Claude coordinate ongoing work with Projects](https://code.claude.com/docs/en/claude-projects). These projects have their own endpoint, `/v1/organizations/analytics/projects`. The classic project usage endpoint, `/v1/organizations/analytics/apps/chat/projects`, reports classic projects only. A classic project bundles chats.

No project ID appears on both endpoints. To cover all of your organization’s project usage, call both. Usage in the new projects experience is not counted in your classic project figures, so those figures can drop as users start using it.

Upgrading a classic project archives it and creates a project in the new projects experience that has its own `chan_` ID. The upgraded project can then appear on both endpoints under two IDs, and no field links them. Its chats stay in the classic project.

On `/v1/organizations/analytics/projects`, `project_id` starts with `chan_` instead of `claude_proj_`, and `distinct_session_count` replaces `distinct_conversation_count`. Each row also has `project_status` (`active` or `archived`), which is `null` for a deleted project. `project_name` is `null` for a private project, a deleted project, or a project with no name. The endpoint takes the same query parameters as the classic project usage endpoint, and its `project_id` filter takes `chan_` IDs only.

**Per-product metric blocks.** Per-product metric objects (for example, Office Agent or Cowork metrics on a user-activity record) are always present on every record. Organizations without usage of that product see zero counts rather than a `null` object. The exception is Chat and Cowork unified: on deployments that do not offer it, its fields are left out of the response. Individual fields inside these objects can be `null`, which means the value is not available. For example, when you filter user activity by project, `distinct_skills_used_count` in `chat_metrics` is `null`. The [Claude Enterprise Analytics API reference](https://platform.claude.com/docs/en/api/beta/organization/analytics) shows which fields can be `null`.

**Connector names.** Connector names are normalized across sources. For example, `Atlassian MCP server`, `mcp-atlassian`, and `atlassian_MCP` all appear as `atlassian` in the connector usage endpoint.

## Working with the API

**Pagination cursors are bound to the query that issued them.** On the cost and usage endpoints, do not change query parameters mid-sequence: if you change `products[]`, `group_by[]`, `order_by`, the date range, or any filter and pass an old cursor, the request returns a 400 error. To change parameters, restart from the first page without a cursor.

**List parameters use bracket notation.** Repeat the parameter for each value, for example `products[]=chat&products[]=claude_code`.

**Amount fields are decimal strings in cents.** Currency amounts are returned as decimal strings such as `"41280.000000"` (which represents $412.80 USD). To convert to dollars, parse as a decimal and divide by 100. Avoid binary floating-point parsing for values that might exceed several million dollars.

**Some rows have no model.** When you group a cost or usage report by `model`, rows for usage or cost that isn’t attributed to a model have `model: null`. They can have `context_window: null` too. Examples are code execution and some flat fees. Before November 1, 2026 (UTC), some of these rows have `model: "no-model"` instead. Treat both values the same.

**Some rows have no product.** When you group a cost or usage report by `product`, rows for usage or cost that isn’t attributed to a known product have `product: null`. Some usage and cost from the most recent hours can be in these rows. That recent usage and cost also has no user, so `user_usage_report` and `user_cost_report` leave it out. A later data refresh assigns the product, and the user if there is one. When you request recent days again, replace your stored rows instead of merging them, so that you don’t count the same cost twice.

**Rate limits apply at the organization level**, not for each key, with a default of 60 requests per minute across all endpoints in this API. If that is not sufficient for your use case, contact your Anthropic account team to discuss adjusting the limit.

## Versioning

Send the `anthropic-version` header on every request; see [API versions](https://platform.claude.com/docs/en/api/versioning) for the available versions.

## Known limitations

### Claude Code through Amazon Bedrock

If your organization uses Claude Code through Amazon Bedrock, the Claude Enterprise Analytics API does not return Claude Code activity for that usage.

### Claude Code and Cowork with customer-managed encryption keys

If your organization uses [customer-managed encryption keys](https://platform.claude.com/docs/en/manage-claude/cmek), Anthropic leaves some details of Claude Code and Cowork use out of its usage analytics, to protect your data. As a result, do not use the following Claude Enterprise Analytics API numbers to measure how much your organization uses Claude Code or Cowork. They can be zero or lower than actual use:

* **Code changes:** In user activity, these fields in `claude_code_metrics.core_metrics` can be zero: `lines_of_code` (lines added and removed) and `commit_count`. The `pull_request_count` field can be lower than the real number of pull requests.
* **Skills started with a slash command:** If a user starts a skill in Claude Code or Cowork by typing a slash command, such as `/skill-name`, that use is not counted. This applies to skill usage, and to Cowork skill counts in user activity. Skills that Claude invokes without a slash command are still counted.

Connector numbers can also be low. See [Cowork connector calls in cloud sessions](https://platform.claude.com/docs/en/manage-claude/analytics-api#cowork-connector-calls-in-cloud-sessions).

For other analytics changes with customer-managed encryption keys, see [What CMEK covers on Claude Enterprise](https://platform.claude.com/docs/en/manage-claude/cmek-coverage-claude-enterprise#turned-off-or-changed).

### Cowork connector calls in cloud sessions

Some Cowork sessions run in the cloud in Anthropic-managed environments instead of on the user’s machine. `connectors_used_count` in [user activity](https://platform.claude.com/docs/en/api/beta/organization/analytics/users/list) counts the successful connector calls made in those cloud sessions. For dates before November 9, 2026, it leaves out most of them. This applies to `connectors_used_count` in both `cowork_metrics` and `chat_cowork_unified_metrics.sessions`.

Earlier dates are not restated. If your organization runs Cowork sessions in the cloud, these counts rise on November 9, 2026, with no change in use. As a result, do not compare totals from before and after that date. The count for the most recent available day can also be low until the next day’s data arrives.

For dates before December 14, 2026, the following numbers leave out most connector use in cloud sessions:

* **Distinct connectors:** In user activity, this applies to `distinct_connectors_used_count` in the same two objects. A user can have connector calls and zero distinct connectors on the same day.
* **Connector usage:** In [connector usage](https://platform.claude.com/docs/en/api/beta/organization/analytics/connectors/list), this applies to `distinct_user_count` and `unclassified_call_count` for each connector.

These dates are not restated. If your organization runs Cowork sessions in the cloud, these numbers can rise on December 14 with no change in use. `read_call_count` and `write_call_count` can fall, because some calls move to `unclassified_call_count`. Do not compare totals from before and after that date.

Some numbers can be low on any date:

* **Restricted organizations:** The numbers in the preceding list can be low if your organization uses [customer-managed encryption keys](https://platform.claude.com/docs/en/manage-claude/cmek). The same applies under some other data-handling restrictions. To check whether one applies to your organization, ask your Anthropic account team.
* **Session counts:** In connector usage, `distinct_session_connector_used_count` can leave out many cloud sessions. This applies to `cowork_metrics` and `chat_cowork_unified_metrics.sessions`.

## Next steps

<CardGroup cols={2}>
  <Card title="Claude Code Analytics API" href="https://platform.claude.com/docs/en/manage-claude/claude-code-analytics-api">
    Track Claude Code sessions, code changes, and tool usage with a Console Admin API key.
  </Card>

  <Card title="Usage and Cost Analytics API" href="https://platform.claude.com/docs/en/manage-claude/usage-cost-analytics-api">
    Track token usage and costs for your organization.
  </Card>

  <Card title="Claude Enterprise Analytics API reference" href="https://platform.claude.com/docs/en/api/beta/organization/analytics">
    Endpoint reference for engagement, adoption, and cost data.
  </Card>

  <Card title="Set up the Compliance API" href="https://platform.claude.com/docs/en/manage-claude/compliance-api-access">
    Audit and compliance data uses its own key types.
  </Card>
</CardGroup>