---
title: Claude Code Analytics API
url: https://platform.claude.com/docs/en/manage-claude/claude-code-analytics-api
description: Programmatically access your organization's Claude Code usage analytics and productivity metrics with the Claude Code Analytics Admin API.
---

<Tip>
  The Admin API isn’t available to organizations on the claude.ai Team plan, and an individual Claude Console account can’t create an Admin API key.
</Tip>

If your company has a Claude Console organization, you can use the Admin API with that organization; see the [Admin API keys and tokens](https://platform.claude.com/docs/en/manage-claude/admin-api-keys) page. An individual Console account must first set up an organization on the [Organization settings](https://platform.claude.com/settings/organization) page (`platform.claude.com/settings/organization`) in the Claude Console.

The Claude Code Analytics Admin API provides programmatic access to daily aggregated usage metrics for Claude Code users, allowing organizations to analyze developer productivity and build custom dashboards. This API provides more detail than the basic [Analytics dashboard](https://platform.claude.com/spending/claude-code) in the Claude Console, without the complexity of the OpenTelemetry integration.

This API allows you to better monitor, analyze, and optimize your Claude Code adoption:

* **Developer productivity analysis:** Track sessions, lines of code added/removed, commits, and pull requests created using Claude Code
* **Tool usage metrics:** Monitor acceptance and rejection rates for different Claude Code tools (Edit, MultiEdit, Write, NotebookEdit)
* **Cost analysis:** View estimated costs and token usage broken down by Claude model
* **Custom reporting:** Export data to build executive dashboards and reports for management teams
* **Usage justification:** Provide metrics to justify and expand Claude Code adoption internally

<Check>
  **Admin API credentials required.** These endpoints are part of the Admin API.
</Check>

Authenticate with a [Console Admin API key](https://platform.claude.com/docs/en/manage-claude/admin-api-keys) or an access token with the `org:admin` scope. You can also use a personal or service account key scoped to the organization. A personal or service account key has the permissions of its user or service account. Keys scoped to a single workspace, including workspace keys, don’t work. See [Admin API authentication](https://platform.claude.com/docs/en/manage-claude/admin-api#authentication).

<Note>
  The Claude Code Analytics API is available on the Claude API. If you’re using Claude Platform on AWS, view Claude Code usage on the **Usage** page in the Claude Console instead.
</Note>

<Note>
  **Claude Enterprise organizations:** Claude Code activity for claude.ai users is reported by the Claude Enterprise Analytics API, which uses an Analytics API key instead of an Admin API key. See [Analytics APIs](https://platform.claude.com/docs/en/manage-claude/analytics-api) to find which API and key type your organization needs.
</Note>

## Quick start

Get your organization’s Claude Code analytics for a specific day:

```bash cURL
curl "https://api.anthropic.com/v1/organizations/usage_report/claude_code?\
starting_at=2025-09-08&\
limit=20" \
  -H "anthropic-version: 2026-10-21" \
  -H "x-api-key: $ANTHROPIC_ADMIN_KEY"
```

<Tip>
  **Set a User-Agent header for integrations**

  If you’re building an integration, set your User-Agent header to help Anthropic understand usage patterns:

  ```text wrap
  User-Agent: YourApp/1.0.0 (https://example.com)
  ```
</Tip>

## Claude Code Analytics API

Track Claude Code usage, productivity metrics, and developer activity across your organization with the `/v1/organizations/usage_report/claude_code` endpoint.

### Key concepts

* **Daily aggregation:** Returns metrics for a single day specified by the `starting_at` parameter
* **Actor-level data:** An actor (a user or API key) can have several records for the specified day, one for each combination of `terminal_type`, `customer_type`, `subscription_type`, and `is_remote` values
* **Productivity metrics:** Track sessions, lines of code, commits, pull requests, and tool usage
* **Token and cost data:** Monitor usage and estimated costs broken down by Claude model
* **Cursor-based pagination:** Handle large datasets with stable pagination using opaque cursors
* **Data freshness:** Metrics are available with up to a 1-hour delay for consistency

For complete parameter details and response schemas, see the [Claude Code Analytics API reference](https://platform.claude.com/docs/en/api/beta/organization/usage_report/retrieve_claude_code).

### Basic examples

#### Get analytics for a specific day

```bash cURL
curl "https://api.anthropic.com/v1/organizations/usage_report/claude_code?\
starting_at=2025-09-08" \
  -H "anthropic-version: 2026-10-21" \
  -H "x-api-key: $ANTHROPIC_ADMIN_KEY"
```

#### Get analytics with pagination

```bash cURL
# First request
curl "https://api.anthropic.com/v1/organizations/usage_report/claude_code?\
starting_at=2025-09-08&\
limit=20" \
  -H "anthropic-version: 2026-10-21" \
  -H "x-api-key: $ANTHROPIC_ADMIN_KEY"

# Subsequent request using cursor from response
curl "https://api.anthropic.com/v1/organizations/usage_report/claude_code?\
starting_at=2025-09-08&\
page=page_MjAyNS0wNS0xNFQwMDowMDowMFo=" \
  -H "anthropic-version: 2026-10-21" \
  -H "x-api-key: $ANTHROPIC_ADMIN_KEY"
```

### Request parameters

| Parameter | Type | Required | Description |
| ----- | ----- | ----- | ----- |
| `starting_at` | string | Yes | UTC date in YYYY-MM-DD format; returns metrics for this single day only |
| `limit` | integer | No | Number of records per page (default: 20, max: 1000) |
| `page` | string | No | Opaque cursor token from previous response’s `next_page` field |

### Available metrics

Each response record contains the following metrics for one combination of dimension values. An actor can have several records for the same day. Add up an actor’s records to get its daily totals.

#### Dimensions

* **date:** Date in RFC 3339 format (UTC timestamp)
* **actor:** The user or API key that performed the Claude Code actions (either `user_actor` with `email_address` or `api_actor` with `api_key_name`)
* **organization\_id:** Organization UUID
* **customer\_type:** Type of customer account (`api` or `subscription`); records cover only usage authenticated against your Claude Console organization
* **terminal\_type:** Type of terminal or environment where Claude Code was used (for example, `vscode`, `iTerm.app`, `tmux`)
* **subscription\_type:** Subscription type reported with the usage (`enterprise` or `team`), or `null` if there is none
* **is\_remote:** Whether the usage came from remote Claude Code sessions (`true`) or local sessions (`false`)

#### Core metrics

* **num\_sessions:** Number of distinct Claude Code sessions initiated by this actor
* **lines\_of\_code.added:** Total number of lines of code added across all files by Claude Code
* **lines\_of\_code.removed:** Total number of lines of code removed across all files by Claude Code
* **commits\_by\_claude\_code:** Number of git commits created through Claude Code’s commit functionality
* **pull\_requests\_by\_claude\_code:** Number of pull requests created through Claude Code’s PR functionality

#### Tool action metrics

Breakdown of tool action acceptance and rejection rates by tool type:

* **edit\_tool.accepted/rejected:** Number of Edit tool proposals that the user accepted/rejected
* **multi\_edit\_tool.accepted/rejected:** Number of MultiEdit tool proposals that the user accepted/rejected
* **write\_tool.accepted/rejected:** Number of Write tool proposals that the user accepted/rejected
* **notebook\_edit\_tool.accepted/rejected:** Number of NotebookEdit tool proposals that the user accepted/rejected

#### Model breakdown

For each Claude model used:

* **model:** Claude model identifier (for example, `claude-opus-5`)
* **tokens.input/output:** Input and output token counts for this model
* **tokens.cache\_read/cache\_creation:** Cache-related token usage for this model
* **estimated\_cost.amount:** Estimated cost in cents USD for this model
* **estimated\_cost.currency:** Currency code for the cost amount (always `USD`)

### Response structure

The API returns data in the following format:

```json
{
  "data": [
    {
      "date": "2025-09-08T00:00:00Z",
      "actor": {
        "type": "user_actor",
        "email_address": "developer@example.com"
      },
      "organization_id": "dc9f6c26-b22c-4831-8d01-0446bada88f1",
      "customer_type": "api",
      "terminal_type": "vscode",
      "subscription_type": null,
      "is_remote": false,
      "core_metrics": {
        "num_sessions": 5,
        "lines_of_code": {
          "added": 1543,
          "removed": 892
        },
        "commits_by_claude_code": 12,
        "pull_requests_by_claude_code": 2
      },
      "tool_actions": {
        "edit_tool": {
          "accepted": 45,
          "rejected": 5
        },
        "multi_edit_tool": {
          "accepted": 12,
          "rejected": 2
        },
        "write_tool": {
          "accepted": 8,
          "rejected": 1
        },
        "notebook_edit_tool": {
          "accepted": 3,
          "rejected": 0
        }
      },
      "model_breakdown": [
        {
          "model": "claude-opus-5-6",
          "tokens": {
            "input": 100000,
            "output": 35000,
            "cache_read": 10000,
            "cache_creation": 5000
          },
          "estimated_cost": {
            "currency": "USD",
            "amount": 113
          }
        }
      ]
    }
  ],
  "has_more": false,
  "next_page": null
}
```

## Pagination

The API supports cursor-based pagination for organizations with large numbers of users:

1. Make your initial request with the optional `limit` parameter.
2. If `has_more` is `true` in the response, use the `next_page` value in your next request.
3. Continue until `has_more` is `false`.

The cursor encodes the position of the last record and ensures stable pagination even as new data arrives. Each pagination session maintains a consistent data boundary to ensure you don’t miss or duplicate records.

## Common use cases

* **Executive dashboards:** Create high-level reports showing Claude Code impact on development velocity
* **AI tool comparison:** Export metrics to compare Claude Code with other AI coding tools such as Copilot and Cursor
* **Developer productivity analysis:** Track individual and team productivity metrics over time
* **Cost tracking and allocation:** Monitor spending patterns and allocate costs by team or project
* **Adoption monitoring:** Identify which teams and users are getting the most value from Claude Code
* **ROI justification:** Provide concrete metrics to justify and expand Claude Code adoption internally

## Frequently asked questions

### How fresh is the analytics data?

Claude Code analytics data typically appears within 1 hour of user activity completion. To ensure consistent pagination results, only data older than 1 hour is included in responses.

### Can this API return real-time metrics?

No, this API provides daily aggregated metrics only. For real-time monitoring, consider using the [OpenTelemetry integration](https://code.claude.com/docs/en/monitoring-usage).

### How are users identified in the data?

Users are identified through the `actor` field in two ways:

* **`user_actor`:** Contains `email_address` for users who authenticate through OAuth (most common)
* **`api_actor`:** Contains `api_key_name` for users who authenticate with an API key

The `customer_type` field is either `api` or `subscription`. Every record, whichever value it has, describes usage authenticated against your Claude Console organization.

### Does this API include usage from Claude subscription plans?

No. When someone signs in to Claude Code with a Claude subscription plan, such as Pro, Max, Team, or Enterprise, their usage is attributed to their claude.ai organization, and this API doesn’t return it.

To track that usage, use one of these options:

* **Claude Enterprise Analytics API:** Reports Claude Code activity for Claude Enterprise organizations and isn’t available on other plans. See [Analytics APIs](https://platform.claude.com/docs/en/manage-claude/analytics-api).
* **Analytics dashboard in claude.ai:** Available on Team and Enterprise plans. See [Track team usage with analytics](https://code.claude.com/docs/en/analytics).
* **OpenTelemetry export:** Works on any plan. See [Monitoring usage with OpenTelemetry](https://code.claude.com/docs/en/monitoring-usage).

### What’s the data retention period?

Historical Claude Code analytics data is retained and accessible through the API. There is no specified deletion period for this data.

### Which Claude Code deployments are supported?

This API only tracks Claude Code usage on the Claude API.

### What does it cost to use this API?

Calls to the Claude Code Analytics API are free.

### How do you calculate tool acceptance rates?

Tool acceptance rate = `accepted / (accepted + rejected)` for each tool type. For example, if the edit tool shows 45 accepted and 5 rejected, the acceptance rate is 90 percent.

### What time zone is used for the date parameter?

All dates are in UTC. The `starting_at` parameter should be in YYYY-MM-DD format and represents UTC midnight for that day.

## See also

The Claude Code Analytics API helps you understand and optimize your team’s development workflow. Learn more about related features:

* [Admin API](https://platform.claude.com/docs/en/manage-claude/admin-api)
* [Admin API reference](https://platform.claude.com/docs/en/api/beta/organization)
* [Claude Code Analytics dashboard](https://platform.claude.com/spending/claude-code) in the Claude Console
* [Usage and Cost Analytics API](https://platform.claude.com/docs/en/manage-claude/usage-cost-analytics-api) - Track token usage and cost across your organization
* [Compliance API](https://platform.claude.com/docs/en/manage-claude/compliance-api) - Retrieve audit and activity data
* [Identity and access management](https://code.claude.com/docs/en/iam)
* [Monitoring usage with OpenTelemetry](https://code.claude.com/docs/en/monitoring-usage) for custom metrics and alerting