---
title: Rate Limits API
url: https://platform.claude.com/docs/en/manage-claude/rate-limits-api
description: Programmatically read your organization's API rate limits and set workspace rate limits with the Rate Limits API.
---

<Tip>
  The Admin API isn’t available to organizations on the claude.ai Team plan, and an individual Claude Console account can’t create an Admin API key.
</Tip>

If your company has a Claude Console organization, you can use the Admin API with that organization; see the [Admin API keys and tokens](https://platform.claude.com/docs/en/manage-claude/admin-api-keys) page. An individual Console account must first set up an organization on the [Organization settings](https://platform.claude.com/settings/organization) page (`platform.claude.com/settings/organization`) in the Claude Console.

The Rate Limits API provides programmatic access to the rate limits configured for your organization and its workspaces. This is the same information shown on the [Rate limits page in the Claude Console](https://platform.claude.com/spending/rate-limits). You can also use it to set and clear a workspace’s rate limits.

Use this API to:

* **Keep gateways and proxies in sync:** Read your current limits at startup and on a schedule instead of hardcoding values that drift when Anthropic adjusts them.
* **Review headroom:** Compare past usage from the [Usage and Cost Analytics API](https://platform.claude.com/docs/en/manage-claude/usage-cost-analytics-api) against your configured limits.
* **Audit workspace configuration:** Verify that workspace overrides match what your provisioning automation expects.
* **Manage workspace limits from code:** Set and clear each workspace’s limits from your provisioning automation instead of editing them in the Console.

<Check>
  **Admin API credentials required.** These endpoints are part of the Admin API.
</Check>

Authenticate with a [Console Admin API key](https://platform.claude.com/docs/en/manage-claude/admin-api-keys) or an access token with the `org:admin` scope. You can also use a personal or service account key scoped to the organization. A personal or service account key has the permissions of its user or service account. Keys scoped to a single workspace, including workspace keys, don’t work. See [Admin API authentication](https://platform.claude.com/docs/en/manage-claude/admin-api#authentication).

The SDK’s default client and the CLI read the Admin API key from the `ANTHROPIC_API_KEY` environment variable. The SDK exposes these endpoints as `client.organization.rate_limits` (typescript: `client.organization.rateLimits`; csharp, go: `client.Organization.RateLimits`; java: `client.organization().rateLimits()`; php: `$client->organization->rateLimits`; rust: `client.organization().rate_limits()`) and `client.organization.workspaces.rate_limits` (typescript: `client.organization.workspaces.rateLimits`; csharp, go: `client.Organization.Workspaces.RateLimits`; java: `client.organization().workspaces().rateLimits()`; php: `$client->organization->workspaces->rateLimits`; rust: `client.organization().workspaces().rate_limits()`). The comments in each list example say whether it fetches more pages or reads only the first.

## Quick start

List the rate limits configured for your organization:

<CodeGroup>
  ```bash cURL
  # Returns one page, which holds every entry when `limit` is omitted.
  curl "https://api.anthropic.com/v1/organizations/rate_limits" \
    -H "x-api-key: $ANTHROPIC_API_KEY" \
    -H "anthropic-version: 2026-10-21"
  ```

  ```bash CLI
  # Automatically fetches more pages as needed.
  ant organization:rate-limits list
  ```

  ```python Python
  client = anthropic.Anthropic()

  rate_limits = client.organization.rate_limits.list()

  # Automatically fetches more pages as needed.
  for entry in rate_limits:
      models = f" ({', '.join(entry.models)})" if entry.models else ""
      print(f"{entry.group.type}{models}")
      for limit in entry.limits:
          print(f"  {limit.type}: {limit.value}")
  ```

  ```typescript TypeScript
  const client = new Anthropic();

  const rateLimits = await client.organization.rateLimits.list();

  // Automatically fetches more pages as needed.
  for await (const entry of rateLimits) {
    const models = entry.models ? ` (${entry.models.join(", ")})` : "";
    console.log(`${entry.group.type}${models}`);
    for (const limit of entry.limits) {
      console.log(`  ${limit.type}: ${limit.value}`);
    }
  }
  ```

  ```csharp C#
  AnthropicClient client = new();

  var rateLimits = await client.Organization.RateLimits.List();

  // Automatically fetches more pages as needed.
  await foreach (var entry in rateLimits.Paginate())
  {
      var models = entry.Models is null ? "" : $" ({string.Join(", ", entry.Models)})";
      Console.WriteLine($"{entry.Group.Type.Raw()}{models}");
      foreach (var limit in entry.Limits)
      {
          Console.WriteLine($"  {limit.Type}: {limit.Value}");
      }
  }
  ```

  ```go Go
  client := anthropic.NewClient()

  rateLimits := client.Organization.RateLimits.ListAutoPaging(context.Background(), anthropic.OrganizationRateLimitListParams{})

  // Automatically fetches more pages as needed.
  for rateLimits.Next() {
  	entry := rateLimits.Current()
  	models := ""
  	if len(entry.Models) > 0 {
  		models = fmt.Sprintf(" (%s)", strings.Join(entry.Models, ", "))
  	}
  	fmt.Printf("%s%s\n", entry.Group.Type, models)
  	for _, limit := range entry.Limits {
  		fmt.Printf("  %s: %d\n", limit.Type, limit.Value)
  	}
  }
  if err := rateLimits.Err(); err != nil {
  	log.Fatal(err)
  }
  ```

  ```java Java
  AnthropicClient client = AnthropicOkHttpClient.fromEnv();

  var rateLimits = client.organization().rateLimits().list();

  // Automatically fetches more pages as needed.
  for (var entry : rateLimits.autoPager()) {
      var models = entry.models()
          .map(modelIds -> " (" + String.join(", ", modelIds) + ")")
          .orElse("");
      IO.println(entry.group().type().asString() + models);
      for (var limit : entry.limits()) {
          IO.println("  " + limit.type() + ": " + limit.value());
      }
  }
  ```

  ```php PHP
  $client = new Client();

  $rateLimits = $client->organization->rateLimits->list();

  // Reads only the first page, which holds every entry when `limit` is omitted.
  foreach ($rateLimits->data as $entry) {
      $models = $entry->models ? ' (' . implode(', ', $entry->models) . ')' : '';
      echo "{$entry->group->type}{$models}\n";
      foreach ($entry->limits as $limit) {
          echo "  {$limit->type}: {$limit->value}\n";
      }
  }
  ```

  ```ruby Ruby
  client = Anthropic::Client.new

  rate_limits = client.organization.rate_limits.list

  # Reads only the first page, which holds every entry when `limit` is omitted.
  rate_limits.data.each do |entry|
    models = entry.models ? " (#{entry.models.join(", ")})" : ""
    puts "#{entry.group.type}#{models}"
    entry.limits.each do |limit|
      puts "  #{limit.type}: #{limit.value}"
    end
  end
  ```

  ```rust Rust
  // cargo add anthropic --features admin
  let client = Client::from_env()?;

  let params = RateLimitListParams::new();
  let mut rate_limits = client
      .organization()
      .rate_limits()
      .list(params)
      .auto_pager();

  // Automatically fetches more pages as needed.
  while let Some(entry) = rate_limits.try_next().await? {
      let group = entry.group.kind();
      match entry.models {
          Some(models) => println!("{group} ({})", models.join(", ")),
          None => println!("{group}"),
      }
      for limit in entry.limits {
          println!("  {}: {}", limit.limit_type, limit.value);
      }
  }
  ```
</CodeGroup>

On [Claude Models on Google Cloud (Anthropic managed)](https://platform.claude.com/docs/en/build-with-claude/claude-models-on-google-cloud/anthropic-managed), you can call the endpoints that read limits. Use the platform’s base URL and credentials instead of `https://api.anthropic.com` and an Admin API key. See the Admin API page’s [Cloud platforms](https://platform.claude.com/docs/en/manage-claude/admin-api#cloud-platforms) section.

## Organization rate limits

The `/v1/organizations/rate_limits` endpoint returns the rate limits applied at the organization level for the Messages API and its supporting resources. Limits for other products, such as [Claude Managed Agents](https://platform.claude.com/docs/en/managed-agents/overview), are not included.

### Key concepts

* **Rate limit groups:** Each entry in the response represents one rate limit group. Model rate limits are grouped so that several model versions share a single set of limits. The other groups cover the Message Batches API and the web search tool.
* **`group` object:** Present on every entry, it identifies the rate limit group the entry applies to. It always has `type`, which is one of the `group_type` values, and `id`, an opaque identifier with the `rlg_` prefix. On `model_group` entries it also has `display_name`, Anthropic’s current label for the group, such as `Claude Sonnet 4.x`. The label is for display only and might change. Other group types have no `display_name`.
* **The `id` inside `group`:** A group has the same `id` in every organization and on every workspace override, and it never changes. Use it to match entries across organizations or against your own catalog. The entry’s own `id` differs for each organization, and `models` changes when Anthropic moves a model between groups. Neither is a stable key for the group.
* **`group_type`:** The query parameter that restricts the list to one group type. See [Filtering by group type](https://platform.claude.com/docs/en/manage-claude/rate-limits-api#filtering-by-group-type) for the values.
* **`models` list:** For `model_group` entries, the `models` field lists every model ID and alias that counts against that group’s limits. Use this list to look up which group any model string falls under. For other group types, `models` is `null`.
* **`limits` list:** Each group carries a list of `{type, value}` pairs. The `type` field identifies the limiter (such as `requests_per_minute`, `input_tokens_per_minute`, or `output_tokens_per_minute`) and `value` is the configured limit. See [Rate limits](https://platform.claude.com/docs/en/api/rate-limits) for how each limiter is measured and enforced.
* **`source` on workspace limits:** On the workspace endpoint, every limit value also carries `source`, which says where `value` comes from: `{"type": "workspace"}` for an override stored on the workspace, or `{"type": "organization"}` for a value inherited from the organization. By default, the workspace endpoint returns overrides only, so `source.type` is always `workspace` there; inherited values appear when you pass `include_inherited=true`. See [Workspace rate limits](https://platform.claude.com/docs/en/manage-claude/rate-limits-api#workspace-rate-limits).

For complete parameter details and response schemas, see the [Organization Rate Limits API reference](https://platform.claude.com/docs/en/api/organization/rate_limits/list).

### List all organization rate limits

<CodeGroup>
  ```bash cURL
  # Returns one page, which holds every entry when `limit` is omitted.
  curl "https://api.anthropic.com/v1/organizations/rate_limits" \
    -H "x-api-key: $ANTHROPIC_API_KEY" \
    -H "anthropic-version: 2026-10-21"
  ```

  ```bash CLI
  # Automatically fetches more pages as needed.
  ant organization:rate-limits list
  ```

  ```python Python
  client = anthropic.Anthropic()

  rate_limits = client.organization.rate_limits.list()

  # Automatically fetches more pages as needed.
  for entry in rate_limits:
      models = f" ({', '.join(entry.models)})" if entry.models else ""
      print(f"{entry.group.type}{models}")
      for limit in entry.limits:
          print(f"  {limit.type}: {limit.value}")
  ```

  ```typescript TypeScript
  const client = new Anthropic();

  const rateLimits = await client.organization.rateLimits.list();

  // Automatically fetches more pages as needed.
  for await (const entry of rateLimits) {
    const models = entry.models ? ` (${entry.models.join(", ")})` : "";
    console.log(`${entry.group.type}${models}`);
    for (const limit of entry.limits) {
      console.log(`  ${limit.type}: ${limit.value}`);
    }
  }
  ```

  ```csharp C#
  AnthropicClient client = new();

  var rateLimits = await client.Organization.RateLimits.List();

  // Automatically fetches more pages as needed.
  await foreach (var entry in rateLimits.Paginate())
  {
      var models = entry.Models is null ? "" : $" ({string.Join(", ", entry.Models)})";
      Console.WriteLine($"{entry.Group.Type.Raw()}{models}");
      foreach (var limit in entry.Limits)
      {
          Console.WriteLine($"  {limit.Type}: {limit.Value}");
      }
  }
  ```

  ```go Go
  client := anthropic.NewClient()

  rateLimits := client.Organization.RateLimits.ListAutoPaging(context.Background(), anthropic.OrganizationRateLimitListParams{})

  // Automatically fetches more pages as needed.
  for rateLimits.Next() {
  	entry := rateLimits.Current()
  	models := ""
  	if len(entry.Models) > 0 {
  		models = fmt.Sprintf(" (%s)", strings.Join(entry.Models, ", "))
  	}
  	fmt.Printf("%s%s\n", entry.Group.Type, models)
  	for _, limit := range entry.Limits {
  		fmt.Printf("  %s: %d\n", limit.Type, limit.Value)
  	}
  }
  if err := rateLimits.Err(); err != nil {
  	log.Fatal(err)
  }
  ```

  ```java Java
  AnthropicClient client = AnthropicOkHttpClient.fromEnv();

  var rateLimits = client.organization().rateLimits().list();

  // Automatically fetches more pages as needed.
  for (var entry : rateLimits.autoPager()) {
      var models = entry.models()
          .map(modelIds -> " (" + String.join(", ", modelIds) + ")")
          .orElse("");
      IO.println(entry.group().type().asString() + models);
      for (var limit : entry.limits()) {
          IO.println("  " + limit.type() + ": " + limit.value());
      }
  }
  ```

  ```php PHP
  $client = new Client();

  $rateLimits = $client->organization->rateLimits->list();

  // Reads only the first page, which holds every entry when `limit` is omitted.
  foreach ($rateLimits->data as $entry) {
      $models = $entry->models ? ' (' . implode(', ', $entry->models) . ')' : '';
      echo "{$entry->group->type}{$models}\n";
      foreach ($entry->limits as $limit) {
          echo "  {$limit->type}: {$limit->value}\n";
      }
  }
  ```

  ```ruby Ruby
  client = Anthropic::Client.new

  rate_limits = client.organization.rate_limits.list

  # Reads only the first page, which holds every entry when `limit` is omitted.
  rate_limits.data.each do |entry|
    models = entry.models ? " (#{entry.models.join(", ")})" : ""
    puts "#{entry.group.type}#{models}"
    entry.limits.each do |limit|
      puts "  #{limit.type}: #{limit.value}"
    end
  end
  ```

  ```rust Rust
  let client = Client::from_env()?;

  let params = RateLimitListParams::new();
  let mut rate_limits = client
      .organization()
      .rate_limits()
      .list(params)
      .auto_pager();

  // Automatically fetches more pages as needed.
  while let Some(entry) = rate_limits.try_next().await? {
      let group = entry.group.kind();
      match entry.models {
          Some(models) => println!("{group} ({})", models.join(", ")),
          None => println!("{group}"),
      }
      for limit in entry.limits {
          println!("  {}: {}", limit.limit_type, limit.value);
      }
  }
  ```
</CodeGroup>

An entry can cover models that its `display_name` doesn’t name. In this response, Claude Opus 5.6 and Claude Opus 5.5 share the first entry’s limits:

```json
{
  "data": [
    {
      "id": "rlt_01NwFawrTvAijwqn8AjKVBPS",
      "type": "rate_limit",
      "group": {
        "type": "model_group",
        "id": "rlg_01Hq7YkP3mZ9dTwRx4cVbN2s",
        "display_name": "Claude Opus 5.5"
      },
      "models": ["claude-opus-5-5", "claude-opus-5-6"],
      "limits": [
        { "type": "requests_per_minute", "value": 4000 },
        { "type": "input_tokens_per_minute", "value": 10000000 },
        { "type": "output_tokens_per_minute", "value": 800000 }
      ]
    },
    {
      "id": "rlt_016qriyigbdebqkzhMujdHkX",
      "type": "rate_limit",
      "group": {
        "type": "model_group",
        "id": "rlg_01Kd5wMv8nSq2LcXy6tRfJ4b",
        "display_name": "Claude Opus 4.x"
      },
      "models": [
        "claude-opus-4-5",
        "claude-opus-4-5-20251101",
        "claude-opus-4-6",
        "claude-opus-4-7",
        "claude-opus-4-8"
      ],
      "limits": [
        { "type": "requests_per_minute", "value": 4000 },
        { "type": "input_tokens_per_minute", "value": 10000000 },
        { "type": "output_tokens_per_minute", "value": 800000 }
      ]
    },
    {
      "id": "rlt_01EyY8kq14eviKJPgepbgBH4",
      "type": "rate_limit",
      "group": { "type": "batch", "id": "rlg_01Wn3pBz6kCg9vHtQ7mLxD5a" },
      "models": null,
      "limits": [{ "type": "enqueued_batch_requests", "value": 500000 }]
    }
  ],
  "next_page": null
}
```

### Look up the limits for a specific model

Pass any model ID or alias as the `model` query parameter to return only the entry that contains it:

<CodeGroup>
  ```bash cURL
  # Returns one page, which holds every entry when `limit` is omitted.
  curl "https://api.anthropic.com/v1/organizations/rate_limits?model=claude-opus-5-6" \
    -H "x-api-key: $ANTHROPIC_API_KEY" \
    -H "anthropic-version: 2026-10-21"
  ```

  ```bash CLI
  # Automatically fetches more pages as needed.
  ant organization:rate-limits list --model claude-opus-5-6
  ```

  ```python Python
  client = anthropic.Anthropic()

  rate_limits = client.organization.rate_limits.list(model="claude-opus-5-6")

  # Automatically fetches more pages as needed.
  for entry in rate_limits:
      models = f" ({', '.join(entry.models)})" if entry.models else ""
      print(f"{entry.group.type}{models}")
      for limit in entry.limits:
          print(f"  {limit.type}: {limit.value}")
  ```

  ```typescript TypeScript
  const client = new Anthropic();

  const rateLimits = await client.organization.rateLimits.list({
    model: "claude-opus-5-6"
  });

  // Automatically fetches more pages as needed.
  for await (const entry of rateLimits) {
    const models = entry.models ? ` (${entry.models.join(", ")})` : "";
    console.log(`${entry.group.type}${models}`);
    for (const limit of entry.limits) {
      console.log(`  ${limit.type}: ${limit.value}`);
    }
  }
  ```

  ```csharp C#
  AnthropicClient client = new();

  var rateLimits = await client.Organization.RateLimits.List(new()
  {
      Model = "claude-opus-5-6"
  });

  // Automatically fetches more pages as needed.
  await foreach (var entry in rateLimits.Paginate())
  {
      var models = entry.Models is null ? "" : $" ({string.Join(", ", entry.Models)})";
      Console.WriteLine($"{entry.Group.Type.Raw()}{models}");
      foreach (var limit in entry.Limits)
      {
          Console.WriteLine($"  {limit.Type}: {limit.Value}");
      }
  }
  ```

  ```go Go
  client := anthropic.NewClient()

  rateLimits := client.Organization.RateLimits.ListAutoPaging(context.Background(), anthropic.OrganizationRateLimitListParams{
  	Model: anthropic.String(anthropic.ModelClaudeOpus5_6),
  })

  // Automatically fetches more pages as needed.
  for rateLimits.Next() {
  	entry := rateLimits.Current()
  	models := ""
  	if len(entry.Models) > 0 {
  		models = fmt.Sprintf(" (%s)", strings.Join(entry.Models, ", "))
  	}
  	fmt.Printf("%s%s\n", entry.Group.Type, models)
  	for _, limit := range entry.Limits {
  		fmt.Printf("  %s: %d\n", limit.Type, limit.Value)
  	}
  }
  if err := rateLimits.Err(); err != nil {
  	log.Fatal(err)
  }
  ```

  ```java Java
  import com.anthropic.models.organization.ratelimits.RateLimitListParams;
  import com.anthropic.models.messages.Model;

  void main() {
      AnthropicClient client = AnthropicOkHttpClient.fromEnv();

      var params = RateLimitListParams.builder()
          .model(Model.CLAUDE_OPUS_5_6.asString())
          .build();
      var rateLimits = client.organization().rateLimits().list(params);

      // Automatically fetches more pages as needed.
      for (var entry : rateLimits.autoPager()) {
          var models = entry.models()
              .map(modelIds -> " (" + String.join(", ", modelIds) + ")")
              .orElse("");
          IO.println(entry.group().type().asString() + models);
          for (var limit : entry.limits()) {
              IO.println("  " + limit.type() + ": " + limit.value());
          }
      }
  }
  ```

  ```php PHP
  use Anthropic\Messages\Model;

  $client = new Client();

  $rateLimits = $client->organization->rateLimits->list(
      model: Model::CLAUDE_OPUS_5_6->value,
  );

  // Reads only the first page, which holds every entry when `limit` is omitted.
  foreach ($rateLimits->data as $entry) {
      $models = $entry->models ? ' (' . implode(', ', $entry->models) . ')' : '';
      echo "{$entry->group->type}{$models}\n";
      foreach ($entry->limits as $limit) {
          echo "  {$limit->type}: {$limit->value}\n";
      }
  }
  ```

  ```ruby Ruby
  client = Anthropic::Client.new

  rate_limits = client.organization.rate_limits.list(model: Anthropic::Model::CLAUDE_OPUS_5_6)

  # Reads only the first page, which holds every entry when `limit` is omitted.
  rate_limits.data.each do |entry|
    models = entry.models ? " (#{entry.models.join(", ")})" : ""
    puts "#{entry.group.type}#{models}"
    entry.limits.each do |limit|
      puts "  #{limit.type}: #{limit.value}"
    end
  end
  ```

  ```rust Rust
  let client = Client::from_env()?;

  let params = RateLimitListParams::new().model(Model::ClaudeOpus5_6.as_str());
  let mut rate_limits = client
      .organization()
      .rate_limits()
      .list(params)
      .auto_pager();

  // Automatically fetches more pages as needed.
  while let Some(entry) = rate_limits.try_next().await? {
      let group = entry.group.kind();
      match entry.models {
          Some(models) => println!("{group} ({})", models.join(", ")),
          None => println!("{group}"),
      }
      for limit in entry.limits {
          println!("  {}: {}", limit.limit_type, limit.value);
      }
  }
  ```
</CodeGroup>

If the model string doesn’t match any group, the endpoint returns a 404 error. Any model your organization has access to matches its group. The `model` parameter is supported on the organization endpoint only; the workspace endpoint doesn’t accept it.

## Workspace rate limits

The `/v1/organizations/workspaces/{workspace_id}/rate_limits` endpoint returns the rate limit overrides configured for a single workspace. To also see the values the workspace inherits, pass `include_inherited=true` (see [Include inherited values](https://platform.claude.com/docs/en/manage-claude/rate-limits-api#include-inherited-values)). To change the overrides, see [Set workspace rate limits](https://platform.claude.com/docs/en/manage-claude/rate-limits-api#set-workspace-rate-limits).

By default, the response only includes overrides, so anything missing from it is inherited from the organization:

* A group that is absent from `data` has no workspace override at all. The workspace inherits the organization-level limits for that group (it is not unlimited).
* Within a group that is present, a limiter type that is absent from `limits[]` has no workspace override for that limiter. The workspace inherits the organization value for it.
* For each limiter that is present, `org_limit` is the organization-level value for the same limiter, or `null` if the organization has no configured limit for that limiter type, and `source` is `{"type": "workspace"}`.

For complete parameter details and response schemas, see the [Workspace Rate Limits API reference](https://platform.claude.com/docs/en/api/organization/workspaces/rate_limits/list).

<Tip>
  To retrieve your organization’s workspace IDs, use the [List Workspaces](https://platform.claude.com/docs/en/api/organization/workspaces/list) endpoint, or find them under [Workspaces in the Claude Console](https://platform.claude.com/settings/workspaces). List Workspaces includes the default workspace only when you pass `include_default=true`.
</Tip>

<CodeGroup>
  ```bash cURL
  # Returns one page, which holds every entry when `limit` is omitted.
  curl "https://api.anthropic.com/v1/organizations/workspaces/wrkspc_01JwQvzr7rXLA5AGx3HKfFUJ/rate_limits" \
    -H "x-api-key: $ANTHROPIC_API_KEY" \
    -H "anthropic-version: 2026-10-21"
  ```

  ```bash CLI
  # Automatically fetches more pages as needed.
  ant organization:workspaces:rate-limits list \
    --workspace-id wrkspc_01JwQvzr7rXLA5AGx3HKfFUJ
  ```

  ```python Python
  client = anthropic.Anthropic()

  rate_limits = client.organization.workspaces.rate_limits.list(
      "wrkspc_01JwQvzr7rXLA5AGx3HKfFUJ"
  )

  # Automatically fetches more pages as needed.
  for entry in rate_limits:
      models = f" ({', '.join(entry.models)})" if entry.models else ""
      print(f"{entry.group.type}{models}")
      for limit in entry.limits:
          print(f"  {limit.type}: {limit.value}")
  ```

  ```typescript TypeScript
  const client = new Anthropic();

  const rateLimits = await client.organization.workspaces.rateLimits.list(
    "wrkspc_01JwQvzr7rXLA5AGx3HKfFUJ"
  );

  // Automatically fetches more pages as needed.
  for await (const entry of rateLimits) {
    const models = entry.models ? ` (${entry.models.join(", ")})` : "";
    console.log(`${entry.group.type}${models}`);
    for (const limit of entry.limits) {
      console.log(`  ${limit.type}: ${limit.value}`);
    }
  }
  ```

  ```csharp C#
  AnthropicClient client = new();

  var rateLimits = await client.Organization.Workspaces.RateLimits.List(
      "wrkspc_01JwQvzr7rXLA5AGx3HKfFUJ"
  );

  // Automatically fetches more pages as needed.
  await foreach (var entry in rateLimits.Paginate())
  {
      var models = entry.Models is null ? "" : $" ({string.Join(", ", entry.Models)})";
      Console.WriteLine($"{entry.Group.Type.Raw()}{models}");
      foreach (var limit in entry.Limits)
      {
          Console.WriteLine($"  {limit.Type}: {limit.Value}");
      }
  }
  ```

  ```go Go
  client := anthropic.NewClient()

  rateLimits := client.Organization.Workspaces.RateLimits.ListAutoPaging(
  	context.Background(),
  	"wrkspc_01JwQvzr7rXLA5AGx3HKfFUJ",
  	anthropic.OrganizationWorkspaceRateLimitListParams{},
  )

  // Automatically fetches more pages as needed.
  for rateLimits.Next() {
  	entry := rateLimits.Current()
  	models := ""
  	if len(entry.Models) > 0 {
  		models = fmt.Sprintf(" (%s)", strings.Join(entry.Models, ", "))
  	}
  	fmt.Printf("%s%s\n", entry.Group.Type, models)
  	for _, limit := range entry.Limits {
  		fmt.Printf("  %s: %d\n", limit.Type, limit.Value)
  	}
  }
  if err := rateLimits.Err(); err != nil {
  	log.Fatal(err)
  }
  ```

  ```java Java
  AnthropicClient client = AnthropicOkHttpClient.fromEnv();

  var rateLimits = client.organization().workspaces().rateLimits()
      .list("wrkspc_01JwQvzr7rXLA5AGx3HKfFUJ");

  // Automatically fetches more pages as needed.
  for (var entry : rateLimits.autoPager()) {
      var models = entry.models()
          .map(modelIds -> " (" + String.join(", ", modelIds) + ")")
          .orElse("");
      IO.println(entry.group().type().asString() + models);
      for (var limit : entry.limits()) {
          IO.println("  " + limit.type() + ": " + limit.value());
      }
  }
  ```

  ```php PHP
  $client = new Client();

  $rateLimits = $client->organization->workspaces->rateLimits->list(
      workspaceID: 'wrkspc_01JwQvzr7rXLA5AGx3HKfFUJ',
  );

  // Reads only the first page, which holds every entry when `limit` is omitted.
  foreach ($rateLimits->data as $entry) {
      $models = $entry->models ? ' (' . implode(', ', $entry->models) . ')' : '';
      echo "{$entry->group->type}{$models}\n";
      foreach ($entry->limits as $limit) {
          echo "  {$limit->type}: {$limit->value}\n";
      }
  }
  ```

  ```ruby Ruby
  client = Anthropic::Client.new

  workspace_id = "wrkspc_01JwQvzr7rXLA5AGx3HKfFUJ"
  rate_limits = client.organization.workspaces.rate_limits.list(workspace_id)

  # Reads only the first page, which holds every entry when `limit` is omitted.
  rate_limits.data.each do |entry|
    models = entry.models ? " (#{entry.models.join(", ")})" : ""
    puts "#{entry.group.type}#{models}"
    entry.limits.each do |limit|
      puts "  #{limit.type}: #{limit.value}"
    end
  end
  ```

  ```rust Rust
  let client = Client::from_env()?;

  let mut rate_limits = client
      .organization()
      .workspaces()
      .rate_limits()
      .list("wrkspc_01JwQvzr7rXLA5AGx3HKfFUJ")
      .auto_pager();

  // Automatically fetches more pages as needed.
  while let Some(entry) = rate_limits.try_next().await? {
      let group = entry.group.kind();
      match entry.models {
          Some(models) => println!("{group} ({})", models.join(", ")),
          None => println!("{group}"),
      }
      for limit in entry.limits {
          println!("  {}: {}", limit.limit_type, limit.value);
      }
  }
  ```
</CodeGroup>

```json
{
  "data": [
    {
      "workspace_id": "wrkspc_01JwQvzr7rXLA5AGx3HKfFUJ",
      "rate_limit_id": "rlt_01NwFawrTvAijwqn8AjKVBPS",
      "type": "workspace_rate_limit",
      "group": {
        "type": "model_group",
        "id": "rlg_01Hq7YkP3mZ9dTwRx4cVbN2s",
        "display_name": "Claude Opus 5.5"
      },
      "models": ["claude-opus-5-5", "claude-opus-5-6"],
      "limits": [
        {
          "type": "requests_per_minute",
          "value": 1000,
          "org_limit": 4000,
          "source": { "type": "workspace" }
        },
        {
          "type": "input_tokens_per_minute",
          "value": 500000,
          "org_limit": 10000000,
          "source": { "type": "workspace" }
        }
      ]
    },
    {
      "workspace_id": "wrkspc_01JwQvzr7rXLA5AGx3HKfFUJ",
      "rate_limit_id": "rlt_016qriyigbdebqkzhMujdHkX",
      "type": "workspace_rate_limit",
      "group": {
        "type": "model_group",
        "id": "rlg_01Kd5wMv8nSq2LcXy6tRfJ4b",
        "display_name": "Claude Opus 4.x"
      },
      "models": [
        "claude-opus-4-5",
        "claude-opus-4-5-20251101",
        "claude-opus-4-6",
        "claude-opus-4-7",
        "claude-opus-4-8"
      ],
      "limits": [
        {
          "type": "requests_per_minute",
          "value": 1000,
          "org_limit": 4000,
          "source": { "type": "workspace" }
        },
        {
          "type": "input_tokens_per_minute",
          "value": 500000,
          "org_limit": 10000000,
          "source": { "type": "workspace" }
        }
      ]
    }
  ],
  "next_page": null
}
```

### Include inherited values

To read a workspace’s applicable limits in one request, add the optional `include_inherited` query parameter. It defaults to `false`; a value that isn’t a boolean returns a 400 error. With `include_inherited=true`:

* `data` has one entry for each group that applies to the workspace and has an organization-level value, even if the workspace overrides none of it. A model group applies when the workspace can access at least one of its models.
* Each entry’s `limits[]` lists every limiter type the organization has a value for on that group, plus any type the workspace overrides. Each type appears once, with the workspace’s override where one is stored and the organization’s value otherwise, so one entry can mix the two.
* Each value’s `source` tells them apart: `{"type": "workspace"}` is a stored override, and `{"type": "organization"}` is an inherited value, where `value` equals `org_limit`.

<CodeGroup>
  ```bash cURL
  # Returns one page, which holds every entry when `limit` is omitted.
  curl "https://api.anthropic.com/v1/organizations/workspaces/wrkspc_01JwQvzr7rXLA5AGx3HKfFUJ/rate_limits?include_inherited=true" \
    -H "x-api-key: $ANTHROPIC_API_KEY" \
    -H "anthropic-version: 2026-10-21"
  ```

  ```bash CLI
  # Automatically fetches more pages as needed.
  ant organization:workspaces:rate-limits list \
    --workspace-id wrkspc_01JwQvzr7rXLA5AGx3HKfFUJ \
    --include-inherited
  ```

  ```python Python
  client = anthropic.Anthropic()

  rate_limits = client.organization.workspaces.rate_limits.list(
      "wrkspc_01JwQvzr7rXLA5AGx3HKfFUJ",
      include_inherited=True,
  )

  # Automatically fetches more pages as needed.
  for entry in rate_limits:
      models = f" ({', '.join(entry.models)})" if entry.models else ""
      print(f"{entry.group.type}{models}")
      for limit in entry.limits:
          print(f"  {limit.type}: {limit.value} ({limit.source.type})")
  ```

  ```typescript TypeScript
  const client = new Anthropic();

  const rateLimits = await client.organization.workspaces.rateLimits.list(
    "wrkspc_01JwQvzr7rXLA5AGx3HKfFUJ",
    { include_inherited: true }
  );

  // Automatically fetches more pages as needed.
  for await (const entry of rateLimits) {
    const models = entry.models ? ` (${entry.models.join(", ")})` : "";
    console.log(`${entry.group.type}${models}`);
    for (const limit of entry.limits) {
      console.log(`  ${limit.type}: ${limit.value} (${limit.source.type})`);
    }
  }
  ```

  ```csharp C#
  AnthropicClient client = new();

  var rateLimits = await client.Organization.Workspaces.RateLimits.List(
      "wrkspc_01JwQvzr7rXLA5AGx3HKfFUJ",
      new() { IncludeInherited = true }
  );

  // Automatically fetches more pages as needed.
  await foreach (var entry in rateLimits.Paginate())
  {
      var models = entry.Models is null ? "" : $" ({string.Join(", ", entry.Models)})";
      Console.WriteLine($"{entry.Group.Type.Raw()}{models}");
      foreach (var limit in entry.Limits)
      {
          Console.WriteLine($"  {limit.Type}: {limit.Value} ({limit.Source.Type.Raw()})");
      }
  }
  ```

  ```go Go
  client := anthropic.NewClient()

  rateLimits := client.Organization.Workspaces.RateLimits.ListAutoPaging(
  	context.Background(),
  	"wrkspc_01JwQvzr7rXLA5AGx3HKfFUJ",
  	anthropic.OrganizationWorkspaceRateLimitListParams{
  		IncludeInherited: anthropic.Bool(true),
  	},
  )

  // Automatically fetches more pages as needed.
  for rateLimits.Next() {
  	entry := rateLimits.Current()
  	models := ""
  	if len(entry.Models) > 0 {
  		models = fmt.Sprintf(" (%s)", strings.Join(entry.Models, ", "))
  	}
  	fmt.Printf("%s%s\n", entry.Group.Type, models)
  	for _, limit := range entry.Limits {
  		fmt.Printf("  %s: %d (%s)\n", limit.Type, limit.Value, limit.Source.Type)
  	}
  }
  if err := rateLimits.Err(); err != nil {
  	log.Fatal(err)
  }
  ```

  ```java Java
  import com.anthropic.models.organization.workspaces.ratelimits.RateLimitListParams;

  void main() {
      AnthropicClient client = AnthropicOkHttpClient.fromEnv();

      var params = RateLimitListParams.builder()
          .includeInherited(true)
          .build();
      var rateLimits = client.organization().workspaces().rateLimits()
          .list("wrkspc_01JwQvzr7rXLA5AGx3HKfFUJ", params);

      // Automatically fetches more pages as needed.
      for (var entry : rateLimits.autoPager()) {
          var models = entry.models()
              .map(modelIds -> " (" + String.join(", ", modelIds) + ")")
              .orElse("");
          IO.println(entry.group().type().asString() + models);
          for (var limit : entry.limits()) {
              IO.println("  " + limit.type() + ": " + limit.value()
                  + " (" + limit.source().type().asString() + ")");
          }
      }
  }
  ```

  ```php PHP
  $client = new Client();

  $rateLimits = $client->organization->workspaces->rateLimits->list(
      workspaceID: 'wrkspc_01JwQvzr7rXLA5AGx3HKfFUJ',
      includeInherited: true,
  );

  // Reads only the first page, which holds every entry when `limit` is omitted.
  foreach ($rateLimits->data as $entry) {
      $models = $entry->models ? ' (' . implode(', ', $entry->models) . ')' : '';
      echo "{$entry->group->type}{$models}\n";
      foreach ($entry->limits as $limit) {
          echo "  {$limit->type}: {$limit->value} ({$limit->source->type})\n";
      }
  }
  ```

  ```ruby Ruby
  client = Anthropic::Client.new

  workspace_id = "wrkspc_01JwQvzr7rXLA5AGx3HKfFUJ"
  rate_limits = client.organization.workspaces.rate_limits.list(workspace_id, include_inherited: true)

  # Reads only the first page, which holds every entry when `limit` is omitted.
  rate_limits.data.each do |entry|
    models = entry.models ? " (#{entry.models.join(", ")})" : ""
    puts "#{entry.group.type}#{models}"
    entry.limits.each do |limit|
      puts "  #{limit.type}: #{limit.value} (#{limit.source.type})"
    end
  end
  ```

  ```rust Rust
  let client = Client::from_env()?;

  let params =
      RateLimitListParams::new("wrkspc_01JwQvzr7rXLA5AGx3HKfFUJ").include_inherited(true);
  let mut rate_limits = client
      .organization()
      .workspaces()
      .rate_limits()
      .list(params)
      .auto_pager();

  // Automatically fetches more pages as needed.
  while let Some(entry) = rate_limits.try_next().await? {
      let group = entry.group.kind();
      match entry.models {
          Some(models) => println!("{group} ({})", models.join(", ")),
          None => println!("{group}"),
      }
      for limit in entry.limits {
          let source = limit.source.kind();
          println!("  {}: {} ({source})", limit.limit_type, limit.value);
      }
  }
  ```
</CodeGroup>

```json
{
  "data": [
    {
      "workspace_id": "wrkspc_01JwQvzr7rXLA5AGx3HKfFUJ",
      "rate_limit_id": "rlt_01NwFawrTvAijwqn8AjKVBPS",
      "type": "workspace_rate_limit",
      "group": {
        "type": "model_group",
        "id": "rlg_01Hq7YkP3mZ9dTwRx4cVbN2s",
        "display_name": "Claude Opus 5.5"
      },
      "models": ["claude-opus-5-5", "claude-opus-5-6"],
      "limits": [
        {
          "type": "requests_per_minute",
          "value": 1000,
          "org_limit": 4000,
          "source": { "type": "workspace" }
        },
        {
          "type": "input_tokens_per_minute",
          "value": 500000,
          "org_limit": 10000000,
          "source": { "type": "workspace" }
        },
        {
          "type": "output_tokens_per_minute",
          "value": 800000,
          "org_limit": 800000,
          "source": { "type": "organization" }
        }
      ]
    },
    {
      "workspace_id": "wrkspc_01JwQvzr7rXLA5AGx3HKfFUJ",
      "rate_limit_id": "rlt_016qriyigbdebqkzhMujdHkX",
      "type": "workspace_rate_limit",
      "group": {
        "type": "model_group",
        "id": "rlg_01Kd5wMv8nSq2LcXy6tRfJ4b",
        "display_name": "Claude Opus 4.x"
      },
      "models": [
        "claude-opus-4-5",
        "claude-opus-4-5-20251101",
        "claude-opus-4-6",
        "claude-opus-4-7",
        "claude-opus-4-8"
      ],
      "limits": [
        {
          "type": "requests_per_minute",
          "value": 1000,
          "org_limit": 4000,
          "source": { "type": "workspace" }
        },
        {
          "type": "input_tokens_per_minute",
          "value": 500000,
          "org_limit": 10000000,
          "source": { "type": "workspace" }
        },
        {
          "type": "output_tokens_per_minute",
          "value": 800000,
          "org_limit": 800000,
          "source": { "type": "organization" }
        }
      ]
    },
    {
      "workspace_id": "wrkspc_01JwQvzr7rXLA5AGx3HKfFUJ",
      "rate_limit_id": "rlt_01EyY8kq14eviKJPgepbgBH4",
      "type": "workspace_rate_limit",
      "group": { "type": "batch", "id": "rlg_01Wn3pBz6kCg9vHtQ7mLxD5a" },
      "models": null,
      "limits": [
        {
          "type": "enqueued_batch_requests",
          "value": 500000,
          "org_limit": 500000,
          "source": { "type": "organization" }
        }
      ]
    }
  ],
  "next_page": null
}
```

### Set workspace rate limits

To set or clear a workspace’s rate limits for one rate limit group, send a `POST` request to `/v1/organizations/workspaces/{workspace_id}/rate_limits/{rate_limit_id}`. For `rate_limit_id`, pass the `id` of the group’s entry from the organization endpoint, or the `rate_limit_id` of the group’s entry from the workspace list endpoint. To find the ID of a group the workspace doesn’t override yet, call the workspace list endpoint with `include_inherited=true`, which returns the groups you can set limits for. These IDs differ among organizations, so look them up in each organization you manage.

The request body has a `limits` array of one or more `{type, value}` entries, each for a different limiter type:

* A `value` that is an integer, zero or greater, sets the workspace’s override for that limiter type.
* A `value` of `null` clears the override, so the workspace inherits the organization’s value again. Clearing a limiter type that has no override changes nothing.
* Limiter types that the request doesn’t name keep their current values.

The following request updates a workspace’s limits for the Claude Opus 5.5 group, which also covers Claude Opus 5.6. It raises requests per minute to 2,000 and clears the override for input tokens per minute:

<CodeGroup>
  ```bash cURL
  curl "https://api.anthropic.com/v1/organizations/workspaces/wrkspc_01JwQvzr7rXLA5AGx3HKfFUJ/rate_limits/rlt_01NwFawrTvAijwqn8AjKVBPS" \
    -H "x-api-key: $ANTHROPIC_API_KEY" \
    -H "anthropic-version: 2026-10-21" \
    -H "content-type: application/json" \
    -d '{
      "limits": [
        {"type": "requests_per_minute", "value": 2000},
        {"type": "input_tokens_per_minute", "value": null}
      ]
    }'
  ```

  ```bash CLI
  ant organization:workspaces:rate-limits update \
    --workspace-id wrkspc_01JwQvzr7rXLA5AGx3HKfFUJ \
    --rate-limit-id rlt_01NwFawrTvAijwqn8AjKVBPS <<'YAML'
  limits:
    - type: requests_per_minute
      value: 2000
    - type: input_tokens_per_minute
      value: null
  YAML
  ```

  ```python Python
  client = anthropic.Anthropic()

  entry = client.organization.workspaces.rate_limits.update(
      "rlt_01NwFawrTvAijwqn8AjKVBPS",
      workspace_id="wrkspc_01JwQvzr7rXLA5AGx3HKfFUJ",
      limits=[
          {"type": "requests_per_minute", "value": 2000},
          {"type": "input_tokens_per_minute", "value": None},
      ],
  )

  for limit in entry.limits:
      print(f"{limit.type}: {limit.value}")
  ```

  ```typescript TypeScript
  const client = new Anthropic();

  const entry = await client.organization.workspaces.rateLimits.update(
    "rlt_01NwFawrTvAijwqn8AjKVBPS",
    {
      workspace_id: "wrkspc_01JwQvzr7rXLA5AGx3HKfFUJ",
      limits: [
        { type: "requests_per_minute", value: 2000 },
        { type: "input_tokens_per_minute", value: null }
      ]
    }
  );

  for (const limit of entry.limits) {
    console.log(`${limit.type}: ${limit.value}`);
  }
  ```

  ```csharp C#
  AnthropicClient client = new();

  var entry = await client.Organization.Workspaces.RateLimits.Update(
      "rlt_01NwFawrTvAijwqn8AjKVBPS",
      new()
      {
          WorkspaceID = "wrkspc_01JwQvzr7rXLA5AGx3HKfFUJ",
          Limits =
          [
              new() { Type = "requests_per_minute", Value = 2000 },
              new() { Type = "input_tokens_per_minute", Value = null },
          ],
      }
  );

  foreach (var limit in entry.Limits)
  {
      Console.WriteLine($"{limit.Type}: {limit.Value}");
  }
  ```

  ```go Go
  import (
  	"context"
  	"fmt"
  	"log"

  	"github.com/anthropics/anthropic-sdk-go/v2"
  	"github.com/anthropics/anthropic-sdk-go/v2/packages/param"
  )

  func main() {
  	client := anthropic.NewClient()

  	entry, err := client.Organization.Workspaces.RateLimits.Update(
  		context.Background(),
  		"rlt_01NwFawrTvAijwqn8AjKVBPS",
  		anthropic.OrganizationWorkspaceRateLimitUpdateParams{
  			WorkspaceID: "wrkspc_01JwQvzr7rXLA5AGx3HKfFUJ",
  			Limits: []anthropic.WorkspaceRateLimitUpdateValueParam{
  				{Type: "requests_per_minute", Value: anthropic.Int(2000)},
  				{Type: "input_tokens_per_minute", Value: param.Null[int64]()},
  			},
  		},
  	)
  	if err != nil {
  		log.Fatal(err)
  	}

  	for _, limit := range entry.Limits {
  		fmt.Printf("%s: %d\n", limit.Type, limit.Value)
  	}
  }
  ```

  ```java Java
  import com.anthropic.models.organization.workspaces.ratelimits.RateLimitUpdateParams;
  import com.anthropic.models.organization.workspaces.ratelimits.WorkspaceRateLimitType;
  import com.anthropic.models.organization.workspaces.ratelimits.WorkspaceRateLimitUpdateValue;
  import java.util.Optional;

  void main() {
      AnthropicClient client = AnthropicOkHttpClient.fromEnv();

      var entry = client.organization().workspaces().rateLimits().update(
          "rlt_01NwFawrTvAijwqn8AjKVBPS",
          RateLimitUpdateParams.builder()
              .workspaceId("wrkspc_01JwQvzr7rXLA5AGx3HKfFUJ")
              .addLimit(WorkspaceRateLimitUpdateValue.builder()
                  .type(WorkspaceRateLimitType.REQUESTS_PER_MINUTE)
                  .value(2000L)
                  .build())
              .addLimit(WorkspaceRateLimitUpdateValue.builder()
                  .type(WorkspaceRateLimitType.INPUT_TOKENS_PER_MINUTE)
                  .value(Optional.empty())
                  .build())
              .build()
      );

      for (var limit : entry.limits()) {
          IO.println(limit.type() + ": " + limit.value());
      }
  }
  ```

  ```php PHP
  use Anthropic\Organization\Workspaces\RateLimits\WorkspaceRateLimitUpdateValue;

  $client = new Client();

  $entry = $client->organization->workspaces->rateLimits->update(
      'rlt_01NwFawrTvAijwqn8AjKVBPS',
      workspaceID: 'wrkspc_01JwQvzr7rXLA5AGx3HKfFUJ',
      limits: [
          WorkspaceRateLimitUpdateValue::with(type: 'requests_per_minute', value: 2000),
          WorkspaceRateLimitUpdateValue::with(type: 'input_tokens_per_minute', value: null),
      ],
  );

  foreach ($entry->limits as $limit) {
      echo "{$limit->type}: {$limit->value}\n";
  }
  ```

  ```ruby Ruby
  client = Anthropic::Client.new

  entry = client.organization.workspaces.rate_limits.update(
    "rlt_01NwFawrTvAijwqn8AjKVBPS",
    workspace_id: "wrkspc_01JwQvzr7rXLA5AGx3HKfFUJ",
    limits: [
      { type: :requests_per_minute, value: 2000 },
      { type: :input_tokens_per_minute, value: nil }
    ]
  )

  entry.limits.each do |limit|
    puts "#{limit.type}: #{limit.value}"
  end
  ```

  ```rust Rust
  let client = Client::from_env()?;

  let requests = WorkspaceRateLimitUpdateValue::builder()
      .limit_type(WorkspaceRateLimitType::RequestsPerMinute)
      .value(2000)
      .build();
  let input_tokens = WorkspaceRateLimitUpdateValue::builder()
      .limit_type(WorkspaceRateLimitType::InputTokensPerMinute)
      .value(None)
      .build();
  let params = RateLimitUpdateParams::builder()
      .workspace_id("wrkspc_01JwQvzr7rXLA5AGx3HKfFUJ")
      .rate_limit_id("rlt_01NwFawrTvAijwqn8AjKVBPS")
      .limits([requests, input_tokens])
      .build();
  let entry = client
      .organization()
      .workspaces()
      .rate_limits()
      .update(params)
      .await?;

  for limit in entry.limits {
      println!("{}: {}", limit.limit_type, limit.value);
  }
  ```
</CodeGroup>

The response is the group’s entry, in the shape of one entry in the workspace list endpoint’s `data` list. Its `limits` lists the workspace’s overrides on that group after the change: a cleared limiter type isn’t listed, and `limits` is empty when no override remains. The response includes the request’s changes even when a list request made right afterward doesn’t show them yet.

```json
{
  "workspace_id": "wrkspc_01JwQvzr7rXLA5AGx3HKfFUJ",
  "rate_limit_id": "rlt_01NwFawrTvAijwqn8AjKVBPS",
  "type": "workspace_rate_limit",
  "group": {
    "type": "model_group",
    "id": "rlg_01Hq7YkP3mZ9dTwRx4cVbN2s",
    "display_name": "Claude Opus 5.5"
  },
  "models": ["claude-opus-5-5", "claude-opus-5-6"],
  "limits": [
    {
      "type": "requests_per_minute",
      "value": 2000,
      "org_limit": 4000,
      "source": { "type": "workspace" }
    }
  ]
}
```

Changes take effect within about an hour. Until a change takes effect, the workspace’s requests are still limited by the previous values.

Setting workspace rate limits is not available on [Claude Platform on AWS](https://platform.claude.com/docs/en/build-with-claude/claude-platform-on-aws).

#### Limiter types and values

The limiter types that you can set for a group depend on its `group.type`:

* `model_group`: `requests_per_minute`, `input_tokens_per_minute`, `output_tokens_per_minute`, `input_tokens_per_minute_cache_aware`, `tokens_per_minute`, and `tokens_per_day`
* `web_search`: `tool_uses_per_second` only
* `batch`: `requests_per_minute` only

A `model_group` also accepts [fast mode](https://platform.claude.com/docs/en/build-with-claude/fast-mode) limits, where the list endpoints show them for your organization. Their types are `fast_itpmca` (input tokens per minute, cache-aware) and `fast_otpm` (output tokens per minute).

You can clear any limiter type listed earlier on any of these groups. The list endpoints can return limiter types that you can’t set, such as `enqueued_batch_requests`; sending one returns a 400 error.

The API stores a value above the organization’s limit for the same limiter type, but it enforces the lower of the two. The response’s `org_limit` shows the organization’s value.

#### Errors and retries

The endpoint returns a 400 error for an invalid request or an archived workspace. It returns a 404 error when the workspace isn’t found, or when `rate_limit_id` names a group that the workspace can’t use.

The API checks the whole request before it changes anything, so an invalid entry fails the request with a 400 error and changes nothing. If a request passes validation, the API then applies the entries one at a time. If applying one fails, the request returns an error and the entries before it stay applied. Each entry sets or clears an absolute value, so you can safely send the same request again. A resend replaces any change that someone else made in between to the limiter types it names.

## Filtering by group type

Both list endpoints accept an optional `group_type` query parameter that restricts the response to a single category:

<CodeGroup>
  ```bash cURL
  # Returns one page, which holds every entry when `limit` is omitted.
  curl "https://api.anthropic.com/v1/organizations/rate_limits?group_type=batch" \
    -H "x-api-key: $ANTHROPIC_API_KEY" \
    -H "anthropic-version: 2026-10-21"
  ```

  ```bash CLI
  # Automatically fetches more pages as needed.
  ant organization:rate-limits list --group-type batch
  ```

  ```python Python
  client = anthropic.Anthropic()

  rate_limits = client.organization.rate_limits.list(group_type="batch")

  # Automatically fetches more pages as needed.
  for entry in rate_limits:
      models = f" ({', '.join(entry.models)})" if entry.models else ""
      print(f"{entry.group.type}{models}")
      for limit in entry.limits:
          print(f"  {limit.type}: {limit.value}")
  ```

  ```typescript TypeScript
  const client = new Anthropic();

  const rateLimits = await client.organization.rateLimits.list({ group_type: "batch" });

  // Automatically fetches more pages as needed.
  for await (const entry of rateLimits) {
    const models = entry.models ? ` (${entry.models.join(", ")})` : "";
    console.log(`${entry.group.type}${models}`);
    for (const limit of entry.limits) {
      console.log(`  ${limit.type}: ${limit.value}`);
    }
  }
  ```

  ```csharp C#
  using Anthropic.Models.Organization.RateLimits;

  AnthropicClient client = new();

  var rateLimits = await client.Organization.RateLimits.List(new()
  {
      GroupType = GroupType.Batch
  });

  // Automatically fetches more pages as needed.
  await foreach (var entry in rateLimits.Paginate())
  {
      var models = entry.Models is null ? "" : $" ({string.Join(", ", entry.Models)})";
      Console.WriteLine($"{entry.Group.Type.Raw()}{models}");
      foreach (var limit in entry.Limits)
      {
          Console.WriteLine($"  {limit.Type}: {limit.Value}");
      }
  }
  ```

  ```go Go
  client := anthropic.NewClient()

  rateLimits := client.Organization.RateLimits.ListAutoPaging(context.Background(), anthropic.OrganizationRateLimitListParams{
  	GroupType: anthropic.OrganizationRateLimitListParamsGroupTypeBatch,
  })

  // Automatically fetches more pages as needed.
  for rateLimits.Next() {
  	entry := rateLimits.Current()
  	models := ""
  	if len(entry.Models) > 0 {
  		models = fmt.Sprintf(" (%s)", strings.Join(entry.Models, ", "))
  	}
  	fmt.Printf("%s%s\n", entry.Group.Type, models)
  	for _, limit := range entry.Limits {
  		fmt.Printf("  %s: %d\n", limit.Type, limit.Value)
  	}
  }
  if err := rateLimits.Err(); err != nil {
  	log.Fatal(err)
  }
  ```

  ```java Java
  import com.anthropic.models.organization.ratelimits.RateLimitListParams;

  void main() {
      AnthropicClient client = AnthropicOkHttpClient.fromEnv();

      var params = RateLimitListParams.builder()
          .groupType(RateLimitListParams.GroupType.BATCH)
          .build();
      var rateLimits = client.organization().rateLimits().list(params);

      // Automatically fetches more pages as needed.
      for (var entry : rateLimits.autoPager()) {
          var models = entry.models()
              .map(modelIds -> " (" + String.join(", ", modelIds) + ")")
              .orElse("");
          IO.println(entry.group().type().asString() + models);
          for (var limit : entry.limits()) {
              IO.println("  " + limit.type() + ": " + limit.value());
          }
      }
  }
  ```

  ```php PHP
  use Anthropic\Organization\RateLimits\RateLimitListParams\GroupType;
  // ...

  $client = new Client();

  $rateLimits = $client->organization->rateLimits->list(
      groupType: GroupType::BATCH,
  );

  // Reads only the first page, which holds every entry when `limit` is omitted.
  foreach ($rateLimits->data as $entry) {
      $models = $entry->models ? ' (' . implode(', ', $entry->models) . ')' : '';
      echo "{$entry->group->type}{$models}\n";
      foreach ($entry->limits as $limit) {
          echo "  {$limit->type}: {$limit->value}\n";
      }
  }
  ```

  ```ruby Ruby
  client = Anthropic::Client.new

  rate_limits = client.organization.rate_limits.list(group_type: :batch)

  # Reads only the first page, which holds every entry when `limit` is omitted.
  rate_limits.data.each do |entry|
    models = entry.models ? " (#{entry.models.join(", ")})" : ""
    puts "#{entry.group.type}#{models}"
    entry.limits.each do |limit|
      puts "  #{limit.type}: #{limit.value}"
    end
  end
  ```

  ```rust Rust
  use anthropic::{
      Client,
      types::organization::rate_limits::{RateLimitListGroupType, RateLimitListParams},
  };

  #[tokio::main]
  async fn main() -> anthropic::Result<()> {
      let client = Client::from_env()?;

      let params = RateLimitListParams::new().group_type(RateLimitListGroupType::Batch);
      let mut rate_limits = client
          .organization()
          .rate_limits()
          .list(params)
          .auto_pager();

      // Automatically fetches more pages as needed.
      while let Some(entry) = rate_limits.try_next().await? {
          let group = entry.group.kind();
          match entry.models {
              Some(models) => println!("{group} ({})", models.join(", ")),
              None => println!("{group}"),
          }
          for limit in entry.limits {
              println!("  {}: {}", limit.limit_type, limit.value);
          }
      }
      Ok(())
  }
  ```
</CodeGroup>

Valid values are `model_group`, `batch`, `token_count`, `files`, `skills`, and `web_search`. The `token_count`, `files`, and `skills` values return an empty `data` list, because neither list endpoint returns the limits for the Token Counting API, the Files API, or the Skills API.

## Pagination

Both list endpoints accept optional `limit` and `page` query parameters and return a `next_page` field. `limit` ranges from 1 to 1,000. If you omit it, the response contains every remaining entry and `next_page` is `null`. If `limit` cuts the list short, `next_page` holds a cursor: pass it as `page`, with the same filters, to get the next entries. Loop on `next_page` so your client gets every entry.

## Frequently asked questions

### Which model strings appear in the `models` list?

Every model ID and alias that counts against the group, including dated IDs (such as `claude-sonnet-4-5-20250929`) and undated aliases (such as `claude-sonnet-4-5`). Look up any model string you pass to the Messages API and you’ll find it in exactly one `model_group` entry.

The list covers the models your organization has access to, so it can differ among organizations.

### What does it mean if a group is missing from the workspace response?

By default, the workspace response lists only overrides, so a missing group has no workspace override and inherits the organization-level limit. Pass `include_inherited=true` to see inherited values on the workspace endpoint, or query the organization endpoint. With `include_inherited=true`, a group is missing only when it doesn’t apply to the workspace or the organization has no limit set for it.

### Can you update rate limits with this API?

**For a workspace:** Yes. The [Set Workspace Rate Limits](https://platform.claude.com/docs/en/api/organization/workspaces/rate_limits/update) endpoint sets or clears a workspace’s overrides for one rate limit group. Pass the top-level `id` of the matching entry in the [organization endpoint’s response](https://platform.claude.com/docs/en/manage-claude/rate-limits-api#list-all-organization-rate-limits) as `rate_limit_id`, not the `rlg_` `id` inside its `group`. The lower of the workspace override and the organization-level limit applies, and a change takes effect within about an hour. For the request body and an example, see [Set workspace rate limits](https://platform.claude.com/docs/en/manage-claude/rate-limits-api#set-workspace-rate-limits). You can also set workspace rate limits on the [Rate limits page in the Claude Console](https://platform.claude.com/spending/rate-limits?workspace=default): select the workspace from the **Workspace** dropdown menu, and click **Edit** next to a model.

**For an organization:** No. To request higher limits, see [Requesting higher limits](https://platform.claude.com/docs/en/api/rate-limits#requesting-higher-limits).

## See also

* [Rate limits](https://platform.claude.com/docs/en/api/rate-limits)
* [Admin API](https://platform.claude.com/docs/en/manage-claude/admin-api)
* [Admin API reference](https://platform.claude.com/docs/en/api/organization)
* [Workspaces](https://platform.claude.com/docs/en/manage-claude/workspaces)
* [Usage and Cost Analytics API](https://platform.claude.com/docs/en/manage-claude/usage-cost-analytics-api)