---
title: Spend Limits API
url: https://platform.claude.com/docs/en/manage-claude/spend-limits-api
description: Set a spend limit on each Claude Enterprise member, see where each member's spend limit is inherited from, and review or act on members' requests for a higher limit.
---

The Spend Limits API lets you set a spend limit on each Claude Enterprise member, see where each member’s spend limit is inherited from, and review or act on members’ requests for a higher limit.

For per-user and time-bucketed usage and cost *reporting*, see [Analytics APIs](https://platform.claude.com/docs/en/manage-claude/analytics-api) or the [Usage and Cost Analytics API](https://platform.claude.com/docs/en/manage-claude/usage-cost-analytics-api).

<Check>
  **Enterprise Admin API key required**

  These endpoints require an Enterprise Admin API key. `GET` endpoints need the `read:spend_limits` scope, and `POST` and `DELETE` endpoints need the `write:spend_limits` scope.
</Check>

Your primary owner creates the key in claude.ai and selects its scopes. See [Create a key for a Claude Enterprise organization](https://platform.claude.com/docs/en/manage-claude/admin-api-keys#create-a-key-for-a-claude-enterprise-organization) on the Admin API keys and tokens page. In a cURL request, pass the key in the `x-api-key` header, together with the `anthropic-version` header ([API versions](https://platform.claude.com/docs/en/api/versioning)).

<Note>
  The Spend Limits API is available to Claude Enterprise organizations only. It is not available to Claude Platform (Claude Console) organizations.
</Note>

## Overview

The API exposes eight endpoints across two resources:

| Resource | Endpoints | Use for |
| ----- | ----- | ----- |
| **Spend limits** | `GET /v1/organizations/spend_limits/effective`<br />`GET /v1/organizations/spend_limits/{spend_limit_id}`<br />`POST /v1/organizations/spend_limits`<br />`DELETE /v1/organizations/spend_limits/{spend_limit_id}` | Read each member’s effective spend limit and period-to-date spend; set or clear a per-user override. |
| **Spend limit increase requests** | `GET /v1/organizations/spend_limit_increase_requests`<br />`GET /v1/organizations/spend_limit_increase_requests/{id}`<br />`POST /v1/organizations/spend_limit_increase_requests/{id}/approve`<br />`POST /v1/organizations/spend_limit_increase_requests/{id}/deny` | List members’ requests for a higher spend limit, with the context needed to decide; approve or deny each request. |

## Prerequisites

Your organization must be on a Claude Enterprise plan. See [How am I billed for my Enterprise plan?](https://support.claude.com/en/articles/11526368) to find out whether your plan is usage-based or seat-based.

* **Usage-based Enterprise plans:** You don’t need to set up [usage credits](https://support.claude.com/en/articles/12005970).
* **Seat-based Enterprise plans:** Turn on usage credits in [claude.ai Organization settings](https://claude.ai/admin-settings/usage). The toggle is labeled **Turn on usage credits** or **Enable extra usage**. For the steps, see [Manage usage credits for Team and seat-based Enterprise plans](https://support.claude.com/en/articles/12005970). If you can’t turn on the toggle, ask your primary owner, an organization owner, or your Anthropic account team for help.

The SDK exposes these endpoints under `client.beta.organization.spend_limits` (typescript: `client.beta.organization.spendLimits`; csharp, go: `client.Beta.Organization.SpendLimits`; java: `client.beta().organization().spendLimits()`; php: `$client->beta->organization->spendLimits`; rust: `client.beta().organization().spend_limits()`), and the `ant` CLI under `ant beta:organization:spend-limits`. Both send the `anthropic-version` header for you. The examples read the Admin API key from the `ANTHROPIC_API_KEY` environment variable. The SDK and the CLI fetch more pages for you as you go through the results, so `limit` sets the page size, not the total (see [Pagination](https://platform.claude.com/docs/en/manage-claude/spend-limits-api#pagination)).

## Quick start

List every member’s effective monthly spend limit and period-to-date spend:

<CodeGroup>
  ```bash cURL
  curl "https://api.anthropic.com/v1/organizations/spend_limits/effective?limit=20" \
    -H "x-api-key: $ANTHROPIC_API_KEY" \
    -H "anthropic-version: 2026-10-21"
  ```

  ```bash CLI
  ant beta:organization:spend-limits:effective list --limit 20
  ```

  ```python Python
  client = anthropic.Anthropic()

  effective_limits = client.beta.organization.spend_limits.effective.list(limit=20)

  for effective_limit in effective_limits:
      scope = effective_limit.scope
      if scope.type == "user":
          amount = effective_limit.amount or "unlimited"
          print(f"{scope.user_id}: {effective_limit.period_to_date_spend} of {amount}")
  ```

  ```typescript TypeScript
  const client = new Anthropic();

  const effectiveLimits = await client.beta.organization.spendLimits.effective.list({
    limit: 20
  });

  for await (const effectiveLimit of effectiveLimits) {
    const { scope } = effectiveLimit;
    if (scope.type === "user") {
      const amount = effectiveLimit.amount ?? "unlimited";
      console.log(`${scope.user_id}: ${effectiveLimit.period_to_date_spend} of ${amount}`);
    }
  }
  ```

  ```csharp C#
  AnthropicClient client = new();

  var page = await client.Beta.Organization.SpendLimits.Effective.List(
      new() { Limit = 20 }
  );

  await foreach (var effectiveLimit in page.Paginate())
  {
      if (effectiveLimit.Scope.TryPickBetaSpendLimitUser(out var userScope))
      {
          var amount = effectiveLimit.Amount ?? "unlimited";
          Console.WriteLine($"{userScope.UserID}: {effectiveLimit.PeriodToDateSpend} of {amount}");
      }
  }
  ```

  ```go Go
  client := anthropic.NewClient()

  effectiveLimits := client.Beta.Organization.SpendLimits.Effective.ListAutoPaging(context.Background(), anthropic.BetaOrganizationSpendLimitEffectiveListParams{
  	Limit: anthropic.Int(20),
  })

  for effectiveLimits.Next() {
  	effectiveLimit := effectiveLimits.Current()
  	if userScope, ok := effectiveLimit.Scope.AsAny().(anthropic.BetaSpendLimitUserScope); ok {
  		amount := effectiveLimit.Amount
  		if !effectiveLimit.JSON.Amount.Valid() {
  			amount = "unlimited"
  		}
  		fmt.Printf("%s: %s of %s\n", userScope.UserID, effectiveLimit.PeriodToDateSpend, amount)
  	}
  }
  if err := effectiveLimits.Err(); err != nil {
  	log.Fatal(err)
  }
  ```

  ```java Java
  import com.anthropic.models.beta.organization.spendlimits.effective.EffectiveListParams;

  void main() {
      AnthropicClient client = AnthropicOkHttpClient.fromEnv();

      var params = EffectiveListParams.builder()
          .limit(20)
          .build();
      var effectiveLimits = client.beta().organization().spendLimits().effective().list(params);

      for (var effectiveLimit : effectiveLimits.autoPager()) {
          var amount = effectiveLimit.amount().orElse("unlimited");
          effectiveLimit.scope().user().ifPresent(userScope ->
              IO.println(userScope.userId() + ": " + effectiveLimit.periodToDateSpend() + " of " + amount)
          );
      }
  }
  ```

  ```php PHP
  use Anthropic\Beta\Organization\SpendLimits\SpendLimitUserScope;
  // ...

  $client = new Client();

  $effectiveLimits = $client->beta->organization->spendLimits->effective->list(limit: 20);

  foreach ($effectiveLimits->pagingEachItem() as $effectiveLimit) {
      $scope = $effectiveLimit->scope;
      if ($scope instanceof SpendLimitUserScope) {
          $amount = $effectiveLimit->amount ?? 'unlimited';
          echo "{$scope->userID}: {$effectiveLimit->periodToDateSpend} of {$amount}\n";
      }
  }
  ```

  ```ruby Ruby
  client = Anthropic::Client.new

  page = client.beta.organization.spend_limits.effective.list(limit: 20)

  page.auto_paging_each do |effective_limit|
    scope = effective_limit.scope
    if scope.is_a?(Anthropic::Models::Beta::Organization::BetaSpendLimitUserScope)
      amount = effective_limit.amount || "unlimited"
      puts "#{scope.user_id}: #{effective_limit.period_to_date_spend} of #{amount}"
    end
  end
  ```

  ```rust Rust
  // cargo add anthropic --features admin
  let client = Client::from_env()?;

  let params = EffectiveListParams::new().limit(20);
  let mut effective_limits = client
      .beta()
      .organization()
      .spend_limits()
      .effective()
      .list(params)
      .auto_pager();

  while let Some(effective_limit) = effective_limits.try_next().await? {
      if let BetaSpendSummaryScope::User(scope) = effective_limit.scope {
          let spend = effective_limit.period_to_date_spend;
          let amount = effective_limit.amount.as_deref().unwrap_or("unlimited");
          println!("{}: {spend} of {amount}", scope.user_id);
      }
  }
  ```
</CodeGroup>

## Key concepts

### The spend limit hierarchy

An **effective spend limit** applies to each member’s spend, resolved from a hierarchy of scope levels. When a member has no per-user override, they inherit the spend limit configured for their group (if your organization uses group-based limits), their seat tier, or the organization-wide default. A group spend limit is a per-member default: each member inheriting it is gated against their own spend, not a pooled group budget.

Reading `GET /v1/organizations/spend_limits/effective` returns every current member with their resolved effective spend limit, where that limit was resolved from (`source`), and their period-to-date spend. Setting a per-user override with `POST /v1/organizations/spend_limits` pins a member to a specific spend limit regardless of what they would otherwise inherit. Deleting the override returns them to the inherited spend limit (or leaves them unlimited if none exists).

The `source` field on each member’s row tells you which level their spend limit resolved from: `user` (a per-user override), `seat_tier`, `rbac_group`, or `organization`. Treat scope types as an open set; fall through on unknown values rather than failing.

### Period

`period` is the recurring window over which the spend limit is enforced and spend resets. A spend limit is identified by its `(scope, period)` pair. The only supported period is `monthly`; monthly spend resets at 00:00 UTC on the first of each calendar month. Treat `period` as an open set.

### Amounts and currency

All monetary values are strings in **minor units of the organization’s billing currency** (cents, for USD). For example, `"50000"` represents $500.00 USD. Parse as a decimal and divide by 100 to display dollars; avoid binary floating-point for large values.

`amount` is **nullable**. In a member’s effective row, `null` means **unlimited** (no spend limit) and `"0"` means the member cannot use Claude beyond their plan’s included usage. On a configured spend-limit row (as returned by `GET /v1/organizations/spend_limits/{id}`), `null` only means no numeric spend limit is set; read the member’s effective row to distinguish unlimited from included-usage-only.

`period_to_date_spend` is the member’s spend accrued since the start of the current `period`, in the same minor-unit format; it might include a fractional part (for example, `"41280.125"`). It might read as `"0"` if the spend reading is temporarily unavailable; treat it as informational, not transactional.

### Increase request lifecycle

A **spend limit increase request** is created when a member clicks **Request more usage** in claude.ai. Requests are not created through this API. A request’s `status` is one of:

| Status | Meaning |
| ----- | ----- |
| `pending` | Awaiting admin action. The request normally carries a live `spend_summary` so you can see the member’s current effective spend limit and period-to-date spend while deciding; `spend_summary` might be `null` if it could not be computed. |
| `approved` | The request was resolved with approval: either an admin approved it explicitly, another admin action raised the member’s spend limit, or Anthropic support raised a spend limit on the organization’s behalf. `spend_summary` is `null`. |
| `denied` | An admin declined. `spend_summary` is `null`. The member can send a new request right away; only a `pending` request blocks a new one. An admin can still raise the member’s spend limit directly at any time. |

Both `approved` and `denied` are terminal. A member has at most one `pending` request at a time.

Approving with `POST /v1/organizations/spend_limit_increase_requests/{id}/approve` writes the same per-user spend limit row that `POST /v1/organizations/spend_limits` writes. Setting a spend limit directly does **not** transition a pending request; use the approve endpoint to resolve a request.

By default, Anthropic emails the member when their request is approved or denied. Pass `suppress_notification: true` on approve or deny to suppress that email (for example, when your own system notifies the member).

## Versioning

Send the `anthropic-version` header on every request; see [API versions](https://platform.claude.com/docs/en/api/versioning) for the available versions.

## Rate limiting

All eight endpoints share a single per-organization limit of **60 requests per minute**. Requests over the limit return **429 Too Many Requests**.

## Pagination

`GET /v1/organizations/spend_limits/effective` and `GET /v1/organizations/spend_limit_increase_requests` are paginated with an **opaque cursor**. The first request returns up to `limit` rows plus a `next_page` cursor; pass that cursor unchanged as the `page` parameter on the next request, and repeat until `next_page` is `null`.

**Do not change query parameters mid-sequence.** Cursors are bound to the filters that issued them. If you change `user_ids[]`, `period[]`, `status[]`, or `actor_ids[]` and pass an old cursor, you’ll get a 400 with *“cursor does not match current query parameters”*. Start a new sequence from the first page instead.

## Serializing list parameters

List parameters use bracket notation: repeat the parameter name with `[]` for each value.

```text wrap
user_ids[]=user_01AbCdEfGh&user_ids[]=user_01JkLmNoPq
```

## Error responses

Error responses follow the standard shape documented in [Claude API errors](https://platform.claude.com/docs/en/api/errors). Quote the `request_id` from the response body when contacting support.

## Spend limits

### List each member’s effective spend limit

`GET /v1/organizations/spend_limits/effective` returns one row per current member, reflecting each member’s effective spend limit, its `source` in the scope hierarchy, and their `period_to_date_spend`. Requires the `read:spend_limits` scope.

For complete parameter details and response schemas, see [List effective spend limits](https://platform.claude.com/docs/en/api/beta/organization/spend_limits/effective/list) in the API reference.

<CodeGroup>
  ```bash cURL
  curl "https://api.anthropic.com/v1/organizations/spend_limits/effective?limit=20" \
    -H "x-api-key: $ANTHROPIC_API_KEY" \
    -H "anthropic-version: 2026-10-21"
  ```

  ```bash CLI
  ant beta:organization:spend-limits:effective list --limit 20
  ```

  ```python Python
  client = anthropic.Anthropic()

  effective_limits = client.beta.organization.spend_limits.effective.list(limit=20)

  for effective_limit in effective_limits:
      scope = effective_limit.scope
      if scope.type == "user":
          amount = effective_limit.amount or "unlimited"
          print(f"{scope.user_id}: {effective_limit.period_to_date_spend} of {amount}")
  ```

  ```typescript TypeScript
  const client = new Anthropic();

  const effectiveLimits = await client.beta.organization.spendLimits.effective.list({
    limit: 20
  });

  for await (const effectiveLimit of effectiveLimits) {
    const { scope } = effectiveLimit;
    if (scope.type === "user") {
      const amount = effectiveLimit.amount ?? "unlimited";
      console.log(`${scope.user_id}: ${effectiveLimit.period_to_date_spend} of ${amount}`);
    }
  }
  ```

  ```csharp C#
  AnthropicClient client = new();

  var page = await client.Beta.Organization.SpendLimits.Effective.List(
      new() { Limit = 20 }
  );

  await foreach (var effectiveLimit in page.Paginate())
  {
      if (effectiveLimit.Scope.TryPickBetaSpendLimitUser(out var userScope))
      {
          var amount = effectiveLimit.Amount ?? "unlimited";
          Console.WriteLine($"{userScope.UserID}: {effectiveLimit.PeriodToDateSpend} of {amount}");
      }
  }
  ```

  ```go Go
  client := anthropic.NewClient()

  effectiveLimits := client.Beta.Organization.SpendLimits.Effective.ListAutoPaging(context.Background(), anthropic.BetaOrganizationSpendLimitEffectiveListParams{
  	Limit: anthropic.Int(20),
  })

  for effectiveLimits.Next() {
  	effectiveLimit := effectiveLimits.Current()
  	if userScope, ok := effectiveLimit.Scope.AsAny().(anthropic.BetaSpendLimitUserScope); ok {
  		amount := effectiveLimit.Amount
  		if !effectiveLimit.JSON.Amount.Valid() {
  			amount = "unlimited"
  		}
  		fmt.Printf("%s: %s of %s\n", userScope.UserID, effectiveLimit.PeriodToDateSpend, amount)
  	}
  }
  if err := effectiveLimits.Err(); err != nil {
  	log.Fatal(err)
  }
  ```

  ```java Java
  import com.anthropic.models.beta.organization.spendlimits.effective.EffectiveListParams;

  void main() {
      AnthropicClient client = AnthropicOkHttpClient.fromEnv();

      var params = EffectiveListParams.builder()
          .limit(20)
          .build();
      var effectiveLimits = client.beta().organization().spendLimits().effective().list(params);

      for (var effectiveLimit : effectiveLimits.autoPager()) {
          var amount = effectiveLimit.amount().orElse("unlimited");
          effectiveLimit.scope().user().ifPresent(userScope ->
              IO.println(userScope.userId() + ": " + effectiveLimit.periodToDateSpend() + " of " + amount)
          );
      }
  }
  ```

  ```php PHP
  use Anthropic\Beta\Organization\SpendLimits\SpendLimitUserScope;
  // ...

  $client = new Client();

  $effectiveLimits = $client->beta->organization->spendLimits->effective->list(limit: 20);

  foreach ($effectiveLimits->pagingEachItem() as $effectiveLimit) {
      $scope = $effectiveLimit->scope;
      if ($scope instanceof SpendLimitUserScope) {
          $amount = $effectiveLimit->amount ?? 'unlimited';
          echo "{$scope->userID}: {$effectiveLimit->periodToDateSpend} of {$amount}\n";
      }
  }
  ```

  ```ruby Ruby
  client = Anthropic::Client.new

  page = client.beta.organization.spend_limits.effective.list(limit: 20)

  page.auto_paging_each do |effective_limit|
    scope = effective_limit.scope
    if scope.is_a?(Anthropic::Models::Beta::Organization::BetaSpendLimitUserScope)
      amount = effective_limit.amount || "unlimited"
      puts "#{scope.user_id}: #{effective_limit.period_to_date_spend} of #{amount}"
    end
  end
  ```

  ```rust Rust
  let client = Client::from_env()?;

  let params = EffectiveListParams::new().limit(20);
  let mut effective_limits = client
      .beta()
      .organization()
      .spend_limits()
      .effective()
      .list(params)
      .auto_pager();

  while let Some(effective_limit) = effective_limits.try_next().await? {
      if let BetaSpendSummaryScope::User(scope) = effective_limit.scope {
          let spend = effective_limit.period_to_date_spend;
          let amount = effective_limit.amount.as_deref().unwrap_or("unlimited");
          println!("{}: {spend} of {amount}", scope.user_id);
      }
  }
  ```
</CodeGroup>

```json
{
  "data": [
    {
      "scope": { "type": "user", "user_id": "user_01AbCdEfGh" },
      "actor": {
        "type": "user_actor",
        "user_id": "user_01AbCdEfGh",
        "name": "Jane Smith",
        "email_address": "jane@example.com",
        "deleted": false
      },
      "amount": "50000",
      "currency": "USD",
      "period": "monthly",
      "source": { "type": "seat_tier", "seat_tier": "enterprise_standard" },
      "spend_limit_id": "spl_01XyZaBcDeFgHiJkLmNoPq",
      "period_to_date_spend": "31402.5"
    }
  ],
  "next_page": "page_..."
}
```

### Get a single spend limit

`GET /v1/organizations/spend_limits/{spend_limit_id}` returns one configured spend limit by ID. Use it to inspect the row that a `spend_limit_id` field referenced. Requires the `read:spend_limits` scope.

For complete parameter details and response schemas, see [Retrieve a spend limit](https://platform.claude.com/docs/en/api/beta/organization/spend_limits/retrieve) in the API reference.

<CodeGroup>
  ```bash cURL
  curl "https://api.anthropic.com/v1/organizations/spend_limits/spl_01AbCdEfGhIjKlMnOpQrSt" \
    -H "x-api-key: $ANTHROPIC_API_KEY" \
    -H "anthropic-version: 2026-10-21"
  ```

  ```bash CLI
  ant beta:organization:spend-limits retrieve \
    --spend-limit-id spl_01AbCdEfGhIjKlMnOpQrSt
  ```

  ```python Python
  client = anthropic.Anthropic()

  spend_limit = client.beta.organization.spend_limits.retrieve(
      "spl_01AbCdEfGhIjKlMnOpQrSt"
  )

  amount = spend_limit.amount or "none"
  print(f"id: {spend_limit.id}")
  print(f"amount: {amount}")
  ```

  ```typescript TypeScript
  const client = new Anthropic();

  const spendLimit = await client.beta.organization.spendLimits.retrieve(
    "spl_01AbCdEfGhIjKlMnOpQrSt"
  );

  const amount = spendLimit.amount ?? "none";
  console.log(`id: ${spendLimit.id}`);
  console.log(`amount: ${amount}`);
  ```

  ```csharp C#
  AnthropicClient client = new();

  var spendLimit = await client.Beta.Organization.SpendLimits.Retrieve(
      "spl_01AbCdEfGhIjKlMnOpQrSt"
  );

  var amount = spendLimit.Amount ?? "none";
  Console.WriteLine($"id: {spendLimit.ID}");
  Console.WriteLine($"amount: {amount}");
  ```

  ```go Go
  client := anthropic.NewClient()

  spendLimit, err := client.Beta.Organization.SpendLimits.Get(context.Background(), "spl_01AbCdEfGhIjKlMnOpQrSt")
  if err != nil {
  	log.Fatal(err)
  }

  amount := spendLimit.Amount
  if !spendLimit.JSON.Amount.Valid() {
  	amount = "none"
  }

  fmt.Printf("id: %s\n", spendLimit.ID)
  fmt.Printf("amount: %s\n", amount)
  ```

  ```java Java
  AnthropicClient client = AnthropicOkHttpClient.fromEnv();

  var spendLimit = client.beta().organization().spendLimits()
      .retrieve("spl_01AbCdEfGhIjKlMnOpQrSt");

  var amount = spendLimit.amount().orElse("none");
  IO.println("id: " + spendLimit.id());
  IO.println("amount: " + amount);
  ```

  ```php PHP
  $client = new Client();

  $spendLimit = $client->beta->organization->spendLimits->retrieve('spl_01AbCdEfGhIjKlMnOpQrSt');

  $amount = $spendLimit->amount ?? 'none';
  echo "id: {$spendLimit->id}\n";
  echo "amount: {$amount}\n";
  ```

  ```ruby Ruby
  client = Anthropic::Client.new

  spend_limit = client.beta.organization.spend_limits.retrieve("spl_01AbCdEfGhIjKlMnOpQrSt")

  amount = spend_limit.amount || "none"
  puts "id: #{spend_limit.id}"
  puts "amount: #{amount}"
  ```

  ```rust Rust
  let client = Client::from_env()?;

  let spend_limit = client
      .beta()
      .organization()
      .spend_limits()
      .retrieve("spl_01AbCdEfGhIjKlMnOpQrSt")
      .await?;

  let amount = spend_limit.amount.as_deref().unwrap_or("none");
  println!("id: {}", spend_limit.id);
  println!("amount: {amount}");
  ```
</CodeGroup>

### Set a per-user override

`POST /v1/organizations/spend_limits` sets a per-user spend limit override. This is an upsert keyed on `(scope, period)`: setting a limit for a user and period that already has one overwrites it in place. This endpoint accepts only `scope.type: "user"`; seat-tier, group, and organization-level defaults are configured in claude.ai settings. Requires the `write:spend_limits` scope.

For complete parameter details and response schemas, see [Create a spend limit](https://platform.claude.com/docs/en/api/beta/organization/spend_limits/set) in the API reference.

<CodeGroup>
  ```bash cURL
  curl -X POST "https://api.anthropic.com/v1/organizations/spend_limits" \
    -H "content-type: application/json" \
    -H "x-api-key: $ANTHROPIC_API_KEY" \
    -H "anthropic-version: 2026-10-21" \
    -d '{
      "scope": {"type": "user", "user_id": "user_01AbCdEfGh"},
      "amount": "75000"
    }'
  ```

  ```bash CLI
  ant beta:organization:spend-limits set \
    --scope '{type: user, user_id: user_01AbCdEfGh}' \
    --amount 75000
  ```

  ```python Python
  client = anthropic.Anthropic()

  spend_limit = client.beta.organization.spend_limits.set(
      scope={"type": "user", "user_id": "user_01AbCdEfGh"}, amount="75000"
  )

  print(f"id: {spend_limit.id}")
  print(f"amount: {spend_limit.amount}")
  ```

  ```typescript TypeScript
  const client = new Anthropic();

  const spendLimit = await client.beta.organization.spendLimits.set({
    scope: { type: "user", user_id: "user_01AbCdEfGh" },
    amount: "75000"
  });

  console.log(`id: ${spendLimit.id}`);
  console.log(`amount: ${spendLimit.amount}`);
  ```

  ```csharp C#
  using Anthropic.Models.Beta.Organization.SpendLimits;

  AnthropicClient client = new();

  var spendLimit = await client.Beta.Organization.SpendLimits.Set(
      new()
      {
          Scope = new BetaSpendLimitUserScope("user_01AbCdEfGh"),
          Amount = "75000",
      }
  );

  Console.WriteLine($"id: {spendLimit.ID}");
  Console.WriteLine($"amount: {spendLimit.Amount}");
  ```

  ```go Go
  client := anthropic.NewClient()

  spendLimit, err := client.Beta.Organization.SpendLimits.Set(context.Background(), anthropic.BetaOrganizationSpendLimitSetParams{
  	Scope: anthropic.BetaOrganizationSpendLimitSetParamsScopeUnion{
  		OfUser: &anthropic.BetaSpendLimitUserScopeParam{UserID: "user_01AbCdEfGh"},
  	},
  	Amount: anthropic.String("75000"),
  })
  if err != nil {
  	log.Fatal(err)
  }

  fmt.Printf("id: %s\n", spendLimit.ID)
  fmt.Printf("amount: %s\n", spendLimit.Amount)
  ```

  ```java Java
  import com.anthropic.models.beta.organization.spendlimits.SpendLimitSetParams;

  void main() {
      AnthropicClient client = AnthropicOkHttpClient.fromEnv();

      var params = SpendLimitSetParams.builder()
          .userScope("user_01AbCdEfGh")
          .amount("75000")
          .build();
      var spendLimit = client.beta().organization().spendLimits().set(params);

      IO.println("id: " + spendLimit.id());
      IO.println("amount: " + spendLimit.amount().orElseThrow());
  }
  ```

  ```php PHP
  use Anthropic\Beta\Organization\SpendLimits\SpendLimitUserScope;
  // ...

  $client = new Client();

  $spendLimit = $client->beta->organization->spendLimits->set(
      scope: SpendLimitUserScope::with(userID: 'user_01AbCdEfGh'),
      amount: '75000',
  );

  echo "id: {$spendLimit->id}\n";
  echo "amount: {$spendLimit->amount}\n";
  ```

  ```ruby Ruby
  client = Anthropic::Client.new

  spend_limit = client.beta.organization.spend_limits.set(
    scope: { type: :user, user_id: "user_01AbCdEfGh" },
    amount: "75000"
  )

  puts "id: #{spend_limit.id}"
  puts "amount: #{spend_limit.amount}"
  ```

  ```rust Rust
  use anthropic::{
      Client,
      types::beta::organization::spend_limits::{SpendLimitSetParams, SpendLimitSetScope},
  };

  #[tokio::main]
  async fn main() -> anthropic::Result<()> {
      let client = Client::from_env()?;

      let params = SpendLimitSetParams::builder()
          .scope(SpendLimitSetScope::user("user_01AbCdEfGh"))
          .amount("75000")
          .build();
      let spend_limit = client
          .beta()
          .organization()
          .spend_limits()
          .set(params)
          .await?;

      println!("id: {}", spend_limit.id);
      println!(
          "amount: {}",
          spend_limit.amount.as_deref().unwrap_or("none")
      );
      Ok(())
  }
  ```
</CodeGroup>

```json
{
  "type": "spend_limit",
  "id": "spl_01RsTuVwXyZaBcDeFgHiJk",
  "created_at": "2026-05-11T10:02:44Z",
  "updated_at": "2026-05-11T10:02:44Z",
  "scope": { "type": "user", "user_id": "user_01AbCdEfGh" },
  "amount": "75000",
  "currency": "USD",
  "period": "monthly"
}
```

### Remove a per-user override

`DELETE /v1/organizations/spend_limits/{spend_limit_id}` removes a per-user override, after which the member falls back to any inherited seat-tier, group, or organization default. Seat-tier, group, and organization-level rows cannot be deleted through this endpoint. Requires the `write:spend_limits` scope.

For complete parameter details and response schemas, see [Delete a spend limit](https://platform.claude.com/docs/en/api/beta/organization/spend_limits/delete) in the API reference.

<CodeGroup>
  ```bash cURL
  curl -X DELETE "https://api.anthropic.com/v1/organizations/spend_limits/spl_01RsTuVwXyZaBcDeFgHiJk" \
    -H "x-api-key: $ANTHROPIC_API_KEY" \
    -H "anthropic-version: 2026-10-21"
  ```

  ```bash CLI
  ant beta:organization:spend-limits delete \
    --spend-limit-id spl_01RsTuVwXyZaBcDeFgHiJk
  ```

  ```python Python
  client = anthropic.Anthropic()

  deleted_spend_limit = client.beta.organization.spend_limits.delete(
      "spl_01RsTuVwXyZaBcDeFgHiJk"
  )

  print(f"id: {deleted_spend_limit.id}")
  ```

  ```typescript TypeScript
  const client = new Anthropic();

  const deletedSpendLimit = await client.beta.organization.spendLimits.delete(
    "spl_01RsTuVwXyZaBcDeFgHiJk"
  );

  console.log(`id: ${deletedSpendLimit.id}`);
  ```

  ```csharp C#
  AnthropicClient client = new();

  var deletedSpendLimit = await client.Beta.Organization.SpendLimits.Delete(
      "spl_01RsTuVwXyZaBcDeFgHiJk"
  );

  Console.WriteLine($"id: {deletedSpendLimit.ID}");
  ```

  ```go Go
  client := anthropic.NewClient()

  deletedSpendLimit, err := client.Beta.Organization.SpendLimits.Delete(context.Background(), "spl_01RsTuVwXyZaBcDeFgHiJk")
  if err != nil {
  	log.Fatal(err)
  }

  fmt.Printf("id: %s\n", deletedSpendLimit.ID)
  ```

  ```java Java
  AnthropicClient client = AnthropicOkHttpClient.fromEnv();

  var deletedSpendLimit = client.beta().organization().spendLimits()
      .delete("spl_01RsTuVwXyZaBcDeFgHiJk");

  IO.println("id: " + deletedSpendLimit.id());
  ```

  ```php PHP
  $client = new Client();

  $deletedSpendLimit = $client->beta->organization->spendLimits->delete('spl_01RsTuVwXyZaBcDeFgHiJk');

  echo "id: {$deletedSpendLimit->id}\n";
  ```

  ```ruby Ruby
  client = Anthropic::Client.new

  deleted_spend_limit = client.beta.organization.spend_limits.delete("spl_01RsTuVwXyZaBcDeFgHiJk")

  puts "id: #{deleted_spend_limit.id}"
  ```

  ```rust Rust
  let client = Client::from_env()?;

  let deleted_spend_limit = client
      .beta()
      .organization()
      .spend_limits()
      .delete("spl_01RsTuVwXyZaBcDeFgHiJk")
      .await?;

  println!("id: {}", deleted_spend_limit.spend_limit_id);
  ```
</CodeGroup>

## Spend limit increase requests

### List increase requests

`GET /v1/organizations/spend_limit_increase_requests` lists requests, most recent first. Filter by `status[]` (`pending`, `approved`, `denied`) and `actor_ids[]`. The list excludes requests whose requester is no longer a member of the organization. Requires the `read:spend_limits` scope.

For complete parameter details and response schemas, see [List spend limit increase requests](https://platform.claude.com/docs/en/api/beta/organization/spend_limits/increase_requests/list) in the API reference.

<CodeGroup>
  ```bash cURL
  curl -g "https://api.anthropic.com/v1/organizations/spend_limit_increase_requests?status[]=pending&limit=50" \
    -H "x-api-key: $ANTHROPIC_API_KEY" \
    -H "anthropic-version: 2026-10-21"
  ```

  ```bash CLI
  ant beta:organization:spend-limits:increase-requests list \
    --status pending \
    --limit 50
  ```

  ```python Python
  client = anthropic.Anthropic()

  increase_requests = client.beta.organization.spend_limits.increase_requests.list(
      status=["pending"], limit=50
  )

  for increase_request in increase_requests:
      print(f"{increase_request.id}: {increase_request.status}")
  ```

  ```typescript TypeScript
  const client = new Anthropic();

  const increaseRequests = await client.beta.organization.spendLimits.increaseRequests.list({
    status: ["pending"],
    limit: 50
  });

  for await (const increaseRequest of increaseRequests) {
    console.log(`${increaseRequest.id}: ${increaseRequest.status}`);
  }
  ```

  ```csharp C#
  using Anthropic.Models.Beta.Organization.SpendLimits.IncreaseRequests;

  AnthropicClient client = new();

  var page = await client.Beta.Organization.SpendLimits.IncreaseRequests.List(
      new() { Status = [BetaSpendLimitIncreaseRequestStatus.Pending], Limit = 50 }
  );

  await foreach (var increaseRequest in page.Paginate())
  {
      Console.WriteLine($"{increaseRequest.ID}: {increaseRequest.Status.Raw()}");
  }
  ```

  ```go Go
  client := anthropic.NewClient()

  increaseRequests := client.Beta.Organization.SpendLimits.IncreaseRequests.ListAutoPaging(context.Background(), anthropic.BetaOrganizationSpendLimitIncreaseRequestListParams{
  	Status: []anthropic.BetaSpendLimitIncreaseRequestStatus{anthropic.BetaSpendLimitIncreaseRequestStatusPending},
  	Limit:  anthropic.Int(50),
  })

  for increaseRequests.Next() {
  	increaseRequest := increaseRequests.Current()
  	fmt.Printf("%s: %s\n", increaseRequest.ID, increaseRequest.Status)
  }
  if err := increaseRequests.Err(); err != nil {
  	log.Fatal(err)
  }
  ```

  ```java Java
  import com.anthropic.models.beta.organization.spendlimits.increaserequests.BetaSpendLimitIncreaseRequestStatus;
  import com.anthropic.models.beta.organization.spendlimits.increaserequests.IncreaseRequestListParams;

  void main() {
      AnthropicClient client = AnthropicOkHttpClient.fromEnv();

      var params = IncreaseRequestListParams.builder()
          .addStatus(BetaSpendLimitIncreaseRequestStatus.PENDING)
          .limit(50)
          .build();
      var increaseRequests = client.beta().organization().spendLimits().increaseRequests().list(params);

      for (var increaseRequest : increaseRequests.autoPager()) {
          IO.println(increaseRequest.id() + ": " + increaseRequest.status().asString());
      }
  }
  ```

  ```php PHP
  $client = new Client();

  $increaseRequests = $client->beta->organization->spendLimits->increaseRequests->list(
      status: ['pending'],
      limit: 50,
  );

  foreach ($increaseRequests->pagingEachItem() as $increaseRequest) {
      echo "{$increaseRequest->id}: {$increaseRequest->status}\n";
  }
  ```

  ```ruby Ruby
  client = Anthropic::Client.new

  page = client.beta.organization.spend_limits.increase_requests.list(status: [:pending], limit: 50)

  page.auto_paging_each do |increase_request|
    puts "#{increase_request.id}: #{increase_request.status}"
  end
  ```

  ```rust Rust
  use anthropic::{
      Client,
      types::beta::organization::spend_limits::increase_requests::{
          BetaSpendLimitIncreaseRequestStatus, IncreaseRequestListParams,
      },
  };

  #[tokio::main]
  async fn main() -> anthropic::Result<()> {
      let client = Client::from_env()?;

      let params = IncreaseRequestListParams::new()
          .status([BetaSpendLimitIncreaseRequestStatus::Pending])
          .limit(50);
      let mut increase_requests = client
          .beta()
          .organization()
          .spend_limits()
          .increase_requests()
          .list(params)
          .auto_pager();

      while let Some(increase_request) = increase_requests.try_next().await? {
          println!("{}: {}", increase_request.id, increase_request.status);
      }
      Ok(())
  }
  ```
</CodeGroup>

Each pending request carries a live `spend_summary` showing the requester’s current effective spend limit and period-to-date spend, enough to decide without a separate lookup.

### Get a single increase request

`GET /v1/organizations/spend_limit_increase_requests/{id}` returns one request by ID. Requires the `read:spend_limits` scope.

For complete parameter details and response schemas, see [Retrieve a spend limit increase request](https://platform.claude.com/docs/en/api/beta/organization/spend_limits/increase_requests/retrieve) in the API reference.

<CodeGroup>
  ```bash cURL
  curl "https://api.anthropic.com/v1/organizations/spend_limit_increase_requests/slir_01AbCdEfGhIjKlMnOpQrSt" \
    -H "x-api-key: $ANTHROPIC_API_KEY" \
    -H "anthropic-version: 2026-10-21"
  ```

  ```bash CLI
  ant beta:organization:spend-limits:increase-requests retrieve \
    --spend-limit-increase-request-id slir_01AbCdEfGhIjKlMnOpQrSt
  ```

  ```python Python
  client = anthropic.Anthropic()

  increase_request = client.beta.organization.spend_limits.increase_requests.retrieve(
      "slir_01AbCdEfGhIjKlMnOpQrSt"
  )

  print(f"id: {increase_request.id}")
  print(f"status: {increase_request.status}")
  ```

  ```typescript TypeScript
  const client = new Anthropic();

  const increaseRequest = await client.beta.organization.spendLimits.increaseRequests.retrieve(
    "slir_01AbCdEfGhIjKlMnOpQrSt"
  );

  console.log(`id: ${increaseRequest.id}`);
  console.log(`status: ${increaseRequest.status}`);
  ```

  ```csharp C#
  AnthropicClient client = new();

  var increaseRequest = await client.Beta.Organization.SpendLimits.IncreaseRequests.Retrieve(
      "slir_01AbCdEfGhIjKlMnOpQrSt"
  );

  Console.WriteLine($"id: {increaseRequest.ID}");
  Console.WriteLine($"status: {increaseRequest.Status.Raw()}");
  ```

  ```go Go
  client := anthropic.NewClient()

  increaseRequest, err := client.Beta.Organization.SpendLimits.IncreaseRequests.Get(context.Background(), "slir_01AbCdEfGhIjKlMnOpQrSt")
  if err != nil {
  	log.Fatal(err)
  }

  fmt.Printf("id: %s\n", increaseRequest.ID)
  fmt.Printf("status: %s\n", increaseRequest.Status)
  ```

  ```java Java
  AnthropicClient client = AnthropicOkHttpClient.fromEnv();

  var increaseRequest = client.beta().organization().spendLimits().increaseRequests()
      .retrieve("slir_01AbCdEfGhIjKlMnOpQrSt");

  IO.println("id: " + increaseRequest.id());
  IO.println("status: " + increaseRequest.status().asString());
  ```

  ```php PHP
  $client = new Client();

  $increaseRequest = $client->beta->organization->spendLimits->increaseRequests->retrieve(
      'slir_01AbCdEfGhIjKlMnOpQrSt',
  );

  echo "id: {$increaseRequest->id}\n";
  echo "status: {$increaseRequest->status}\n";
  ```

  ```ruby Ruby
  client = Anthropic::Client.new

  increase_request = client.beta.organization.spend_limits.increase_requests.retrieve(
    "slir_01AbCdEfGhIjKlMnOpQrSt"
  )

  puts "id: #{increase_request.id}"
  puts "status: #{increase_request.status}"
  ```

  ```rust Rust
  let client = Client::from_env()?;

  let increase_request = client
      .beta()
      .organization()
      .spend_limits()
      .increase_requests()
      .retrieve("slir_01AbCdEfGhIjKlMnOpQrSt")
      .await?;

  println!("id: {}", increase_request.id);
  println!("status: {}", increase_request.status);
  ```
</CodeGroup>

### Approve an increase request

`POST /v1/organizations/spend_limit_increase_requests/{id}/approve` approves a pending request: it writes a per-user spend limit at the admin-supplied `amount` for the requester and transitions the request to `approved`. The request does not carry a requested amount; you supply the new spend limit on approval. Requires the `write:spend_limits` scope.

For complete parameter details and response schemas, see [Approve a spend limit increase request](https://platform.claude.com/docs/en/api/beta/organization/spend_limits/increase_requests/approve) in the API reference.

<CodeGroup>
  ```bash cURL
  curl -X POST "https://api.anthropic.com/v1/organizations/spend_limit_increase_requests/slir_01AbCdEfGhIjKlMnOpQrSt/approve" \
    -H "content-type: application/json" \
    -H "x-api-key: $ANTHROPIC_API_KEY" \
    -H "anthropic-version: 2026-10-21" \
    -d '{"amount": "75000", "suppress_notification": true}'
  ```

  ```bash CLI
  ant beta:organization:spend-limits:increase-requests approve \
    --spend-limit-increase-request-id slir_01AbCdEfGhIjKlMnOpQrSt \
    --amount 75000 \
    --suppress-notification
  ```

  ```python Python
  client = anthropic.Anthropic()

  increase_request = client.beta.organization.spend_limits.increase_requests.approve(
      "slir_01AbCdEfGhIjKlMnOpQrSt", amount="75000", suppress_notification=True
  )

  print(f"id: {increase_request.id}")
  print(f"status: {increase_request.status}")
  ```

  ```typescript TypeScript
  const client = new Anthropic();

  const increaseRequest = await client.beta.organization.spendLimits.increaseRequests.approve(
    "slir_01AbCdEfGhIjKlMnOpQrSt",
    {
      amount: "75000",
      suppress_notification: true
    }
  );

  console.log(`id: ${increaseRequest.id}`);
  console.log(`status: ${increaseRequest.status}`);
  ```

  ```csharp C#
  AnthropicClient client = new();

  var increaseRequest = await client.Beta.Organization.SpendLimits.IncreaseRequests.Approve(
      "slir_01AbCdEfGhIjKlMnOpQrSt",
      new() { Amount = "75000", SuppressNotification = true }
  );

  Console.WriteLine($"id: {increaseRequest.ID}");
  Console.WriteLine($"status: {increaseRequest.Status.Raw()}");
  ```

  ```go Go
  client := anthropic.NewClient()

  increaseRequest, err := client.Beta.Organization.SpendLimits.IncreaseRequests.Approve(
  	context.Background(),
  	"slir_01AbCdEfGhIjKlMnOpQrSt",
  	anthropic.BetaOrganizationSpendLimitIncreaseRequestApproveParams{
  		Amount:               "75000",
  		SuppressNotification: anthropic.Bool(true),
  	},
  )
  if err != nil {
  	log.Fatal(err)
  }

  fmt.Printf("id: %s\n", increaseRequest.ID)
  fmt.Printf("status: %s\n", increaseRequest.Status)
  ```

  ```java Java
  import com.anthropic.models.beta.organization.spendlimits.increaserequests.IncreaseRequestApproveParams;

  void main() {
      AnthropicClient client = AnthropicOkHttpClient.fromEnv();

      var params = IncreaseRequestApproveParams.builder()
          .amount("75000")
          .suppressNotification(true)
          .build();
      var increaseRequest = client.beta().organization().spendLimits().increaseRequests()
          .approve("slir_01AbCdEfGhIjKlMnOpQrSt", params);

      IO.println("id: " + increaseRequest.id());
      IO.println("status: " + increaseRequest.status().asString());
  }
  ```

  ```php PHP
  $client = new Client();

  $increaseRequest = $client->beta->organization->spendLimits->increaseRequests->approve(
      'slir_01AbCdEfGhIjKlMnOpQrSt',
      amount: '75000',
      suppressNotification: true,
  );

  echo "id: {$increaseRequest->id}\n";
  echo "status: {$increaseRequest->status}\n";
  ```

  ```ruby Ruby
  client = Anthropic::Client.new

  increase_request = client.beta.organization.spend_limits.increase_requests.approve(
    "slir_01AbCdEfGhIjKlMnOpQrSt",
    amount: "75000",
    suppress_notification: true
  )

  puts "id: #{increase_request.id}"
  puts "status: #{increase_request.status}"
  ```

  ```rust Rust
  let client = Client::from_env()?;

  let params = IncreaseRequestApproveParams::builder()
      .spend_limit_increase_request_id("slir_01AbCdEfGhIjKlMnOpQrSt")
      .amount("75000")
      .suppress_notification(true)
      .build();
  let increase_request = client
      .beta()
      .organization()
      .spend_limits()
      .increase_requests()
      .approve(params)
      .await?;

  println!("id: {}", increase_request.id);
  println!("status: {}", increase_request.status);
  ```
</CodeGroup>

### Deny an increase request

`POST /v1/organizations/spend_limit_increase_requests/{id}/deny` denies a pending request. Idempotent on `denied`: denying an already-denied request returns 200 with the existing resource. The endpoint rejects an attempt to deny an already-approved request so automation can distinguish a retry from a conflicting decision. Requires the `write:spend_limits` scope.

For complete parameter details and response schemas, see [Deny a spend limit increase request](https://platform.claude.com/docs/en/api/beta/organization/spend_limits/increase_requests/deny) in the API reference.

<CodeGroup>
  ```bash cURL
  curl -X POST "https://api.anthropic.com/v1/organizations/spend_limit_increase_requests/slir_01AbCdEfGhIjKlMnOpQrSt/deny" \
    -H "content-type: application/json" \
    -H "x-api-key: $ANTHROPIC_API_KEY" \
    -H "anthropic-version: 2026-10-21" \
    -d '{"suppress_notification": true}'
  ```

  ```bash CLI
  ant beta:organization:spend-limits:increase-requests deny \
    --spend-limit-increase-request-id slir_01AbCdEfGhIjKlMnOpQrSt \
    --suppress-notification
  ```

  ```python Python
  client = anthropic.Anthropic()

  increase_request = client.beta.organization.spend_limits.increase_requests.deny(
      "slir_01AbCdEfGhIjKlMnOpQrSt", suppress_notification=True
  )

  print(f"id: {increase_request.id}")
  print(f"status: {increase_request.status}")
  ```

  ```typescript TypeScript
  const client = new Anthropic();

  const increaseRequest = await client.beta.organization.spendLimits.increaseRequests.deny(
    "slir_01AbCdEfGhIjKlMnOpQrSt",
    {
      suppress_notification: true
    }
  );

  console.log(`id: ${increaseRequest.id}`);
  console.log(`status: ${increaseRequest.status}`);
  ```

  ```csharp C#
  AnthropicClient client = new();

  var increaseRequest = await client.Beta.Organization.SpendLimits.IncreaseRequests.Deny(
      "slir_01AbCdEfGhIjKlMnOpQrSt",
      new() { SuppressNotification = true }
  );

  Console.WriteLine($"id: {increaseRequest.ID}");
  Console.WriteLine($"status: {increaseRequest.Status.Raw()}");
  ```

  ```go Go
  client := anthropic.NewClient()

  increaseRequest, err := client.Beta.Organization.SpendLimits.IncreaseRequests.Deny(
  	context.Background(),
  	"slir_01AbCdEfGhIjKlMnOpQrSt",
  	anthropic.BetaOrganizationSpendLimitIncreaseRequestDenyParams{
  		SuppressNotification: anthropic.Bool(true),
  	},
  )
  if err != nil {
  	log.Fatal(err)
  }

  fmt.Printf("id: %s\n", increaseRequest.ID)
  fmt.Printf("status: %s\n", increaseRequest.Status)
  ```

  ```java Java
  import com.anthropic.models.beta.organization.spendlimits.increaserequests.IncreaseRequestDenyParams;

  void main() {
      AnthropicClient client = AnthropicOkHttpClient.fromEnv();

      var params = IncreaseRequestDenyParams.builder()
          .suppressNotification(true)
          .build();
      var increaseRequest = client.beta().organization().spendLimits().increaseRequests()
          .deny("slir_01AbCdEfGhIjKlMnOpQrSt", params);

      IO.println("id: " + increaseRequest.id());
      IO.println("status: " + increaseRequest.status().asString());
  }
  ```

  ```php PHP
  $client = new Client();

  $increaseRequest = $client->beta->organization->spendLimits->increaseRequests->deny(
      'slir_01AbCdEfGhIjKlMnOpQrSt',
      suppressNotification: true,
  );

  echo "id: {$increaseRequest->id}\n";
  echo "status: {$increaseRequest->status}\n";
  ```

  ```ruby Ruby
  client = Anthropic::Client.new

  increase_request = client.beta.organization.spend_limits.increase_requests.deny(
    "slir_01AbCdEfGhIjKlMnOpQrSt",
    suppress_notification: true
  )

  puts "id: #{increase_request.id}"
  puts "status: #{increase_request.status}"
  ```

  ```rust Rust
  let client = Client::from_env()?;

  let params =
      IncreaseRequestDenyParams::new("slir_01AbCdEfGhIjKlMnOpQrSt").suppress_notification(true);
  let increase_request = client
      .beta()
      .organization()
      .spend_limits()
      .increase_requests()
      .deny(params)
      .await?;

  println!("id: {}", increase_request.id);
  println!("status: {}", increase_request.status);
  ```
</CodeGroup>

## Example workflows

Some of these workflows combine the Spend Limits API with the cost endpoint of the [Usage and Cost Analytics API](https://platform.claude.com/docs/en/manage-claude/usage-cost-analytics-api). The cost endpoint reports your organization’s spend across a date range and can group it by member. Start there to find which members to look at. Then, read the spend limit that applies to each of them with `GET /v1/organizations/spend_limits/effective`.

The cost endpoint also requires `read:analytics`. The examples use one Admin API key that has the scopes of every API they call. The primary owner [selects these scopes when creating the key](https://platform.claude.com/docs/en/manage-claude/enterprise-admin-api-key-scopes#choose-scopes-for-a-claude-enterprise-key).

All monetary values on both APIs are decimal strings in minor units, such as cents. See [Amounts and currency](https://platform.claude.com/docs/en/manage-claude/spend-limits-api#amounts-and-currency).

Both APIs paginate with an opaque cursor. Set an explicit `limit` and go through every page to cover the whole organization. For the Spend Limits endpoints, see [Pagination](https://platform.claude.com/docs/en/manage-claude/spend-limits-api#pagination).

### Automate the increase-request review flow

Run a scheduled job that fetches pending requests, applies your organization’s approval policy, and resolves each one.

1. List pending requests:

   <CodeGroup>
     ```bash cURL
     curl -g "https://api.anthropic.com/v1/organizations/spend_limit_increase_requests?status[]=pending&limit=100" \
       -H "x-api-key: $ANTHROPIC_API_KEY" \
       -H "anthropic-version: 2026-10-21"
     ```

     ```bash CLI
     ant beta:organization:spend-limits:increase-requests list \
       --status pending \
       --limit 100
     ```

     ```python Python
     client = anthropic.Anthropic()

     increase_requests = client.beta.organization.spend_limits.increase_requests.list(
         status=["pending"], limit=100
     )

     for increase_request in increase_requests:
         print(f"{increase_request.id}: {increase_request.status}")
     ```

     ```typescript TypeScript
     const client = new Anthropic();

     const increaseRequests = await client.beta.organization.spendLimits.increaseRequests.list({
       status: ["pending"],
       limit: 100
     });

     for await (const increaseRequest of increaseRequests) {
       console.log(`${increaseRequest.id}: ${increaseRequest.status}`);
     }
     ```

     ```csharp C#
     using Anthropic.Models.Beta.Organization.SpendLimits.IncreaseRequests;

     AnthropicClient client = new();

     var page = await client.Beta.Organization.SpendLimits.IncreaseRequests.List(
         new() { Status = [BetaSpendLimitIncreaseRequestStatus.Pending], Limit = 100 }
     );

     await foreach (var increaseRequest in page.Paginate())
     {
         Console.WriteLine($"{increaseRequest.ID}: {increaseRequest.Status.Raw()}");
     }
     ```

     ```go Go
     client := anthropic.NewClient()

     increaseRequests := client.Beta.Organization.SpendLimits.IncreaseRequests.ListAutoPaging(context.Background(), anthropic.BetaOrganizationSpendLimitIncreaseRequestListParams{
     	Status: []anthropic.BetaSpendLimitIncreaseRequestStatus{anthropic.BetaSpendLimitIncreaseRequestStatusPending},
     	Limit:  anthropic.Int(100),
     })

     for increaseRequests.Next() {
     	increaseRequest := increaseRequests.Current()
     	fmt.Printf("%s: %s\n", increaseRequest.ID, increaseRequest.Status)
     }
     if err := increaseRequests.Err(); err != nil {
     	log.Fatal(err)
     }
     ```

     ```java Java
     import com.anthropic.models.beta.organization.spendlimits.increaserequests.BetaSpendLimitIncreaseRequestStatus;
     import com.anthropic.models.beta.organization.spendlimits.increaserequests.IncreaseRequestListParams;

     void main() {
         AnthropicClient client = AnthropicOkHttpClient.fromEnv();

         var params = IncreaseRequestListParams.builder()
             .addStatus(BetaSpendLimitIncreaseRequestStatus.PENDING)
             .limit(100)
             .build();
         var increaseRequests = client.beta().organization().spendLimits().increaseRequests().list(params);

         for (var increaseRequest : increaseRequests.autoPager()) {
             IO.println(increaseRequest.id() + ": " + increaseRequest.status().asString());
         }
     }
     ```

     ```php PHP
     $client = new Client();

     $increaseRequests = $client->beta->organization->spendLimits->increaseRequests->list(
         status: ['pending'],
         limit: 100,
     );

     foreach ($increaseRequests->pagingEachItem() as $increaseRequest) {
         echo "{$increaseRequest->id}: {$increaseRequest->status}\n";
     }
     ```

     ```ruby Ruby
     client = Anthropic::Client.new

     page = client.beta.organization.spend_limits.increase_requests.list(status: [:pending], limit: 100)

     page.auto_paging_each do |increase_request|
       puts "#{increase_request.id}: #{increase_request.status}"
     end
     ```

     ```rust Rust
     use anthropic::{
         Client,
         types::beta::organization::spend_limits::increase_requests::{
             BetaSpendLimitIncreaseRequestStatus, IncreaseRequestListParams,
         },
     };

     #[tokio::main]
     async fn main() -> anthropic::Result<()> {
         let client = Client::from_env()?;

         let params = IncreaseRequestListParams::new()
             .status([BetaSpendLimitIncreaseRequestStatus::Pending])
             .limit(100);
         let mut increase_requests = client
             .beta()
             .organization()
             .spend_limits()
             .increase_requests()
             .list(params)
             .auto_pager();

         while let Some(increase_request) = increase_requests.try_next().await? {
             println!("{}: {}", increase_request.id, increase_request.status);
         }
         Ok(())
     }
     ```
   </CodeGroup>

   Each request carries the requester’s `actor.user_id` and a live `spend_summary` with their current effective `amount` and `period_to_date_spend`, enough to decide without a separate lookup.

2. Apply your policy. For example, auto-approve when the member’s current `amount` is below a threshold, and route larger caps for manual review.

3. Resolve each request. To approve, supply the new cap:

   <CodeGroup>
     ```bash cURL
     curl -X POST "https://api.anthropic.com/v1/organizations/spend_limit_increase_requests/slir_01AbCdEfGhIjKlMnOpQrSt/approve" \
       -H "content-type: application/json" \
       -H "x-api-key: $ANTHROPIC_API_KEY" \
       -H "anthropic-version: 2026-10-21" \
       -d '{"amount": "75000", "suppress_notification": true}'
     ```

     ```bash CLI
     ant beta:organization:spend-limits:increase-requests approve \
       --spend-limit-increase-request-id slir_01AbCdEfGhIjKlMnOpQrSt \
       --amount 75000 \
       --suppress-notification
     ```

     ```python Python
     client = anthropic.Anthropic()

     increase_request = client.beta.organization.spend_limits.increase_requests.approve(
         "slir_01AbCdEfGhIjKlMnOpQrSt", amount="75000", suppress_notification=True
     )

     print(f"id: {increase_request.id}")
     print(f"status: {increase_request.status}")
     ```

     ```typescript TypeScript
     const client = new Anthropic();

     const increaseRequest = await client.beta.organization.spendLimits.increaseRequests.approve(
       "slir_01AbCdEfGhIjKlMnOpQrSt",
       {
         amount: "75000",
         suppress_notification: true
       }
     );

     console.log(`id: ${increaseRequest.id}`);
     console.log(`status: ${increaseRequest.status}`);
     ```

     ```csharp C#
     AnthropicClient client = new();

     var increaseRequest = await client.Beta.Organization.SpendLimits.IncreaseRequests.Approve(
         "slir_01AbCdEfGhIjKlMnOpQrSt",
         new() { Amount = "75000", SuppressNotification = true }
     );

     Console.WriteLine($"id: {increaseRequest.ID}");
     Console.WriteLine($"status: {increaseRequest.Status.Raw()}");
     ```

     ```go Go
     client := anthropic.NewClient()

     increaseRequest, err := client.Beta.Organization.SpendLimits.IncreaseRequests.Approve(
     	context.Background(),
     	"slir_01AbCdEfGhIjKlMnOpQrSt",
     	anthropic.BetaOrganizationSpendLimitIncreaseRequestApproveParams{
     		Amount:               "75000",
     		SuppressNotification: anthropic.Bool(true),
     	},
     )
     if err != nil {
     	log.Fatal(err)
     }

     fmt.Printf("id: %s\n", increaseRequest.ID)
     fmt.Printf("status: %s\n", increaseRequest.Status)
     ```

     ```java Java
     import com.anthropic.models.beta.organization.spendlimits.increaserequests.IncreaseRequestApproveParams;

     void main() {
         AnthropicClient client = AnthropicOkHttpClient.fromEnv();

         var params = IncreaseRequestApproveParams.builder()
             .amount("75000")
             .suppressNotification(true)
             .build();
         var increaseRequest = client.beta().organization().spendLimits().increaseRequests()
             .approve("slir_01AbCdEfGhIjKlMnOpQrSt", params);

         IO.println("id: " + increaseRequest.id());
         IO.println("status: " + increaseRequest.status().asString());
     }
     ```

     ```php PHP
     $client = new Client();

     $increaseRequest = $client->beta->organization->spendLimits->increaseRequests->approve(
         'slir_01AbCdEfGhIjKlMnOpQrSt',
         amount: '75000',
         suppressNotification: true,
     );

     echo "id: {$increaseRequest->id}\n";
     echo "status: {$increaseRequest->status}\n";
     ```

     ```ruby Ruby
     client = Anthropic::Client.new

     increase_request = client.beta.organization.spend_limits.increase_requests.approve(
       "slir_01AbCdEfGhIjKlMnOpQrSt",
       amount: "75000",
       suppress_notification: true
     )

     puts "id: #{increase_request.id}"
     puts "status: #{increase_request.status}"
     ```

     ```rust Rust
     let client = Client::from_env()?;

     let params = IncreaseRequestApproveParams::builder()
         .spend_limit_increase_request_id("slir_01AbCdEfGhIjKlMnOpQrSt")
         .amount("75000")
         .suppress_notification(true)
         .build();
     let increase_request = client
         .beta()
         .organization()
         .spend_limits()
         .increase_requests()
         .approve(params)
         .await?;

     println!("id: {}", increase_request.id);
     println!("status: {}", increase_request.status);
     ```
   </CodeGroup>

   To deny, call the [deny endpoint](https://platform.claude.com/docs/en/manage-claude/spend-limits-api#deny-an-increase-request) with the same ID instead. Pass `suppress_notification: true` when your own system notifies the requester.

### Identify members close to their spend limit

Find members approaching their cap so you can raise it before they’re blocked.

1. Pull each member’s month-to-date spend from the Usage and Cost Analytics API (one row for each member, highest spend first by default):

   <CodeGroup>
     ```bash cURL
     curl -g "https://api.anthropic.com/v1/organizations/analytics/cost?\
     starting_at=2026-06-01T00:00:00Z&\
     group_by[]=actor&\
     actor_types[]=user_actor&\
     limit=1000" \
       -H "anthropic-version: 2026-10-21" \
       -H "anthropic-beta: analytics-usage-cost-2026-08-24" \
       -H "x-api-key: $ANTHROPIC_API_KEY"
     ```

     ```bash CLI
     ant beta:organization:analytics:cost list \
       --starting-at 2026-06-01T00:00:00Z \
       --actor-type user_actor \
       --group-by actor \
       --limit 1000
     ```

     ```python Python
     client = anthropic.Anthropic()

     cost_rows = client.beta.organization.analytics.cost.list(
         starting_at="2026-06-01T00:00:00Z",
         actor_types=["user_actor"],
         group_by=["actor"],
         limit=1000,
     )

     for cost_row in cost_rows:
         actor = cost_row.group.actor
         if actor is not None and actor.type == "user_actor":
             print(f"{actor.user_id}: {cost_row.cost.amount}")
     ```

     ```typescript TypeScript
     const client = new Anthropic();

     const costRows = await client.beta.organization.analytics.cost.list({
       starting_at: "2026-06-01T00:00:00Z",
       actor_types: ["user_actor"],
       group_by: ["actor"],
       limit: 1000
     });

     for await (const costRow of costRows) {
       const { actor } = costRow.group;
       if (actor?.type === "user_actor") {
         console.log(`${actor.user_id}: ${costRow.cost.amount}`);
       }
     }
     ```

     ```csharp C#
     using Anthropic.Models.Beta.Organization.Analytics;
     using Anthropic.Models.Beta.Organization.Analytics.Cost;

     AnthropicClient client = new();

     var page = await client.Beta.Organization.Analytics.Cost.List(
         new()
         {
             StartingAt = DateTimeOffset.Parse("2026-06-01T00:00:00Z"),
             ActorTypes = [BetaAnalyticsActorType.UserActor],
             GroupBy = [BetaAnalyticsCostGroupBy.Actor],
             Limit = 1000,
         }
     );

     await foreach (var costRow in page.Paginate())
     {
         if (costRow.Group.Actor is { } actor && actor.TryPickReportUser(out var user))
         {
             Console.WriteLine($"{user.UserID}: {costRow.Cost.Amount}");
         }
     }
     ```

     ```go Go
     client := anthropic.NewClient()

     costRows := client.Beta.Organization.Analytics.Cost.ListAutoPaging(context.Background(), anthropic.BetaOrganizationAnalyticsCostListParams{
     	StartingAt: time.Date(2026, time.June, 1, 0, 0, 0, 0, time.UTC),
     	ActorTypes: []anthropic.BetaAnalyticsActorType{anthropic.BetaAnalyticsActorTypeUserActor},
     	GroupBy:    []anthropic.BetaAnalyticsCostGroupBy{anthropic.BetaAnalyticsCostGroupByActor},
     	Limit:      anthropic.Int(1000),
     })

     for costRows.Next() {
     	costRow := costRows.Current()
     	if user, ok := costRow.Group.Actor.AsAny().(anthropic.BetaAnalyticsReportUserActor); ok {
     		fmt.Printf("%s: %s\n", user.UserID, costRow.Cost.Amount)
     	}
     }
     if err := costRows.Err(); err != nil {
     	log.Fatal(err)
     }
     ```

     ```java Java
     import com.anthropic.models.beta.organization.analytics.BetaAnalyticsActorType;
     import com.anthropic.models.beta.organization.analytics.cost.BetaAnalyticsCostGroupBy;
     import com.anthropic.models.beta.organization.analytics.cost.CostListParams;
     import java.time.OffsetDateTime;

     void main() {
         AnthropicClient client = AnthropicOkHttpClient.fromEnv();

         var params = CostListParams.builder()
             .startingAt(OffsetDateTime.parse("2026-06-01T00:00:00Z"))
             .addActorType(BetaAnalyticsActorType.USER_ACTOR)
             .addGroupBy(BetaAnalyticsCostGroupBy.ACTOR)
             .limit(1000)
             .build();
         var costRows = client.beta().organization().analytics().cost().list(params);

         for (var costRow : costRows.autoPager()) {
             costRow.group().actor().flatMap(actor -> actor.user()).ifPresent(user ->
                 IO.println(user.userId() + ": " + costRow.cost().amount())
             );
         }
     }
     ```

     ```php PHP
     use Anthropic\Beta\Organization\Analytics\AnalyticsReportUserActor;
     // ...

     $client = new Client();

     $costRows = $client->beta->organization->analytics->cost->list(
         startingAt: new \DateTimeImmutable('2026-06-01T00:00:00Z'),
         actorTypes: ['user_actor'],
         groupBy: ['actor'],
         limit: 1000,
     );

     foreach ($costRows->pagingEachItem() as $costRow) {
         $actor = $costRow->group->actor;
         if ($actor instanceof AnalyticsReportUserActor) {
             echo "{$actor->userID}: {$costRow->cost->amount}\n";
         }
     }
     ```

     ```ruby Ruby
     client = Anthropic::Client.new

     page = client.beta.organization.analytics.cost.list(
       starting_at: Time.utc(2026, 6, 1),
       actor_types: [:user_actor],
       group_by: [:actor],
       limit: 1000
     )

     page.auto_paging_each do |cost_row|
       actor = cost_row.group.actor
       if actor.is_a?(Anthropic::Models::Beta::Organization::BetaAnalyticsReportUserActor)
         puts "#{actor.user_id}: #{cost_row.cost.amount}"
       end
     end
     ```

     ```rust Rust
     use anthropic::{
         Client, Timestamp,
         types::beta::organization::analytics::{
             BetaAnalyticsActor, BetaAnalyticsActorType,
             cost::{BetaAnalyticsCostGroupBy, CostListParams},
         },
     };

     #[tokio::main]
     async fn main() -> anthropic::Result<()> {
         let client = Client::from_env()?;

         let params = CostListParams::builder()
             .starting_at(Timestamp::try_from("2026-06-01T00:00:00Z")?)
             .actor_types([BetaAnalyticsActorType::UserActor])
             .group_by([BetaAnalyticsCostGroupBy::Actor])
             .limit(1000)
             .build();
         let mut cost_rows = client
             .beta()
             .organization()
             .analytics()
             .cost()
             .list(params)
             .auto_pager();

         while let Some(cost_row) = cost_rows.try_next().await? {
             if let Some(BetaAnalyticsActor::User(actor)) = cost_row.group.actor {
                 println!("{}: {}", actor.user_id, cost_row.cost.amount);
             }
         }
         Ok(())
     }
     ```
   </CodeGroup>

   Each row contains `group.actor.user_id`, `group.actor.email_address`, and `cost.amount` (the member’s spend in minor units of the row’s `cost.currency`, such as cents).

2. For the top spenders (or everyone above a dollar threshold), fetch effective caps in batches:

   <CodeGroup>
     ```bash cURL
     curl -g "https://api.anthropic.com/v1/organizations/spend_limits/effective?user_ids[]=user_01AbCdEfGh&user_ids[]=user_01JkLmNoPq&limit=100" \
       -H "x-api-key: $ANTHROPIC_API_KEY" \
       -H "anthropic-version: 2026-10-21"
     ```

     ```bash CLI
     ant beta:organization:spend-limits:effective list \
       --user-id user_01AbCdEfGh \
       --user-id user_01JkLmNoPq \
       --limit 100
     ```

     ```python Python
     client = anthropic.Anthropic()

     effective_limits = client.beta.organization.spend_limits.effective.list(
         user_ids=["user_01AbCdEfGh", "user_01JkLmNoPq"], limit=100
     )

     for effective_limit in effective_limits:
         scope = effective_limit.scope
         if scope.type == "user":
             amount = effective_limit.amount or "unlimited"
             print(f"{scope.user_id}: {effective_limit.period_to_date_spend} of {amount}")
     ```

     ```typescript TypeScript
     const client = new Anthropic();

     const effectiveLimits = await client.beta.organization.spendLimits.effective.list({
       user_ids: ["user_01AbCdEfGh", "user_01JkLmNoPq"],
       limit: 100
     });

     for await (const effectiveLimit of effectiveLimits) {
       const { scope } = effectiveLimit;
       if (scope.type === "user") {
         const amount = effectiveLimit.amount ?? "unlimited";
         console.log(`${scope.user_id}: ${effectiveLimit.period_to_date_spend} of ${amount}`);
       }
     }
     ```

     ```csharp C#
     AnthropicClient client = new();

     var page = await client.Beta.Organization.SpendLimits.Effective.List(
         new() { UserIds = ["user_01AbCdEfGh", "user_01JkLmNoPq"], Limit = 100 }
     );

     await foreach (var effectiveLimit in page.Paginate())
     {
         if (effectiveLimit.Scope.TryPickBetaSpendLimitUser(out var userScope))
         {
             var amount = effectiveLimit.Amount ?? "unlimited";
             Console.WriteLine($"{userScope.UserID}: {effectiveLimit.PeriodToDateSpend} of {amount}");
         }
     }
     ```

     ```go Go
     client := anthropic.NewClient()

     effectiveLimits := client.Beta.Organization.SpendLimits.Effective.ListAutoPaging(context.Background(), anthropic.BetaOrganizationSpendLimitEffectiveListParams{
     	UserIDs: []string{"user_01AbCdEfGh", "user_01JkLmNoPq"},
     	Limit:   anthropic.Int(100),
     })

     for effectiveLimits.Next() {
     	effectiveLimit := effectiveLimits.Current()
     	if userScope, ok := effectiveLimit.Scope.AsAny().(anthropic.BetaSpendLimitUserScope); ok {
     		amount := effectiveLimit.Amount
     		if !effectiveLimit.JSON.Amount.Valid() {
     			amount = "unlimited"
     		}
     		fmt.Printf("%s: %s of %s\n", userScope.UserID, effectiveLimit.PeriodToDateSpend, amount)
     	}
     }
     if err := effectiveLimits.Err(); err != nil {
     	log.Fatal(err)
     }
     ```

     ```java Java
     import com.anthropic.models.beta.organization.spendlimits.effective.EffectiveListParams;

     void main() {
         AnthropicClient client = AnthropicOkHttpClient.fromEnv();

         var params = EffectiveListParams.builder()
             .addUserId("user_01AbCdEfGh")
             .addUserId("user_01JkLmNoPq")
             .limit(100)
             .build();
         var effectiveLimits = client.beta().organization().spendLimits().effective().list(params);

         for (var effectiveLimit : effectiveLimits.autoPager()) {
             var amount = effectiveLimit.amount().orElse("unlimited");
             effectiveLimit.scope().user().ifPresent(userScope ->
                 IO.println(userScope.userId() + ": " + effectiveLimit.periodToDateSpend() + " of " + amount)
             );
         }
     }
     ```

     ```php PHP
     use Anthropic\Beta\Organization\SpendLimits\SpendLimitUserScope;
     // ...

     $client = new Client();

     $effectiveLimits = $client->beta->organization->spendLimits->effective->list(
         userIDs: ['user_01AbCdEfGh', 'user_01JkLmNoPq'],
         limit: 100,
     );

     foreach ($effectiveLimits->pagingEachItem() as $effectiveLimit) {
         $scope = $effectiveLimit->scope;
         if ($scope instanceof SpendLimitUserScope) {
             $amount = $effectiveLimit->amount ?? 'unlimited';
             echo "{$scope->userID}: {$effectiveLimit->periodToDateSpend} of {$amount}\n";
         }
     }
     ```

     ```ruby Ruby
     client = Anthropic::Client.new

     page = client.beta.organization.spend_limits.effective.list(
       user_ids: ["user_01AbCdEfGh", "user_01JkLmNoPq"],
       limit: 100
     )

     page.auto_paging_each do |effective_limit|
       scope = effective_limit.scope
       if scope.is_a?(Anthropic::Models::Beta::Organization::BetaSpendLimitUserScope)
         amount = effective_limit.amount || "unlimited"
         puts "#{scope.user_id}: #{effective_limit.period_to_date_spend} of #{amount}"
       end
     end
     ```

     ```rust Rust
     let client = Client::from_env()?;

     let params = EffectiveListParams::new()
         .user_ids(["user_01AbCdEfGh", "user_01JkLmNoPq"])
         .limit(100);
     let mut effective_limits = client
         .beta()
         .organization()
         .spend_limits()
         .effective()
         .list(params)
         .auto_pager();

     while let Some(effective_limit) = effective_limits.try_next().await? {
         if let BetaSpendSummaryScope::User(scope) = effective_limit.scope {
             let spend = effective_limit.period_to_date_spend;
             let amount = effective_limit.amount.as_deref().unwrap_or("unlimited");
             println!("{}: {spend} of {amount}", scope.user_id);
         }
     }
     ```
   </CodeGroup>

   Each row returns the cap as `amount` (`null` = unlimited, `"0"` = included usage only) alongside `period_to_date_spend`.

3. For each member with a positive cap, compute `period_to_date_spend / amount` and flag those at or above your threshold (for example, 80 percent). Treat a `"0"` cap as already at-limit. There is no server-side filter for this ratio.

4. Act on flagged members: raise the cap with `POST /v1/organizations/spend_limits`, approve a pending increase request if one exists, or contact the member.

### Find members with rapidly changing usage

Surface members whose spend has jumped week over week.

1. Pull per-member daily cost for the trailing 2 weeks from the Usage and Cost Analytics API:

   <CodeGroup>
     ```bash cURL
     curl -g "https://api.anthropic.com/v1/organizations/analytics/cost?\
     starting_at=2026-06-09T00:00:00Z&\
     ending_at=2026-06-23T00:00:00Z&\
     time_bucket_width=1d&\
     group_by[]=actor&\
     actor_types[]=user_actor&\
     limit=1000" \
       -H "anthropic-version: 2026-10-21" \
       -H "anthropic-beta: analytics-usage-cost-2026-08-24" \
       -H "x-api-key: $ANTHROPIC_API_KEY"
     ```

     ```bash CLI
     ant beta:organization:analytics:cost list \
       --starting-at 2026-06-09T00:00:00Z \
       --ending-at 2026-06-23T00:00:00Z \
       --time-bucket-width 1d \
       --actor-type user_actor \
       --group-by actor \
       --limit 1000
     ```

     ```python Python
     client = anthropic.Anthropic()

     cost_rows = client.beta.organization.analytics.cost.list(
         starting_at="2026-06-09T00:00:00Z",
         ending_at="2026-06-23T00:00:00Z",
         time_bucket_width="1d",
         actor_types=["user_actor"],
         group_by=["actor"],
         limit=1000,
     )

     for cost_row in cost_rows:
         actor = cost_row.group.actor
         if actor is not None and actor.type == "user_actor":
             print(f"{actor.user_id} {cost_row.starting_at}: {cost_row.cost.amount}")
     ```

     ```typescript TypeScript
     const client = new Anthropic();

     const costRows = await client.beta.organization.analytics.cost.list({
       starting_at: "2026-06-09T00:00:00Z",
       ending_at: "2026-06-23T00:00:00Z",
       time_bucket_width: "1d",
       actor_types: ["user_actor"],
       group_by: ["actor"],
       limit: 1000
     });

     for await (const costRow of costRows) {
       const { actor } = costRow.group;
       if (actor?.type === "user_actor") {
         console.log(`${actor.user_id} ${costRow.starting_at}: ${costRow.cost.amount}`);
       }
     }
     ```

     ```csharp C#
     using Anthropic.Models.Beta.Organization.Analytics;
     using Anthropic.Models.Beta.Organization.Analytics.Cost;

     AnthropicClient client = new();

     var page = await client.Beta.Organization.Analytics.Cost.List(
         new()
         {
             StartingAt = DateTimeOffset.Parse("2026-06-09T00:00:00Z"),
             EndingAt = DateTimeOffset.Parse("2026-06-23T00:00:00Z"),
             TimeBucketWidth = BetaAnalyticsTimeBucketWidth.Day,
             ActorTypes = [BetaAnalyticsActorType.UserActor],
             GroupBy = [BetaAnalyticsCostGroupBy.Actor],
             Limit = 1000,
         }
     );

     await foreach (var costRow in page.Paginate())
     {
         if (costRow.Group.Actor is { } actor && actor.TryPickReportUser(out var user))
         {
             Console.WriteLine($"{user.UserID} {costRow.StartingAt}: {costRow.Cost.Amount}");
         }
     }
     ```

     ```go Go
     client := anthropic.NewClient()

     costRows := client.Beta.Organization.Analytics.Cost.ListAutoPaging(context.Background(), anthropic.BetaOrganizationAnalyticsCostListParams{
     	StartingAt:      time.Date(2026, time.June, 9, 0, 0, 0, 0, time.UTC),
     	EndingAt:        anthropic.Time(time.Date(2026, time.June, 23, 0, 0, 0, 0, time.UTC)),
     	TimeBucketWidth: anthropic.BetaAnalyticsTimeBucketWidthDay,
     	ActorTypes:      []anthropic.BetaAnalyticsActorType{anthropic.BetaAnalyticsActorTypeUserActor},
     	GroupBy:         []anthropic.BetaAnalyticsCostGroupBy{anthropic.BetaAnalyticsCostGroupByActor},
     	Limit:           anthropic.Int(1000),
     })

     for costRows.Next() {
     	costRow := costRows.Current()
     	if user, ok := costRow.Group.Actor.AsAny().(anthropic.BetaAnalyticsReportUserActor); ok {
     		fmt.Printf("%s %s: %s\n", user.UserID, costRow.StartingAt.Format(time.RFC3339), costRow.Cost.Amount)
     	}
     }
     if err := costRows.Err(); err != nil {
     	log.Fatal(err)
     }
     ```

     ```java Java
     import com.anthropic.models.beta.organization.analytics.BetaAnalyticsActorType;
     import com.anthropic.models.beta.organization.analytics.BetaAnalyticsTimeBucketWidth;
     import com.anthropic.models.beta.organization.analytics.cost.BetaAnalyticsCostGroupBy;
     import com.anthropic.models.beta.organization.analytics.cost.CostListParams;
     import java.time.OffsetDateTime;

     void main() {
         AnthropicClient client = AnthropicOkHttpClient.fromEnv();

         var params = CostListParams.builder()
             .startingAt(OffsetDateTime.parse("2026-06-09T00:00:00Z"))
             .endingAt(OffsetDateTime.parse("2026-06-23T00:00:00Z"))
             .timeBucketWidth(BetaAnalyticsTimeBucketWidth.DAY)
             .addActorType(BetaAnalyticsActorType.USER_ACTOR)
             .addGroupBy(BetaAnalyticsCostGroupBy.ACTOR)
             .limit(1000)
             .build();
         var costRows = client.beta().organization().analytics().cost().list(params);

         for (var costRow : costRows.autoPager()) {
             costRow.group().actor().flatMap(actor -> actor.user()).ifPresent(user ->
                 IO.println(user.userId() + " " + costRow.startingAt() + ": " + costRow.cost().amount())
             );
         }
     }
     ```

     ```php PHP
     use Anthropic\Beta\Organization\Analytics\AnalyticsReportUserActor;
     // ...

     $client = new Client();

     $costRows = $client->beta->organization->analytics->cost->list(
         startingAt: new \DateTimeImmutable('2026-06-09T00:00:00Z'),
         endingAt: new \DateTimeImmutable('2026-06-23T00:00:00Z'),
         timeBucketWidth: '1d',
         actorTypes: ['user_actor'],
         groupBy: ['actor'],
         limit: 1000,
     );

     foreach ($costRows->pagingEachItem() as $costRow) {
         $actor = $costRow->group->actor;
         if ($actor instanceof AnalyticsReportUserActor) {
             $startingAt = $costRow->startingAt->format(\DateTimeInterface::ATOM);
             echo "{$actor->userID} {$startingAt}: {$costRow->cost->amount}\n";
         }
     }
     ```

     ```ruby Ruby
     client = Anthropic::Client.new

     page = client.beta.organization.analytics.cost.list(
       starting_at: Time.utc(2026, 6, 9),
       ending_at: Time.utc(2026, 6, 23),
       time_bucket_width: :"1d",
       actor_types: [:user_actor],
       group_by: [:actor],
       limit: 1000
     )

     page.auto_paging_each do |cost_row|
       actor = cost_row.group.actor
       if actor.is_a?(Anthropic::Models::Beta::Organization::BetaAnalyticsReportUserActor)
         puts "#{actor.user_id} #{cost_row.starting_at}: #{cost_row.cost.amount}"
       end
     end
     ```

     ```rust Rust
     use anthropic::{
         Client, Timestamp,
         types::beta::organization::analytics::{
             BetaAnalyticsActor, BetaAnalyticsActorType, BetaAnalyticsTimeBucketWidth,
             cost::{BetaAnalyticsCostGroupBy, CostListParams},
         },
     };

     #[tokio::main]
     async fn main() -> anthropic::Result<()> {
         let client = Client::from_env()?;

         let params = CostListParams::builder()
             .starting_at(Timestamp::try_from("2026-06-09T00:00:00Z")?)
             .ending_at(Timestamp::try_from("2026-06-23T00:00:00Z")?)
             .time_bucket_width(BetaAnalyticsTimeBucketWidth::Day)
             .actor_types([BetaAnalyticsActorType::UserActor])
             .group_by([BetaAnalyticsCostGroupBy::Actor])
             .limit(1000)
             .build();
         let mut cost_rows = client
             .beta()
             .organization()
             .analytics()
             .cost()
             .list(params)
             .auto_pager();

         while let Some(cost_row) = cost_rows.try_next().await? {
             if let Some(BetaAnalyticsActor::User(actor)) = cost_row.group.actor {
                 println!(
                     "{} {}: {}",
                     actor.user_id, cost_row.starting_at, cost_row.cost.amount
                 );
             }
         }
         Ok(())
     }
     ```
   </CodeGroup>

   With `time_bucket_width` set, each member has one row for each day with usage. Go through every page to collect every member’s full series.

2. Group rows by `group.actor.user_id`. For each member, sum the most recent 7 days and the prior 7 days. Flag members whose recent week exceeds the prior week by your chosen multiple (for example, three). Cost for recent days can still change, and the last day might be partial (see [Data freshness](https://platform.claude.com/docs/en/manage-claude/usage-cost-analytics-api#data-freshness)). To leave that day out, set both dates 1 day earlier in step 1.

3. Act on flagged members: adjust the cap with `POST /v1/organizations/spend_limits`, or contact the member.

### Temporarily raise a member’s spend limit during an incident

Give an incident responder room to work while an incident is open: raise their spend cap when the incident starts, and roll it back after the incident closes. Gate the raise on your incident management system, for example, by requiring a live incident ID with the member assigned to it.

1. Read the member’s current cap, and record it for the rollback:

   <CodeGroup>
     ```bash cURL
     curl -g "https://api.anthropic.com/v1/organizations/spend_limits/effective?user_ids[]=user_01AbCdEfGh&period[]=monthly" \
       -H "x-api-key: $ANTHROPIC_API_KEY" \
       -H "anthropic-version: 2026-10-21"
     ```

     ```bash CLI
     ant beta:organization:spend-limits:effective list \
       --user-id user_01AbCdEfGh \
       --period monthly
     ```

     ```python Python
     client = anthropic.Anthropic()

     effective_limits = client.beta.organization.spend_limits.effective.list(
         user_ids=["user_01AbCdEfGh"], period=["monthly"]
     )

     for effective_limit in effective_limits:
         scope = effective_limit.scope
         if scope.type == "user":
             amount = effective_limit.amount or "unlimited"
             print(f"{scope.user_id}: {effective_limit.period_to_date_spend} of {amount}")
     ```

     ```typescript TypeScript
     const client = new Anthropic();

     const effectiveLimits = await client.beta.organization.spendLimits.effective.list({
       user_ids: ["user_01AbCdEfGh"],
       period: ["monthly"]
     });

     for await (const effectiveLimit of effectiveLimits) {
       const { scope } = effectiveLimit;
       if (scope.type === "user") {
         const amount = effectiveLimit.amount ?? "unlimited";
         console.log(`${scope.user_id}: ${effectiveLimit.period_to_date_spend} of ${amount}`);
       }
     }
     ```

     ```csharp C#
     using Anthropic.Models.Beta.Organization.SpendLimits;

     AnthropicClient client = new();

     var page = await client.Beta.Organization.SpendLimits.Effective.List(
         new() { UserIds = ["user_01AbCdEfGh"], Period = [BetaSpendLimitPeriod.Monthly] }
     );

     await foreach (var effectiveLimit in page.Paginate())
     {
         if (effectiveLimit.Scope.TryPickBetaSpendLimitUser(out var userScope))
         {
             var amount = effectiveLimit.Amount ?? "unlimited";
             Console.WriteLine($"{userScope.UserID}: {effectiveLimit.PeriodToDateSpend} of {amount}");
         }
     }
     ```

     ```go Go
     client := anthropic.NewClient()

     effectiveLimits := client.Beta.Organization.SpendLimits.Effective.ListAutoPaging(context.Background(), anthropic.BetaOrganizationSpendLimitEffectiveListParams{
     	UserIDs: []string{"user_01AbCdEfGh"},
     	Period:  []anthropic.BetaSpendLimitPeriod{anthropic.BetaSpendLimitPeriodMonthly},
     })

     for effectiveLimits.Next() {
     	effectiveLimit := effectiveLimits.Current()
     	if userScope, ok := effectiveLimit.Scope.AsAny().(anthropic.BetaSpendLimitUserScope); ok {
     		amount := effectiveLimit.Amount
     		if !effectiveLimit.JSON.Amount.Valid() {
     			amount = "unlimited"
     		}
     		fmt.Printf("%s: %s of %s\n", userScope.UserID, effectiveLimit.PeriodToDateSpend, amount)
     	}
     }
     if err := effectiveLimits.Err(); err != nil {
     	log.Fatal(err)
     }
     ```

     ```java Java
     import com.anthropic.models.beta.organization.spendlimits.BetaSpendLimitPeriod;
     import com.anthropic.models.beta.organization.spendlimits.effective.EffectiveListParams;

     void main() {
         AnthropicClient client = AnthropicOkHttpClient.fromEnv();

         var params = EffectiveListParams.builder()
             .addUserId("user_01AbCdEfGh")
             .addPeriod(BetaSpendLimitPeriod.MONTHLY)
             .build();
         var effectiveLimits = client.beta().organization().spendLimits().effective().list(params);

         for (var effectiveLimit : effectiveLimits.autoPager()) {
             var amount = effectiveLimit.amount().orElse("unlimited");
             effectiveLimit.scope().user().ifPresent(userScope ->
                 IO.println(userScope.userId() + ": " + effectiveLimit.periodToDateSpend() + " of " + amount)
             );
         }
     }
     ```

     ```php PHP
     use Anthropic\Beta\Organization\SpendLimits\SpendLimitUserScope;
     // ...

     $client = new Client();

     $effectiveLimits = $client->beta->organization->spendLimits->effective->list(
         userIDs: ['user_01AbCdEfGh'],
         period: ['monthly'],
     );

     foreach ($effectiveLimits->pagingEachItem() as $effectiveLimit) {
         $scope = $effectiveLimit->scope;
         if ($scope instanceof SpendLimitUserScope) {
             $amount = $effectiveLimit->amount ?? 'unlimited';
             echo "{$scope->userID}: {$effectiveLimit->periodToDateSpend} of {$amount}\n";
         }
     }
     ```

     ```ruby Ruby
     client = Anthropic::Client.new

     page = client.beta.organization.spend_limits.effective.list(
       user_ids: ["user_01AbCdEfGh"],
       period: [:monthly]
     )

     page.auto_paging_each do |effective_limit|
       scope = effective_limit.scope
       if scope.is_a?(Anthropic::Models::Beta::Organization::BetaSpendLimitUserScope)
         amount = effective_limit.amount || "unlimited"
         puts "#{scope.user_id}: #{effective_limit.period_to_date_spend} of #{amount}"
       end
     end
     ```

     ```rust Rust
     use anthropic::{
         Client,
         types::beta::organization::spend_limits::{
             BetaSpendLimitPeriod, BetaSpendSummaryScope, effective::EffectiveListParams,
         },
     };

     #[tokio::main]
     async fn main() -> anthropic::Result<()> {
         let client = Client::from_env()?;

         let params = EffectiveListParams::new()
             .user_ids(["user_01AbCdEfGh"])
             .period([BetaSpendLimitPeriod::Monthly]);
         let mut effective_limits = client
             .beta()
             .organization()
             .spend_limits()
             .effective()
             .list(params)
             .auto_pager();

         while let Some(effective_limit) = effective_limits.try_next().await? {
             if let BetaSpendSummaryScope::User(scope) = effective_limit.scope {
                 let spend = effective_limit.period_to_date_spend;
                 let amount = effective_limit.amount.as_deref().unwrap_or("unlimited");
                 println!("{}: {spend} of {amount}", scope.user_id);
             }
         }
         Ok(())
     }
     ```
   </CodeGroup>

2. Raise the cap:

   <CodeGroup>
     ```bash cURL
     curl -X POST "https://api.anthropic.com/v1/organizations/spend_limits" \
       -H "content-type: application/json" \
       -H "x-api-key: $ANTHROPIC_API_KEY" \
       -H "anthropic-version: 2026-10-21" \
       -d '{
         "scope": {"type": "user", "user_id": "user_01AbCdEfGh"},
         "amount": "500000",
         "period": "monthly"
       }'
     ```

     ```bash CLI
     ant beta:organization:spend-limits set \
       --scope '{type: user, user_id: user_01AbCdEfGh}' \
       --amount 500000 \
       --period monthly
     ```

     ```python Python
     client = anthropic.Anthropic()

     spend_limit = client.beta.organization.spend_limits.set(
         scope={"type": "user", "user_id": "user_01AbCdEfGh"},
         amount="500000",
         period="monthly",
     )

     print(f"id: {spend_limit.id}")
     print(f"amount: {spend_limit.amount}")
     ```

     ```typescript TypeScript
     const client = new Anthropic();

     const spendLimit = await client.beta.organization.spendLimits.set({
       scope: { type: "user", user_id: "user_01AbCdEfGh" },
       amount: "500000",
       period: "monthly"
     });

     console.log(`id: ${spendLimit.id}`);
     console.log(`amount: ${spendLimit.amount}`);
     ```

     ```csharp C#
     using Anthropic.Models.Beta.Organization.SpendLimits;

     AnthropicClient client = new();

     var spendLimit = await client.Beta.Organization.SpendLimits.Set(
         new()
         {
             Scope = new BetaSpendLimitUserScope("user_01AbCdEfGh"),
             Amount = "500000",
             Period = BetaSpendLimitPeriod.Monthly,
         }
     );

     Console.WriteLine($"id: {spendLimit.ID}");
     Console.WriteLine($"amount: {spendLimit.Amount}");
     ```

     ```go Go
     client := anthropic.NewClient()

     spendLimit, err := client.Beta.Organization.SpendLimits.Set(context.Background(), anthropic.BetaOrganizationSpendLimitSetParams{
     	Scope: anthropic.BetaOrganizationSpendLimitSetParamsScopeUnion{
     		OfUser: &anthropic.BetaSpendLimitUserScopeParam{UserID: "user_01AbCdEfGh"},
     	},
     	Amount: anthropic.String("500000"),
     	Period: anthropic.BetaSpendLimitPeriodMonthly,
     })
     if err != nil {
     	log.Fatal(err)
     }

     fmt.Printf("id: %s\n", spendLimit.ID)
     fmt.Printf("amount: %s\n", spendLimit.Amount)
     ```

     ```java Java
     import com.anthropic.models.beta.organization.spendlimits.BetaSpendLimitPeriod;
     import com.anthropic.models.beta.organization.spendlimits.SpendLimitSetParams;

     void main() {
         AnthropicClient client = AnthropicOkHttpClient.fromEnv();

         var params = SpendLimitSetParams.builder()
             .userScope("user_01AbCdEfGh")
             .amount("500000")
             .period(BetaSpendLimitPeriod.MONTHLY)
             .build();
         var spendLimit = client.beta().organization().spendLimits().set(params);

         IO.println("id: " + spendLimit.id());
         IO.println("amount: " + spendLimit.amount().orElseThrow());
     }
     ```

     ```php PHP
     use Anthropic\Beta\Organization\SpendLimits\SpendLimitUserScope;
     // ...

     $client = new Client();

     $spendLimit = $client->beta->organization->spendLimits->set(
         scope: SpendLimitUserScope::with(userID: 'user_01AbCdEfGh'),
         amount: '500000',
         period: 'monthly',
     );

     echo "id: {$spendLimit->id}\n";
     echo "amount: {$spendLimit->amount}\n";
     ```

     ```ruby Ruby
     client = Anthropic::Client.new

     spend_limit = client.beta.organization.spend_limits.set(
       scope: { type: :user, user_id: "user_01AbCdEfGh" },
       amount: "500000",
       period: :monthly
     )

     puts "id: #{spend_limit.id}"
     puts "amount: #{spend_limit.amount}"
     ```

     ```rust Rust
     use anthropic::{
         Client,
         types::beta::organization::spend_limits::{
             BetaSpendLimitPeriod, SpendLimitSetParams, SpendLimitSetScope,
         },
     };

     #[tokio::main]
     async fn main() -> anthropic::Result<()> {
         let client = Client::from_env()?;

         let params = SpendLimitSetParams::builder()
             .scope(SpendLimitSetScope::user("user_01AbCdEfGh"))
             .amount("500000")
             .period(BetaSpendLimitPeriod::Monthly)
             .build();
         let spend_limit = client
             .beta()
             .organization()
             .spend_limits()
             .set(params)
             .await?;

         println!("id: {}", spend_limit.id);
         println!(
             "amount: {}",
             spend_limit.amount.as_deref().unwrap_or("none")
         );
         Ok(())
     }
     ```
   </CodeGroup>

3. If responders need broader access during an incident, pre-provision an incident-responders group whose [custom role](https://platform.claude.com/docs/en/manage-claude/user-management#custom-roles) grants it, and add the member for the duration:

   <CodeGroup>
     ```bash cURL
     curl -X POST "https://api.anthropic.com/v1/organizations/rbac_groups/rbac_group_01UvWxYzAbCdEfGhIjKlMn/members" \
       -H "content-type: application/json" \
       -H "x-api-key: $ANTHROPIC_API_KEY" \
       -H "anthropic-version: 2026-10-21" \
       -d '{"user_id": "user_01AbCdEfGh"}'
     ```

     ```bash CLI
     ant beta:organization:rbac-groups:members add \
       --rbac-group-id rbac_group_01UvWxYzAbCdEfGhIjKlMn \
       --user-id user_01AbCdEfGh
     ```

     ```python Python
     client = anthropic.Anthropic()

     member = client.beta.organization.rbac_groups.members.add(
         "rbac_group_01UvWxYzAbCdEfGhIjKlMn", user_id="user_01AbCdEfGh"
     )

     print(f"user_id: {member.user_id}")
     print(f"rbac_group_id: {member.rbac_group_id}")
     ```

     ```typescript TypeScript
     const client = new Anthropic();

     const member = await client.beta.organization.rbacGroups.members.add(
       "rbac_group_01UvWxYzAbCdEfGhIjKlMn",
       {
         user_id: "user_01AbCdEfGh"
       }
     );

     console.log(`user_id: ${member.user_id}`);
     console.log(`rbac_group_id: ${member.rbac_group_id}`);
     ```

     ```csharp C#
     AnthropicClient client = new();

     var member = await client.Beta.Organization.RbacGroups.Members.Add(
         "rbac_group_01UvWxYzAbCdEfGhIjKlMn",
         new() { UserID = "user_01AbCdEfGh" }
     );

     Console.WriteLine($"user_id: {member.UserID}");
     Console.WriteLine($"rbac_group_id: {member.RbacGroupID}");
     ```

     ```go Go
     client := anthropic.NewClient()

     member, err := client.Beta.Organization.RBACGroups.Members.Add(
     	context.Background(),
     	"rbac_group_01UvWxYzAbCdEfGhIjKlMn",
     	anthropic.BetaOrganizationRBACGroupMemberAddParams{
     		UserID: "user_01AbCdEfGh",
     	},
     )
     if err != nil {
     	log.Fatal(err)
     }

     fmt.Printf("user_id: %s\n", member.UserID)
     fmt.Printf("rbac_group_id: %s\n", member.RBACGroupID)
     ```

     ```java Java
     import com.anthropic.models.beta.organization.rbacgroups.members.MemberAddParams;

     void main() {
         AnthropicClient client = AnthropicOkHttpClient.fromEnv();

         var params = MemberAddParams.builder()
             .userId("user_01AbCdEfGh")
             .build();
         var member = client.beta().organization().rbacGroups().members()
             .add("rbac_group_01UvWxYzAbCdEfGhIjKlMn", params);

         IO.println("user_id: " + member.userId());
         IO.println("rbac_group_id: " + member.rbacGroupId());
     }
     ```

     ```php PHP
     $client = new Client();

     $member = $client->beta->organization->rbacGroups->members->add(
         'rbac_group_01UvWxYzAbCdEfGhIjKlMn',
         userID: 'user_01AbCdEfGh',
     );

     echo "user_id: {$member->userID}\n";
     echo "rbac_group_id: {$member->rbacGroupID}\n";
     ```

     ```ruby Ruby
     client = Anthropic::Client.new

     member = client.beta.organization.rbac_groups.members.add(
       "rbac_group_01UvWxYzAbCdEfGhIjKlMn",
       user_id: "user_01AbCdEfGh"
     )

     puts "user_id: #{member.user_id}"
     puts "rbac_group_id: #{member.rbac_group_id}"
     ```

     ```rust Rust
     let client = Client::from_env()?;

     let params = MemberAddParams::builder()
         .rbac_group_id("rbac_group_01UvWxYzAbCdEfGhIjKlMn")
         .user_id("user_01AbCdEfGh")
         .build();
     let member = client
         .beta()
         .organization()
         .rbac_groups()
         .members()
         .add(params)
         .await?;

     println!("user_id: {}", member.user_id);
     println!("rbac_group_id: {}", member.rbac_group_id);
     ```
   </CodeGroup>

   See [User management](https://platform.claude.com/docs/en/manage-claude/user-management#groups) for the group endpoints.

4. When your incident system marks the incident closed, roll both changes back: restore the spend limit you recorded in step 1 (or delete the override with `DELETE /v1/organizations/spend_limits/{spend_limit_id}` if the member had none), and remove the member from the group with `DELETE /v1/organizations/rbac_groups/{rbac_group_id}/members/{user_id}`.

## Frequently asked questions

### Does setting a spend limit directly resolve a member’s pending increase request?

No. `POST /v1/organizations/spend_limits` writes the override but leaves the pending request untouched. Use `POST /v1/organizations/spend_limit_increase_requests/{id}/approve` to resolve the request and write the override in one call.

### What happens when you delete a per-user override?

The member falls back to whatever they’d inherit from the hierarchy: their group, seat-tier, or organization default. If no default exists at any level, the member is unlimited.

### Can you set a seat-tier or organization-wide default through this API?

No. Only per-user overrides can be written through this API. Seat-tier, group, and organization-level defaults are configured in claude.ai Organization settings.

### Why does `period_to_date_spend` sometimes read as `"0"` for an active member?

The spend reading can be temporarily unavailable, in which case the field reads `"0"` rather than erroring. Treat it as informational.

## See also

<CardGroup cols={2}>
  <Card title="Spend Limits API reference" href="https://platform.claude.com/docs/en/api/beta/organization/spend_limits">
    Generated request and response schemas for every Spend Limits API endpoint.
  </Card>

  <Card title="Spend Limit Increase Requests API reference" href="https://platform.claude.com/docs/en/api/beta/organization/spend_limits/increase_requests">
    Generated request and response schemas for the increase-request endpoints.
  </Card>

  <Card title="Usage and Cost Analytics API" href="https://platform.claude.com/docs/en/manage-claude/usage-cost-analytics-api">
    Track token usage and costs for your organization.
  </Card>
</CardGroup>