---
title: Usage and Cost Analytics API
url: https://platform.claude.com/docs/en/manage-claude/usage-cost-analytics-api
description: Query token usage and cost for your Claude Console or Claude Enterprise organization by model, workspace, API key, actor, and more.
---

<Tip>
  The Admin API isn’t available to organizations on the claude.ai Team plan, and an individual Claude Console account can’t create an Admin API key.
</Tip>

If your company has a Claude Console organization, you can use the Admin API with that organization; see the [Admin API keys and tokens](https://platform.claude.com/docs/en/manage-claude/admin-api-keys) page. An individual Console account must first set up an organization on the [Organization settings](https://platform.claude.com/settings/organization) page (`platform.claude.com/settings/organization`) in the Claude Console.

The Usage and Cost Analytics API reports historical token usage and cost for your organization, broken down by the dimensions you choose, such as model, workspace, API key, or the user or service account behind each request. For Claude Console organizations, this data is similar to what the [Usage](https://platform.claude.com/spending/api-usage) and [Cost](https://platform.claude.com/spending/cost) pages of the Claude Console show.

The API has two endpoints:

* `GET /v1/organizations/analytics/usage` reports token counts and request counts.
* `GET /v1/organizations/analytics/cost` reports cost in USD.

The Usage and Cost Analytics API is in beta. Send the `anthropic-beta: analytics-usage-cost-2026-08-24` header and an [`anthropic-version`](https://platform.claude.com/docs/en/api/versioning) header on every request. The SDK and the `ant` CLI send both headers for you and fetch the remaining pages as you read the results, so `limit` sets only the page size.

Use this API to:

* **Attribute spend:** Break down cost and token usage by workspace, API key, model, service tier, or the identity that made each request.
* **Charge back by project:** In a Claude Enterprise organization, break down cost and token usage by [claude.ai project and project tag](https://platform.claude.com/docs/en/manage-claude/usage-cost-analytics-api/projects-and-project-tags).
* **Find top consumers:** Rank results by tokens, requests, or cost to answer questions such as “which API keys spend the most this month?”
* **Build time series:** Split results into daily, hourly, or per-minute buckets for dashboards and finance reports.
* **Integrate once:** The same endpoints, parameters, and response fields serve Claude Console and Claude Enterprise organizations.

The credential you send depends on your organization type. Claude Console organizations use a [Console Admin API key](https://platform.claude.com/docs/en/manage-claude/admin-api-keys#create-a-key-for-a-claude-console-organization) or another [Admin API credential](https://platform.claude.com/docs/en/manage-claude/admin-api#authentication), such as an access token with the `org:admin` scope. To get such a token, see the Admin API page’s [Access token](https://platform.claude.com/docs/en/manage-claude/admin-api#oauth-bearer-token) section.

Claude Enterprise organizations use a key with the `read:analytics` scope. The primary owner turns on the Analytics API in claude.ai, then creates the key there. See the Analytics APIs page’s [Get access to the Claude Enterprise Analytics API](https://platform.claude.com/docs/en/manage-claude/analytics-api#get-access-to-the-claude-enterprise-analytics-api) section.

To report across a parent organization’s child organizations, use a `read:analytics` key created at the parent organization level. See the [Report across a parent organization](https://platform.claude.com/docs/en/manage-claude/usage-cost-analytics-api#report-across-a-parent-organization) section.

On Claude Models on Google Cloud (Anthropic managed) and Claude Platform on AWS, requests use the platform’s own credentials instead. See [On a cloud platform](https://platform.claude.com/docs/en/manage-claude/usage-cost-analytics-api#on-a-cloud-platform).

The examples on this page read a key from the `ANTHROPIC_API_KEY` environment variable, so set it to your key before you run them. With an access token, set `ANTHROPIC_AUTH_TOKEN` instead and unset `ANTHROPIC_API_KEY`, because the SDK and the `ant` CLI use the key when both are set. A direct HTTP request sends the token in an `authorization: Bearer` header in place of the `x-api-key` header.

## Quick start

Get daily token usage for the first week of September, one row for each model and day:

<CodeGroup>
  ```bash cURL
  curl --globoff "https://api.anthropic.com/v1/organizations/analytics/usage?\
  starting_at=2026-09-01T00:00:00Z&\
  ending_at=2026-09-08T00:00:00Z&\
  time_bucket_width=1d&\
  group_by[]=model&\
  limit=10" \
    -H "anthropic-version: 2026-10-21" \
    -H "anthropic-beta: analytics-usage-cost-2026-08-24" \
    -H "x-api-key: $ANTHROPIC_API_KEY"
  ```

  ```bash CLI
  ant beta:organization:analytics:usage list \
    --starting-at 2026-09-01T00:00:00Z \
    --ending-at 2026-09-08T00:00:00Z \
    --time-bucket-width 1d \
    --group-by model \
    --limit 10
  ```

  ```python Python
  client = anthropic.Anthropic()

  rows = client.beta.organization.analytics.usage.list(
      starting_at="2026-09-01T00:00:00Z",
      ending_at="2026-09-08T00:00:00Z",
      time_bucket_width="1d",
      group_by=["model"],
      limit=10,
  )

  for row in rows:
      print(f"{row.starting_at} {row.group.model}: {row.usage.total_tokens}")
  ```

  ```typescript TypeScript
  const client = new Anthropic();

  const rows = await client.beta.organization.analytics.usage.list({
    starting_at: "2026-09-01T00:00:00Z",
    ending_at: "2026-09-08T00:00:00Z",
    time_bucket_width: "1d",
    group_by: ["model"],
    limit: 10
  });

  for await (const row of rows) {
    console.log(`${row.starting_at} ${row.group.model}: ${row.usage.total_tokens}`);
  }
  ```

  ```csharp C#
  using Anthropic.Models.Beta.Organization.Analytics;
  using Anthropic.Models.Beta.Organization.Analytics.Usage;

  AnthropicClient client = new();

  var page = await client.Beta.Organization.Analytics.Usage.List(
      new()
      {
          StartingAt = DateTimeOffset.Parse("2026-09-01T00:00:00Z"),
          EndingAt = DateTimeOffset.Parse("2026-09-08T00:00:00Z"),
          TimeBucketWidth = BetaAnalyticsTimeBucketWidth.Day,
          GroupBy = [BetaAnalyticsUsageGroupBy.Model],
          Limit = 10,
      }
  );

  await foreach (var row in page.Paginate())
  {
      Console.WriteLine($"{row.StartingAt} {row.Group.Model}: {row.Usage.TotalTokens}");
  }
  ```

  ```go Go
  client := anthropic.NewClient()

  rows := client.Beta.Organization.Analytics.Usage.ListAutoPaging(context.Background(), anthropic.BetaOrganizationAnalyticsUsageListParams{
  	StartingAt:      time.Date(2026, time.September, 1, 0, 0, 0, 0, time.UTC),
  	EndingAt:        anthropic.Time(time.Date(2026, time.September, 8, 0, 0, 0, 0, time.UTC)),
  	TimeBucketWidth: anthropic.BetaAnalyticsTimeBucketWidthDay,
  	GroupBy:         []anthropic.BetaAnalyticsUsageGroupBy{anthropic.BetaAnalyticsUsageGroupByModel},
  	Limit:           anthropic.Int(10),
  })

  for rows.Next() {
  	row := rows.Current()
  	fmt.Printf("%s %s: %d\n", row.StartingAt.Format(time.RFC3339), row.Group.Model, row.Usage.TotalTokens)
  }
  if err := rows.Err(); err != nil {
  	log.Fatal(err)
  }
  ```

  ```java Java
  import com.anthropic.models.beta.organization.analytics.BetaAnalyticsTimeBucketWidth;
  import com.anthropic.models.beta.organization.analytics.usage.BetaAnalyticsUsageGroupBy;
  import com.anthropic.models.beta.organization.analytics.usage.UsageListParams;
  import java.time.OffsetDateTime;

  void main() {
      AnthropicClient client = AnthropicOkHttpClient.fromEnv();

      var params = UsageListParams.builder()
          .startingAt(OffsetDateTime.parse("2026-09-01T00:00:00Z"))
          .endingAt(OffsetDateTime.parse("2026-09-08T00:00:00Z"))
          .timeBucketWidth(BetaAnalyticsTimeBucketWidth.DAY)
          .addGroupBy(BetaAnalyticsUsageGroupBy.MODEL)
          .limit(10)
          .build();
      var rows = client.beta().organization().analytics().usage().list(params);

      for (var row : rows.autoPager()) {
          IO.println(row.startingAt() + " " + row.group().model().orElse(null) + ": " + row.usage().totalTokens());
      }
  }
  ```

  ```php PHP
  $client = new Client();

  $rows = $client->beta->organization->analytics->usage->list(
      startingAt: new \DateTimeImmutable('2026-09-01T00:00:00Z'),
      endingAt: new \DateTimeImmutable('2026-09-08T00:00:00Z'),
      timeBucketWidth: '1d',
      groupBy: ['model'],
      limit: 10,
  );

  foreach ($rows->pagingEachItem() as $row) {
      $startingAt = $row->startingAt->format(\DateTimeInterface::ATOM);
      echo "{$startingAt} {$row->group->model}: {$row->usage->totalTokens}\n";
  }
  ```

  ```ruby Ruby
  client = Anthropic::Client.new

  page = client.beta.organization.analytics.usage.list(
    starting_at: Time.utc(2026, 9, 1),
    ending_at: Time.utc(2026, 9, 8),
    time_bucket_width: :"1d",
    group_by: [:model],
    limit: 10
  )

  page.auto_paging_each do |row|
    puts "#{row.starting_at} #{row.group.model}: #{row.usage.total_tokens}"
  end
  ```

  ```rust Rust
  // cargo add anthropic --features admin
  use anthropic::{
      Client, Timestamp,
      types::beta::organization::analytics::{
          BetaAnalyticsTimeBucketWidth,
          usage::{BetaAnalyticsUsageGroupBy, UsageListParams},
      },
  };

  #[tokio::main]
  async fn main() -> anthropic::Result<()> {
      let client = Client::from_env()?;

      let params = UsageListParams::builder()
          .starting_at(Timestamp::try_from("2026-09-01T00:00:00Z")?)
          .ending_at(Timestamp::try_from("2026-09-08T00:00:00Z")?)
          .time_bucket_width(BetaAnalyticsTimeBucketWidth::Day)
          .group_by([BetaAnalyticsUsageGroupBy::Model])
          .limit(10)
          .build();
      let mut rows = client
          .beta()
          .organization()
          .analytics()
          .usage()
          .list(params)
          .auto_pager();

      while let Some(row) = rows.try_next().await? {
          println!(
              "{} {}: {}",
              row.starting_at,
              row.group.model.as_deref().unwrap_or("none"),
              row.usage.total_tokens
          );
      }
      Ok(())
  }
  ```
</CodeGroup>

The response has one row for each model and day that has usage, largest `total_tokens` first. This example shows a single row:

```json
{
  "data": [
    {
      "starting_at": "2026-09-03T00:00:00Z",
      "ending_at": "2026-09-04T00:00:00Z",
      "group": {
        "product": null,
        "model": "claude-sonnet-5",
        "context_window": null,
        "inference_geo": null,
        "speed": null,
        "slack_channel_id": null,
        "claude_tag_category": null,
        "claude_tag_user_id": null,
        "rbac_group_id": null,
        "workspace_id": null,
        "service_tier": null,
        "user_profile_id": null,
        "agent_id": null,
        "environment_id": null,
        "deployment_id": null,
        "session_id": null,
        "actor": null,
        "actor_type": null,
        "api_key_id": null
      },
      "usage": {
        "uncached_input_tokens": 1284500,
        "cache_creation": {
          "ephemeral_1h_input_tokens": 0,
          "ephemeral_5m_input_tokens": 215300
        },
        "cache_read_input_tokens": 3200000,
        "output_tokens": 891000,
        "total_tokens": 5590800,
        "server_tool_use": {
          "web_search_requests": 12
        },
        "requests": 4210
      }
    }
  ],
  "has_more": true,
  "next_page": "page_V2mQ4dkt9HcbX3pLr...",
  "data_refreshed_at": "2026-09-18T16:02:11Z"
}
```

If you call these endpoints with an Admin API key, give the service that collects this data its own key. Store the key in a secrets manager and rotate it regularly. For a Console Admin API key, setting a [key expiration](https://platform.claude.com/docs/en/manage-claude/api-keys#key-expiration) when you create the key enforces the rotation. For a Console organization, you can use a [Workload Identity Federation](https://platform.claude.com/docs/en/manage-claude/workload-identity-federation) rule with the [`org:admin` scope](https://platform.claude.com/docs/en/manage-claude/wif-reference#oauth-scopes) instead. The service then gets short-lived tokens, and there’s no long-lived key to leak.

<Tip>
  **Set a User-Agent header for integrations**

  If you’re building an integration, set your User-Agent header to help Anthropic understand usage patterns:

  ```text wrap
  User-Agent: YourApp/1.0.0 (https://yourapp.com)
  ```
</Tip>

## How results are shaped

* **Every row has three parts:** `starting_at` and `ending_at` give the period the row covers, `group` holds every dimension, and `usage` (or `cost` on the cost endpoint) holds the metrics.
* **Dimensions are null unless grouped:** A dimension in `group` is `null` unless you list it in `group_by[]`. A grouped dimension is also `null` on rows that have no value for it, such as `model` on code execution usage. `group_by[]` takes up to five dimensions.
* **Rows are combinations:** Each row is one combination of the grouped dimensions. With no `group_by[]` and no `time_bucket_width`, the response is a single row that totals the whole range.
* **Time buckets are optional:** Set `time_bucket_width` to `1m`, `1h`, or `1d` to split each combination by UTC bucket; each row’s `starting_at` and `ending_at` are then its bucket’s bounds. Buckets with no usage or cost produce no rows.
* **Ranked by default:** The `order_by` metric ranks rows across the whole range, largest first by default. `order=asc` reverses the order. To build a time series, set `time_bucket_width` and `order_by=time`. Rows then come back one time bucket after another, newest bucket first by default. `order=asc` puts the oldest first. Within each bucket, the largest rows come first. A recent bucket might also have no rows because its data hasn’t arrived (see [Data freshness](https://platform.claude.com/docs/en/manage-claude/usage-cost-analytics-api#data-freshness)).
* **Filters work with or without grouping:** Most dimensions you can group by have a matching list filter. A misspelled model name matches nothing and returns no error.
* **Filters combine:** Each filter takes up to 100 values. In a query string, use bracket notation, such as `models[]=claude-opus-5-6`, and repeat the filter for each value. The API combines one filter’s values with OR, and it combines different filters with AND.

Dimensions such as `model` and `actor` apply to every organization. Some, such as `api_key_id`, apply only to Claude Console organizations, and others, such as `slack_channel_id`, apply only to Claude Enterprise organizations. A dimension that doesn’t apply to your organization is `null` on every row and its filter matches nothing. These dimensions return an error instead:

* **`rbac_group_id`:** It returns an error when teams aren’t available to your organization.
* **`organization_id`:** The dimension and its `organization_ids` (curl: `organization_ids[]`; java: `organizationIds`; php: `organizationIDs`; csharp: `OrganizationIds`; go: `OrganizationIDs`) filter return an error for any caller except a parent organization’s key. See [Report across a parent organization](https://platform.claude.com/docs/en/manage-claude/usage-cost-analytics-api#report-across-a-parent-organization).
* **`claude_project_id` and project tags:** Grouping or filtering by either returns a `400` error except for Claude Enterprise organizations with [access to project tags](https://platform.claude.com/docs/en/manage-claude/usage-cost-analytics-api/projects-and-project-tags#before-you-begin). Separate [rules for parent organization keys](https://platform.claude.com/docs/en/manage-claude/usage-cost-analytics-api/projects-and-project-tags/rules-and-limits#if-you-use-a-parent-organizations-key) apply.
* **Chat and session tags:** The rules for project tags also apply when you [include chat and session tags](https://platform.claude.com/docs/en/manage-claude/usage-cost-analytics-api/projects-and-project-tags/chat-and-session-tags).

The API reference for the [usage endpoint](https://platform.claude.com/docs/en/api/beta/organization/analytics/usage/list) and the [cost endpoint](https://platform.claude.com/docs/en/api/beta/organization/analytics/cost/list) lists every dimension, filter, and value.

### Actors

The `actor` dimension is who a request is attributed to: a user, a service account, a federated cloud identity (an AWS or Google Cloud principal, for organizations that access Claude through their cloud platform), or, when none of those is behind the request, the API key itself. When you group by `actor`, each row’s `actor` is an object whose `type` says which kind it is. Usage that can’t be attributed to any identity has `actor: null`.

[Personal keys and service account keys](https://platform.claude.com/docs/en/manage-claude/api-keys#key-types) act as the user or service account they’re linked to. Their requests show that identity as the `actor` and the key’s ID in `api_key_id`. Workspace keys (legacy) aren’t linked to an identity, so the `actor` is the key itself, and `api_key_id` holds its ID.

Requests made without an API key, such as from the Claude Console or with a [Workload Identity Federation](https://platform.claude.com/docs/en/manage-claude/workload-identity-federation) token, have `api_key_id: null`. With a Workload Identity Federation token, the `actor` is the service account the token acts as.

Whichever way a member signs in to Claude Code with their Claude Console account, the `actor` is that member. If Claude Code creates an API key at sign-in, `api_key_id` holds that key’s ID. The key lives in the [Claude Code workspace](https://platform.claude.com/docs/en/manage-claude/workspaces#claude-code-workspace). After a [sign-in without an API key](https://code.claude.com/docs/en/authentication#sign-in-without-an-api-key), `api_key_id` is `null`.

Token usage from some [Claude Managed Agents](https://platform.claude.com/docs/en/managed-agents/overview) sessions is attributed to an Anthropic-managed service account (`svac_...`). For this usage, `api_key_id` is `null`. The account isn’t listed with the service accounts that you create. See [Find session usage across your organization](https://platform.claude.com/docs/en/managed-agents/session-observability#find-session-usage-across-your-organization).

The `api_key_ids[]` and `actor_ids[]` filters answer different questions. `api_key_ids[]=apikey_...` matches every request the key authenticated, whoever it is attributed to. `actor_ids[]=apikey_...` matches only requests attributed to the key itself. To include usage with no API key in an `api_key_ids[]` filter, add an empty entry: `api_key_ids[]=`.

## Usage endpoint

`GET /v1/organizations/analytics/usage` returns token counts by type. `order_by` accepts `total_tokens` (the default), `output_tokens`, `uncached_input_tokens`, `requests`, or `time`.

For example, to see a week of usage for one workspace and one API key, broken down by service tier (one row for each tier, covering the whole week):

<CodeGroup>
  ```bash cURL
  curl --globoff "https://api.anthropic.com/v1/organizations/analytics/usage?\
  starting_at=2026-09-01T00:00:00Z&\
  ending_at=2026-09-08T00:00:00Z&\
  workspace_ids[]=wrkspc_01JwQvzr7rXLA5AGx3HKfFUJ&\
  api_key_ids[]=apikey_01Rj2N8SVvo6BePZj99NhmiT&\
  group_by[]=service_tier" \
    -H "anthropic-version: 2026-10-21" \
    -H "anthropic-beta: analytics-usage-cost-2026-08-24" \
    -H "x-api-key: $ANTHROPIC_API_KEY"
  ```

  ```bash CLI
  ant beta:organization:analytics:usage list \
    --starting-at 2026-09-01T00:00:00Z \
    --ending-at 2026-09-08T00:00:00Z \
    --workspace-id wrkspc_01JwQvzr7rXLA5AGx3HKfFUJ \
    --api-key-id apikey_01Rj2N8SVvo6BePZj99NhmiT \
    --group-by service_tier
  ```

  ```python Python
  client = anthropic.Anthropic()

  rows = client.beta.organization.analytics.usage.list(
      starting_at="2026-09-01T00:00:00Z",
      ending_at="2026-09-08T00:00:00Z",
      workspace_ids=["wrkspc_01JwQvzr7rXLA5AGx3HKfFUJ"],
      api_key_ids=["apikey_01Rj2N8SVvo6BePZj99NhmiT"],
      group_by=["service_tier"],
  )

  for row in rows:
      print(f"{row.group.service_tier}: {row.usage.total_tokens}")
  ```

  ```typescript TypeScript
  const client = new Anthropic();

  const rows = await client.beta.organization.analytics.usage.list({
    starting_at: "2026-09-01T00:00:00Z",
    ending_at: "2026-09-08T00:00:00Z",
    workspace_ids: ["wrkspc_01JwQvzr7rXLA5AGx3HKfFUJ"],
    api_key_ids: ["apikey_01Rj2N8SVvo6BePZj99NhmiT"],
    group_by: ["service_tier"]
  });

  for await (const row of rows) {
    console.log(`${row.group.service_tier}: ${row.usage.total_tokens}`);
  }
  ```

  ```csharp C#
  using Anthropic.Models.Beta.Organization.Analytics.Usage;

  AnthropicClient client = new();

  var page = await client.Beta.Organization.Analytics.Usage.List(
      new()
      {
          StartingAt = DateTimeOffset.Parse("2026-09-01T00:00:00Z"),
          EndingAt = DateTimeOffset.Parse("2026-09-08T00:00:00Z"),
          WorkspaceIds = ["wrkspc_01JwQvzr7rXLA5AGx3HKfFUJ"],
          ApiKeyIds = ["apikey_01Rj2N8SVvo6BePZj99NhmiT"],
          GroupBy = [BetaAnalyticsUsageGroupBy.ServiceTier],
      }
  );

  await foreach (var row in page.Paginate())
  {
      Console.WriteLine($"{row.Group.ServiceTier?.Raw()}: {row.Usage.TotalTokens}");
  }
  ```

  ```go Go
  client := anthropic.NewClient()

  rows := client.Beta.Organization.Analytics.Usage.ListAutoPaging(context.Background(), anthropic.BetaOrganizationAnalyticsUsageListParams{
  	StartingAt:   time.Date(2026, time.September, 1, 0, 0, 0, 0, time.UTC),
  	EndingAt:     anthropic.Time(time.Date(2026, time.September, 8, 0, 0, 0, 0, time.UTC)),
  	WorkspaceIDs: []string{"wrkspc_01JwQvzr7rXLA5AGx3HKfFUJ"},
  	APIKeyIDs:    []string{"apikey_01Rj2N8SVvo6BePZj99NhmiT"},
  	GroupBy:      []anthropic.BetaAnalyticsUsageGroupBy{anthropic.BetaAnalyticsUsageGroupByServiceTier},
  })

  for rows.Next() {
  	row := rows.Current()
  	fmt.Printf("%s: %d\n", row.Group.ServiceTier, row.Usage.TotalTokens)
  }
  if err := rows.Err(); err != nil {
  	log.Fatal(err)
  }
  ```

  ```java Java
  import com.anthropic.models.beta.organization.analytics.usage.BetaAnalyticsUsageGroupBy;
  import com.anthropic.models.beta.organization.analytics.usage.UsageListParams;
  import java.time.OffsetDateTime;

  void main() {
      AnthropicClient client = AnthropicOkHttpClient.fromEnv();

      var params = UsageListParams.builder()
          .startingAt(OffsetDateTime.parse("2026-09-01T00:00:00Z"))
          .endingAt(OffsetDateTime.parse("2026-09-08T00:00:00Z"))
          .addWorkspaceId("wrkspc_01JwQvzr7rXLA5AGx3HKfFUJ")
          .addApiKeyId("apikey_01Rj2N8SVvo6BePZj99NhmiT")
          .addGroupBy(BetaAnalyticsUsageGroupBy.SERVICE_TIER)
          .build();
      var rows = client.beta().organization().analytics().usage().list(params);

      for (var row : rows.autoPager()) {
          IO.println(row.group().serviceTier().orElse(null) + ": " + row.usage().totalTokens());
      }
  }
  ```

  ```php PHP
  $client = new Client();

  $rows = $client->beta->organization->analytics->usage->list(
      startingAt: new \DateTimeImmutable('2026-09-01T00:00:00Z'),
      endingAt: new \DateTimeImmutable('2026-09-08T00:00:00Z'),
      workspaceIDs: ['wrkspc_01JwQvzr7rXLA5AGx3HKfFUJ'],
      apiKeyIDs: ['apikey_01Rj2N8SVvo6BePZj99NhmiT'],
      groupBy: ['service_tier'],
  );

  foreach ($rows->pagingEachItem() as $row) {
      echo "{$row->group->serviceTier}: {$row->usage->totalTokens}\n";
  }
  ```

  ```ruby Ruby
  client = Anthropic::Client.new

  page = client.beta.organization.analytics.usage.list(
    starting_at: Time.utc(2026, 9, 1),
    ending_at: Time.utc(2026, 9, 8),
    workspace_ids: ["wrkspc_01JwQvzr7rXLA5AGx3HKfFUJ"],
    api_key_ids: ["apikey_01Rj2N8SVvo6BePZj99NhmiT"],
    group_by: [:service_tier]
  )

  page.auto_paging_each do |row|
    puts "#{row.group.service_tier}: #{row.usage.total_tokens}"
  end
  ```

  ```rust Rust
  use anthropic::{
      Client, Timestamp,
      types::beta::organization::analytics::usage::{BetaAnalyticsUsageGroupBy, UsageListParams},
  };

  #[tokio::main]
  async fn main() -> anthropic::Result<()> {
      let client = Client::from_env()?;

      let params = UsageListParams::builder()
          .starting_at(Timestamp::try_from("2026-09-01T00:00:00Z")?)
          .ending_at(Timestamp::try_from("2026-09-08T00:00:00Z")?)
          .workspace_ids(["wrkspc_01JwQvzr7rXLA5AGx3HKfFUJ"])
          .api_key_ids(["apikey_01Rj2N8SVvo6BePZj99NhmiT"])
          .group_by([BetaAnalyticsUsageGroupBy::ServiceTier])
          .build();
      let mut rows = client
          .beta()
          .organization()
          .analytics()
          .usage()
          .list(params)
          .auto_pager();

      while let Some(row) = rows.try_next().await? {
          let tier = row.group.service_tier.as_ref();
          let tier = tier.map_or("none", |tier| tier.as_str());
          println!("{tier}: {}", row.usage.total_tokens);
      }
      Ok(())
  }
  ```
</CodeGroup>

To look up API key and workspace IDs, use the [List API Keys](https://platform.claude.com/docs/en/api/organization/api_keys/list) and [List Workspaces](https://platform.claude.com/docs/en/api/organization/workspaces/list) endpoints or the Claude Console.

To find which users, service accounts, and API keys made the most requests in a month:

<CodeGroup>
  ```bash cURL
  curl --globoff "https://api.anthropic.com/v1/organizations/analytics/usage?\
  starting_at=2026-09-01T00:00:00Z&\
  ending_at=2026-10-01T00:00:00Z&\
  group_by[]=actor&\
  order_by=requests&\
  limit=25" \
    -H "anthropic-version: 2026-10-21" \
    -H "anthropic-beta: analytics-usage-cost-2026-08-24" \
    -H "x-api-key: $ANTHROPIC_API_KEY"
  ```

  ```bash CLI
  ant beta:organization:analytics:usage list \
    --starting-at 2026-09-01T00:00:00Z \
    --ending-at 2026-10-01T00:00:00Z \
    --group-by actor \
    --order-by requests \
    --limit 25
  ```

  ```python Python
  client = anthropic.Anthropic()

  rows = client.beta.organization.analytics.usage.list(
      starting_at="2026-09-01T00:00:00Z",
      ending_at="2026-10-01T00:00:00Z",
      group_by=["actor"],
      order_by="requests",
      limit=25,
  )

  for row in rows:
      print(f"{row.group.actor}: {row.usage.requests}")
  ```

  ```typescript TypeScript
  const client = new Anthropic();

  const rows = await client.beta.organization.analytics.usage.list({
    starting_at: "2026-09-01T00:00:00Z",
    ending_at: "2026-10-01T00:00:00Z",
    group_by: ["actor"],
    order_by: "requests",
    limit: 25
  });

  for await (const row of rows) {
    console.log(`${JSON.stringify(row.group.actor)}: ${row.usage.requests}`);
  }
  ```

  ```csharp C#
  using Anthropic.Models.Beta.Organization.Analytics.Usage;

  AnthropicClient client = new();

  var page = await client.Beta.Organization.Analytics.Usage.List(
      new()
      {
          StartingAt = DateTimeOffset.Parse("2026-09-01T00:00:00Z"),
          EndingAt = DateTimeOffset.Parse("2026-10-01T00:00:00Z"),
          GroupBy = [BetaAnalyticsUsageGroupBy.Actor],
          OrderBy = BetaAnalyticsUsageOrderBy.Requests,
          Limit = 25,
      }
  );

  await foreach (var row in page.Paginate())
  {
      Console.WriteLine($"{row.Group.Actor?.Json}: {row.Usage.Requests}");
  }
  ```

  ```go Go
  client := anthropic.NewClient()

  rows := client.Beta.Organization.Analytics.Usage.ListAutoPaging(context.Background(), anthropic.BetaOrganizationAnalyticsUsageListParams{
  	StartingAt: time.Date(2026, time.September, 1, 0, 0, 0, 0, time.UTC),
  	EndingAt:   anthropic.Time(time.Date(2026, time.October, 1, 0, 0, 0, 0, time.UTC)),
  	GroupBy:    []anthropic.BetaAnalyticsUsageGroupBy{anthropic.BetaAnalyticsUsageGroupByActor},
  	OrderBy:    anthropic.BetaAnalyticsUsageOrderByRequests,
  	Limit:      anthropic.Int(25),
  })

  for rows.Next() {
  	row := rows.Current()
  	fmt.Printf("%s: %d\n", row.Group.Actor.RawJSON(), row.Usage.Requests)
  }
  if err := rows.Err(); err != nil {
  	log.Fatal(err)
  }
  ```

  ```java Java
  import com.anthropic.models.beta.organization.analytics.usage.BetaAnalyticsUsageGroupBy;
  import com.anthropic.models.beta.organization.analytics.usage.BetaAnalyticsUsageOrderBy;
  import com.anthropic.models.beta.organization.analytics.usage.UsageListParams;
  import java.time.OffsetDateTime;

  void main() {
      AnthropicClient client = AnthropicOkHttpClient.fromEnv();

      var params = UsageListParams.builder()
          .startingAt(OffsetDateTime.parse("2026-09-01T00:00:00Z"))
          .endingAt(OffsetDateTime.parse("2026-10-01T00:00:00Z"))
          .addGroupBy(BetaAnalyticsUsageGroupBy.ACTOR)
          .orderBy(BetaAnalyticsUsageOrderBy.REQUESTS)
          .limit(25)
          .build();
      var rows = client.beta().organization().analytics().usage().list(params);

      for (var row : rows.autoPager()) {
          IO.println(row.group().actor().orElse(null) + ": " + row.usage().requests().orElse(null));
      }
  }
  ```

  ```php PHP
  $client = new Client();

  $rows = $client->beta->organization->analytics->usage->list(
      startingAt: new \DateTimeImmutable('2026-09-01T00:00:00Z'),
      endingAt: new \DateTimeImmutable('2026-10-01T00:00:00Z'),
      groupBy: ['actor'],
      orderBy: 'requests',
      limit: 25,
  );

  foreach ($rows->pagingEachItem() as $row) {
      $actor = json_encode($row->group->actor);
      echo "{$actor}: {$row->usage->requests}\n";
  }
  ```

  ```ruby Ruby
  client = Anthropic::Client.new

  page = client.beta.organization.analytics.usage.list(
    starting_at: Time.utc(2026, 9, 1),
    ending_at: Time.utc(2026, 10, 1),
    group_by: [:actor],
    order_by: :requests,
    limit: 25
  )

  page.auto_paging_each do |row|
    puts "#{row.group.actor}: #{row.usage.requests}"
  end
  ```

  ```rust Rust
  use anthropic::{
      Client, Timestamp,
      types::beta::organization::analytics::usage::{
          BetaAnalyticsUsageGroupBy, BetaAnalyticsUsageOrderBy, UsageListParams,
      },
  };

  #[tokio::main]
  async fn main() -> anthropic::Result<()> {
      let client = Client::from_env()?;

      let params = UsageListParams::builder()
          .starting_at(Timestamp::try_from("2026-09-01T00:00:00Z")?)
          .ending_at(Timestamp::try_from("2026-10-01T00:00:00Z")?)
          .group_by([BetaAnalyticsUsageGroupBy::Actor])
          .order_by(BetaAnalyticsUsageOrderBy::Requests)
          .limit(25)
          .build();
      let mut rows = client
          .beta()
          .organization()
          .analytics()
          .usage()
          .list(params)
          .auto_pager();

      while let Some(row) = rows.try_next().await? {
          println!("{:?}: {:?}", row.group.actor, row.usage.requests);
      }
      Ok(())
  }
  ```
</CodeGroup>

## Cost endpoint

`GET /v1/organizations/analytics/cost` accepts the same filters, dimensions, and time buckets as the `/usage` endpoint. Each row’s `cost` object holds `amount` (the cost after discounts and before any credits are applied), `list_amount` (the cost at list prices), `currency` (always `"USD"`), and `requests`. Amounts are decimal strings in cents with six decimal places: `"41280.000000"` is $412.80 USD. `order_by` accepts `amount` (the default), `list_amount`, or `time`.

Two extra dimensions exist only on this endpoint and don’t count toward the five-dimension limit: `group_by[]=cost_type` splits each row into one row for every cost type, and `group_by[]=token_type` splits token cost into one row for every token type. `limit` doesn’t apply to these two dimensions either, so a page can hold more than `limit` rows. For example, cost by model, cost type, and token type for a month:

<CodeGroup>
  ```bash cURL
  curl --globoff "https://api.anthropic.com/v1/organizations/analytics/cost?\
  starting_at=2026-09-01T00:00:00Z&\
  ending_at=2026-10-01T00:00:00Z&\
  group_by[]=model&\
  group_by[]=cost_type&\
  group_by[]=token_type" \
    -H "anthropic-version: 2026-10-21" \
    -H "anthropic-beta: analytics-usage-cost-2026-08-24" \
    -H "x-api-key: $ANTHROPIC_API_KEY"
  ```

  ```bash CLI
  ant beta:organization:analytics:cost list \
    --starting-at 2026-09-01T00:00:00Z \
    --ending-at 2026-10-01T00:00:00Z \
    --group-by model \
    --group-by cost_type \
    --group-by token_type
  ```

  ```python Python
  client = anthropic.Anthropic()

  rows = client.beta.organization.analytics.cost.list(
      starting_at="2026-09-01T00:00:00Z",
      ending_at="2026-10-01T00:00:00Z",
      group_by=["model", "cost_type", "token_type"],
  )

  for row in rows:
      print(
          f"{row.group.model} {row.group.cost_type} {row.group.token_type}: {row.cost.amount}"
      )
  ```

  ```typescript TypeScript
  const client = new Anthropic();

  const rows = await client.beta.organization.analytics.cost.list({
    starting_at: "2026-09-01T00:00:00Z",
    ending_at: "2026-10-01T00:00:00Z",
    group_by: ["model", "cost_type", "token_type"]
  });

  for await (const row of rows) {
    console.log(
      `${row.group.model} ${row.group.cost_type} ${row.group.token_type}: ${row.cost.amount}`
    );
  }
  ```

  ```csharp C#
  using Anthropic.Models.Beta.Organization.Analytics.Cost;

  AnthropicClient client = new();

  var page = await client.Beta.Organization.Analytics.Cost.List(
      new()
      {
          StartingAt = DateTimeOffset.Parse("2026-09-01T00:00:00Z"),
          EndingAt = DateTimeOffset.Parse("2026-10-01T00:00:00Z"),
          GroupBy = [BetaAnalyticsCostGroupBy.Model, BetaAnalyticsCostGroupBy.CostType, BetaAnalyticsCostGroupBy.TokenType],
      }
  );

  await foreach (var row in page.Paginate())
  {
      Console.WriteLine(
          $"{row.Group.Model} {row.Group.CostType?.Raw()} {row.Group.TokenType?.Raw()}: {row.Cost.Amount}"
      );
  }
  ```

  ```go Go
  client := anthropic.NewClient()

  rows := client.Beta.Organization.Analytics.Cost.ListAutoPaging(context.Background(), anthropic.BetaOrganizationAnalyticsCostListParams{
  	StartingAt: time.Date(2026, time.September, 1, 0, 0, 0, 0, time.UTC),
  	EndingAt:   anthropic.Time(time.Date(2026, time.October, 1, 0, 0, 0, 0, time.UTC)),
  	GroupBy:    []anthropic.BetaAnalyticsCostGroupBy{anthropic.BetaAnalyticsCostGroupByModel, anthropic.BetaAnalyticsCostGroupByCostType, anthropic.BetaAnalyticsCostGroupByTokenType},
  })

  for rows.Next() {
  	row := rows.Current()
  	fmt.Printf("%s %s %s: %s\n", row.Group.Model, row.Group.CostType, row.Group.TokenType, row.Cost.Amount)
  }
  if err := rows.Err(); err != nil {
  	log.Fatal(err)
  }
  ```

  ```java Java
  import com.anthropic.models.beta.organization.analytics.cost.BetaAnalyticsCostGroupBy;
  import com.anthropic.models.beta.organization.analytics.cost.CostListParams;
  import java.time.OffsetDateTime;

  void main() {
      AnthropicClient client = AnthropicOkHttpClient.fromEnv();

      var params = CostListParams.builder()
          .startingAt(OffsetDateTime.parse("2026-09-01T00:00:00Z"))
          .endingAt(OffsetDateTime.parse("2026-10-01T00:00:00Z"))
          .addGroupBy(BetaAnalyticsCostGroupBy.MODEL)
          .addGroupBy(BetaAnalyticsCostGroupBy.COST_TYPE)
          .addGroupBy(BetaAnalyticsCostGroupBy.TOKEN_TYPE)
          .build();
      var rows = client.beta().organization().analytics().cost().list(params);

      for (var row : rows.autoPager()) {
          var group = row.group();
          IO.println(
              group.model().orElse(null) + " " + group.costType().orElse(null) + " "
                  + group.tokenType().orElse(null) + ": " + row.cost().amount()
          );
      }
  }
  ```

  ```php PHP
  $client = new Client();

  $rows = $client->beta->organization->analytics->cost->list(
      startingAt: new \DateTimeImmutable('2026-09-01T00:00:00Z'),
      endingAt: new \DateTimeImmutable('2026-10-01T00:00:00Z'),
      groupBy: ['model', 'cost_type', 'token_type'],
  );

  foreach ($rows->pagingEachItem() as $row) {
      $group = $row->group;
      echo "{$group->model} {$group->costType} {$group->tokenType}: {$row->cost->amount}\n";
  }
  ```

  ```ruby Ruby
  client = Anthropic::Client.new

  page = client.beta.organization.analytics.cost.list(
    starting_at: Time.utc(2026, 9, 1),
    ending_at: Time.utc(2026, 10, 1),
    group_by: [:model, :cost_type, :token_type]
  )

  page.auto_paging_each do |row|
    group = row.group
    puts "#{group.model} #{group.cost_type} #{group.token_type}: #{row.cost.amount}"
  end
  ```

  ```rust Rust
  use anthropic::{
      Client, Timestamp,
      types::beta::organization::analytics::cost::{BetaAnalyticsCostGroupBy, CostListParams},
  };

  #[tokio::main]
  async fn main() -> anthropic::Result<()> {
      let client = Client::from_env()?;

      let params = CostListParams::builder()
          .starting_at(Timestamp::try_from("2026-09-01T00:00:00Z")?)
          .ending_at(Timestamp::try_from("2026-10-01T00:00:00Z")?)
          .group_by([
              BetaAnalyticsCostGroupBy::Model,
              BetaAnalyticsCostGroupBy::CostType,
              BetaAnalyticsCostGroupBy::TokenType,
          ])
          .build();
      let mut rows = client
          .beta()
          .organization()
          .analytics()
          .cost()
          .list(params)
          .auto_pager();

      while let Some(row) = rows.try_next().await? {
          println!(
              "{:?} {:?} {:?}: {}",
              row.group.model, row.group.cost_type, row.group.token_type, row.cost.amount
          );
      }
      Ok(())
  }
  ```
</CodeGroup>

For each model, the response has five `tokens` rows (one for every token type) plus one row each for `web_search`, `code_execution`, and `session_usage`. One of those rows:

```json
{
  "starting_at": "2026-09-01T00:00:00Z",
  "ending_at": "2026-10-01T00:00:00Z",
  "group": {
    "model": "claude-opus-5",
    ...,
    "cost_type": "tokens",
    "token_type": "cache_read_input_tokens"
  },
  "cost": {
    "currency": "USD",
    "amount": "41280.000000",
    "list_amount": "51600.000000",
    "requests": null
  }
}
```

The `group` object carries every dimension and is abbreviated here. With `group_by[]=cost_type` or `token_type` specified, `requests` is `null` on every row.

<Warning>
  Requests served under a Priority Tier commitment appear on the usage endpoint with `service_tier: "priority"` but contribute zero token cost to `amount` and `list_amount`, because your commitment covers them; the commitment fee is billed separately and isn’t in this data. Web search on those requests is billed at the standard rate. Requests beyond your committed capacity are served and priced at the standard tier.
</Warning>

## Date ranges and time buckets

* Timestamps are RFC 3339 with a UTC offset, for example `2026-09-01T00:00:00Z`. `starting_at` is inclusive and `ending_at` is exclusive.
* `starting_at` must be on or after January 1, 2026, and within the last 456 days. A request can span at most 31 days; `ending_at` defaults to 31 days after `starting_at` or the current time, whichever is earlier.
* `ending_at` is required whenever `time_bucket_width` is set, and with `time_bucket_width=1m` a request can span at most 24 hours.
* A request that groups by claude.ai project or project tag has its own limits on the range, the time bucket, and `ending_at`. See [Limits on grouping by project or project tag](https://platform.claude.com/docs/en/manage-claude/usage-cost-analytics-api/projects-and-project-tags/rules-and-limits#limits-on-grouping).
* Both ends of the range are rounded down to a UTC bucket boundary, or to the hour when `time_bucket_width` isn’t set. For example, with `time_bucket_width=1h`, a `starting_at` of `2026-09-01T10:43:00Z` is treated as `2026-09-01T10:00:00Z` and an `ending_at` of `2026-09-01T15:43:00Z` as `2026-09-01T15:00:00Z`, so the response covers 10:00 to 15:00 UTC.

## Data freshness

Every response includes a `data_refreshed_at` timestamp. Usage after that time is missing or partial, and earlier usage might be too. When no data is available for any part of the requested range, `data_refreshed_at` is `null` and `data` is empty. Data typically refreshes within 4 hours of the underlying usage and can take up to 24 hours. Values can change later, and there’s no fixed date after which a month’s values are final.

## On a cloud platform

**Claude Platform on AWS:** Both endpoints are available. Requests use the Claude Platform on AWS base URL and its authentication, not an Admin API key (see [Making requests](https://platform.claude.com/docs/en/build-with-claude/claude-platform-on-aws#making-requests)). AWS IAM authorizes the requests through the [`ListAccountUsage` and `ListAccountCost` actions](https://platform.claude.com/docs/en/api/claude-platform-on-aws-iam-actions#usage-and-cost). Each request covers only the workspaces in the AWS region of the endpoint you call, so call each region’s endpoint to cover your whole organization.

On Claude Platform on AWS, these dimensions are `null` on every row:

* `user_profile_id`, `claude_tag_category`, and `claude_tag_user_id`
* The Claude Managed Agents dimensions: `agent_id`, `environment_id`, `deployment_id`, and `session_id`

**Claude Models on Google Cloud (Anthropic managed):** Both endpoints are available. Call them through the [organization-level base URL](https://platform.claude.com/docs/en/build-with-claude/claude-models-on-google-cloud/anthropic-managed#making-requests) with Google Cloud credentials instead of an Admin API key. The `/usage` endpoint needs the `usageAnalytics.list` [IAM permission](https://platform.claude.com/docs/en/api/claude-models-on-google-cloud-anthropic-managed-iam-permissions#usage-reports), and the `/cost` endpoint needs `costAnalytics.list`.

## Report across a parent organization

Both endpoints can report across a parent organization’s child organizations (the organizations linked under it). Use a `read:analytics` [key created at the parent organization level](https://platform.claude.com/docs/en/manage-claude/admin-api-keys#create-a-key-for-a-parent-organization).

By default, each row sums usage or cost across the child organizations. Two parameters, which only a parent organization’s key can use, change that:

* **Split by organization:** `group_by[]=organization_id` gives each child organization its own rows.
* **Choose organizations:** `organization_ids[]` limits the report to the child organizations whose IDs you list. An ID that isn’t one of the parent’s child organizations matches nothing.

This request gets October’s cost for each child organization:

<CodeGroup>
  ```bash cURL
  curl --globoff "https://api.anthropic.com/v1/organizations/analytics/cost?\
  starting_at=2026-10-01T00:00:00Z&\
  ending_at=2026-11-01T00:00:00Z&\
  group_by[]=organization_id&\
  limit=100" \
    -H "anthropic-version: 2026-10-21" \
    -H "anthropic-beta: analytics-usage-cost-2026-08-24" \
    -H "x-api-key: $ANTHROPIC_API_KEY"
  ```

  ```bash CLI
  ant beta:organization:analytics:cost list \
    --starting-at 2026-10-01T00:00:00Z \
    --ending-at 2026-11-01T00:00:00Z \
    --group-by organization_id \
    --limit 100
  ```

  ```python Python
  client = anthropic.Anthropic()

  rows = client.beta.organization.analytics.cost.list(
      starting_at="2026-10-01T00:00:00Z",
      ending_at="2026-11-01T00:00:00Z",
      group_by=["organization_id"],
      limit=100,
  )

  for row in rows:
      print(f"{row.group.organization_id}: {row.cost.amount} cents")
  ```

  ```typescript TypeScript
  const client = new Anthropic();

  const rows = await client.beta.organization.analytics.cost.list({
    starting_at: "2026-10-01T00:00:00Z",
    ending_at: "2026-11-01T00:00:00Z",
    group_by: ["organization_id"],
    limit: 100
  });

  for await (const row of rows) {
    console.log(`${row.group.organization_id}: ${row.cost.amount} cents`);
  }
  ```

  ```csharp C#
  using Anthropic.Models.Beta.Organization.Analytics.Cost;

  AnthropicClient client = new();

  var page = await client.Beta.Organization.Analytics.Cost.List(
      new()
      {
          StartingAt = DateTimeOffset.Parse("2026-10-01T00:00:00Z"),
          EndingAt = DateTimeOffset.Parse("2026-11-01T00:00:00Z"),
          GroupBy = [BetaAnalyticsCostGroupBy.OrganizationID],
          Limit = 100,
      }
  );

  await foreach (var row in page.Paginate())
  {
      Console.WriteLine($"{row.Group.OrganizationID}: {row.Cost.Amount} cents");
  }
  ```

  ```go Go
  client := anthropic.NewClient()

  rows := client.Beta.Organization.Analytics.Cost.ListAutoPaging(context.Background(), anthropic.BetaOrganizationAnalyticsCostListParams{
  	StartingAt: time.Date(2026, time.October, 1, 0, 0, 0, 0, time.UTC),
  	EndingAt:   anthropic.Time(time.Date(2026, time.November, 1, 0, 0, 0, 0, time.UTC)),
  	GroupBy:    []anthropic.BetaAnalyticsCostGroupBy{anthropic.BetaAnalyticsCostGroupByOrganizationID},
  	Limit:      anthropic.Int(100),
  })

  for rows.Next() {
  	row := rows.Current()
  	fmt.Printf("%s: %s cents\n", row.Group.OrganizationID, row.Cost.Amount)
  }
  if err := rows.Err(); err != nil {
  	log.Fatal(err)
  }
  ```

  ```java Java
  import com.anthropic.models.beta.organization.analytics.cost.BetaAnalyticsCostGroupBy;
  import com.anthropic.models.beta.organization.analytics.cost.CostListParams;
  import java.time.OffsetDateTime;

  void main() {
      AnthropicClient client = AnthropicOkHttpClient.fromEnv();

      var params = CostListParams.builder()
          .startingAt(OffsetDateTime.parse("2026-10-01T00:00:00Z"))
          .endingAt(OffsetDateTime.parse("2026-11-01T00:00:00Z"))
          .addGroupBy(BetaAnalyticsCostGroupBy.ORGANIZATION_ID)
          .limit(100)
          .build();
      var rows = client.beta().organization().analytics().cost().list(params);

      for (var row : rows.autoPager()) {
          IO.println(row.group().organizationId().orElse(null) + ": " + row.cost().amount() + " cents");
      }
  }
  ```

  ```php PHP
  $client = new Client();

  $rows = $client->beta->organization->analytics->cost->list(
      startingAt: new \DateTimeImmutable('2026-10-01T00:00:00Z'),
      endingAt: new \DateTimeImmutable('2026-11-01T00:00:00Z'),
      groupBy: ['organization_id'],
      limit: 100,
  );

  foreach ($rows->pagingEachItem() as $row) {
      echo "{$row->group->organizationID}: {$row->cost->amount} cents\n";
  }
  ```

  ```ruby Ruby
  client = Anthropic::Client.new

  page = client.beta.organization.analytics.cost.list(
    starting_at: Time.utc(2026, 10, 1),
    ending_at: Time.utc(2026, 11, 1),
    group_by: [:organization_id],
    limit: 100
  )

  page.auto_paging_each do |row|
    puts "#{row.group.organization_id}: #{row.cost.amount} cents"
  end
  ```

  ```rust Rust
  use anthropic::{
      Client, Timestamp,
      types::beta::organization::analytics::cost::{BetaAnalyticsCostGroupBy, CostListParams},
  };

  #[tokio::main]
  async fn main() -> anthropic::Result<()> {
      let client = Client::from_env()?;

      let params = CostListParams::builder()
          .starting_at(Timestamp::try_from("2026-10-01T00:00:00Z")?)
          .ending_at(Timestamp::try_from("2026-11-01T00:00:00Z")?)
          .group_by([BetaAnalyticsCostGroupBy::OrganizationId])
          .limit(100)
          .build();
      let mut rows = client
          .beta()
          .organization()
          .analytics()
          .cost()
          .list(params)
          .auto_pager();

      while let Some(row) = rows.try_next().await? {
          println!(
              "{}: {} cents",
              row.group.organization_id.as_deref().unwrap_or("none"),
              row.cost.amount
          );
      }
      Ok(())
  }
  ```
</CodeGroup>

A report covers the child organizations at the time of the request. It includes their usage from before they joined and leaves out all usage of organizations that have left. It also leaves out child organizations with [HIPAA readiness](https://platform.claude.com/docs/en/manage-claude/api-and-data-retention#hipaa-readiness) enabled, and nothing in the response says so.

## Migrate from the Usage and Cost API

This section is for organizations that call the legacy [Usage and Cost API](https://platform.claude.com/docs/en/manage-claude/usage-cost-api) (`/v1/organizations/usage_report/messages` and `/v1/organizations/cost_report`). Your credential and the `anthropic-version` header carry over. So do the names `starting_at` and `ending_at`, the `[]` suffix on array parameters, the pagination field names, and the token and cost field names. The usage endpoint’s bucket widths (`1m`, `1h`, `1d`) carry over too. The following table lists what changes:

| Usage and Cost API | Usage and Cost Analytics API |
| ----- | ----- |
| No beta header | `anthropic-beta: analytics-usage-cost-2026-08-24` on every request |
| Usage data typically appears within about 30 minutes. Cost data is daily. | Data typically refreshes within 4 hours and can take up to 24 hours (see [Data freshness](https://platform.claude.com/docs/en/manage-claude/usage-cost-analytics-api#data-freshness)) |
| `data` is a list of time buckets, oldest first, including empty ones, each with a `results` list whose entries hold dimensions and metrics side by side | `data` is a list of rows ranked by `order_by`, each with its own `starting_at` and `ending_at`, dimensions in `group`, and metrics in `usage` or `cost`. Combinations with no usage or cost have no row. |
| `bucket_width`, default `1d` | `time_bucket_width`, no default. Pass `time_bucket_width=1d` to keep daily rows; omit it for whole-range totals. The cost endpoint also accepts every filter and `1m` and `1h` buckets. |
| `limit` counts time buckets per page | `limit` counts rows per page (1 to 1,000, default 20), so the number of pages depends on how many combinations have data |
| Any date range, paged forward by bucket | `starting_at` on or after January 1, 2026, and within the last 456 days, at most 31 days per request, `ending_at` required with `time_bucket_width`, and at most 24 hours with `1m` buckets (see [Date ranges and time buckets](https://platform.claude.com/docs/en/manage-claude/usage-cost-analytics-api#date-ranges-and-time-buckets)). Split longer ranges into several requests. |
| `account_ids[]`, `service_account_ids[]`, `group_by[]=account_id`, `group_by[]=service_account_id` | `actor_ids[]` with the same tagged IDs, and `group_by[]=actor` or `actor_type`; read `actor.user_id` or `actor.service_account_id`. See [Actors](https://platform.claude.com/docs/en/manage-claude/usage-cost-analytics-api#actors). |
| `context_window[]` | `context_windows[]` |
| `group_by[]=description` on the cost report, with a `description` string | No `description`. Group by the structured dimensions instead: any of `model`, `cost_type`, `token_type`, `context_window`, `service_tier`, `inference_geo`, and `speed`, all of which fit in one request. |
| An unknown API key or workspace ID returns an error | It matches nothing, including a misspelled `models[]` name. Each list takes up to 100 values. |
| `workspace_id: null` for the default workspace | The default workspace’s real `workspace_id` (see [How is the default workspace represented?](https://platform.claude.com/docs/en/manage-claude/usage-cost-analytics-api#how-is-the-default-workspace-represented)) |
| `inference_geo: "not_available"` and `service_tier: "standard"` on usage with no geo or tier | `null` for both. `inference_geos[]=not_available` still matches the rows with no inference geo. |
| Cost `service_tier` is `standard` or `batch`; `amount` such as `"123.45"` | The actual tier; `amount` with six decimal places, such as `"123.450000"`, plus `list_amount`. |
| Code execution not in the usage report; no request counts | Code execution appears as usage rows with `model: null`; adds `requests` on both endpoints and `total_tokens` on usage rows |

`/v1/organizations/usage_report/messages` and `/v1/organizations/cost_report` are not available to Claude Enterprise organizations. To move an integration that called them with an [Analytics API key](https://platform.claude.com/docs/en/manage-claude/analytics-api#get-access-to-the-claude-enterprise-analytics-api), follow this section, with these differences:

* **Workspaces and API keys:** The Usage and Cost Analytics API returns `null` for `workspace_id` and `api_key_id` (see [How results are shaped](https://platform.claude.com/docs/en/manage-claude/usage-cost-analytics-api#how-results-are-shaped)), so the table’s row on the default workspace doesn’t apply.
* **Usage totals:** `/v1/organizations/usage_report/messages` leaves out usage from some Claude products, such as Cowork, text chats in Claude, and Claude Code in the terminal. The Usage and Cost Analytics API counts that usage, so its totals can be higher.

To reproduce the legacy daily report, request `time_bucket_width=1d` with the same `group_by[]` and page through with `limit=1000`. Then, group rows by `starting_at` and fill in zeros for missing days, except recent days, whose data might not have arrived (see [Data freshness](https://platform.claude.com/docs/en/manage-claude/usage-cost-analytics-api#data-freshness)). To get the days in order, add `order_by=time&order=asc`, which the following samples leave out. Compare one week of daily usage by model before:

```bash cURL
curl --globoff "https://api.anthropic.com/v1/organizations/usage_report/messages?\
starting_at=2026-09-01T00:00:00Z&\
ending_at=2026-09-08T00:00:00Z&\
group_by[]=model&\
bucket_width=1d" \
  -H "anthropic-version: 2026-10-21" \
  -H "x-api-key: $ANTHROPIC_API_KEY"
```

and after:

<CodeGroup>
  ```bash cURL
  curl --globoff "https://api.anthropic.com/v1/organizations/analytics/usage?\
  starting_at=2026-09-01T00:00:00Z&\
  ending_at=2026-09-08T00:00:00Z&\
  group_by[]=model&\
  time_bucket_width=1d&\
  limit=1000" \
    -H "anthropic-version: 2026-10-21" \
    -H "anthropic-beta: analytics-usage-cost-2026-08-24" \
    -H "x-api-key: $ANTHROPIC_API_KEY"
  ```

  ```bash CLI
  ant beta:organization:analytics:usage list \
    --starting-at 2026-09-01T00:00:00Z \
    --ending-at 2026-09-08T00:00:00Z \
    --time-bucket-width 1d \
    --group-by model \
    --limit 1000
  ```

  ```python Python
  client = anthropic.Anthropic()

  rows = client.beta.organization.analytics.usage.list(
      starting_at="2026-09-01T00:00:00Z",
      ending_at="2026-09-08T00:00:00Z",
      time_bucket_width="1d",
      group_by=["model"],
      limit=1000,
  )

  for row in rows:
      print(f"{row.starting_at} {row.group.model}: {row.usage.total_tokens}")
  ```

  ```typescript TypeScript
  const client = new Anthropic();

  const rows = await client.beta.organization.analytics.usage.list({
    starting_at: "2026-09-01T00:00:00Z",
    ending_at: "2026-09-08T00:00:00Z",
    time_bucket_width: "1d",
    group_by: ["model"],
    limit: 1000
  });

  for await (const row of rows) {
    console.log(`${row.starting_at} ${row.group.model}: ${row.usage.total_tokens}`);
  }
  ```

  ```csharp C#
  using Anthropic.Models.Beta.Organization.Analytics;
  using Anthropic.Models.Beta.Organization.Analytics.Usage;

  AnthropicClient client = new();

  var page = await client.Beta.Organization.Analytics.Usage.List(
      new()
      {
          StartingAt = DateTimeOffset.Parse("2026-09-01T00:00:00Z"),
          EndingAt = DateTimeOffset.Parse("2026-09-08T00:00:00Z"),
          TimeBucketWidth = BetaAnalyticsTimeBucketWidth.Day,
          GroupBy = [BetaAnalyticsUsageGroupBy.Model],
          Limit = 1000,
      }
  );

  await foreach (var row in page.Paginate())
  {
      Console.WriteLine($"{row.StartingAt} {row.Group.Model}: {row.Usage.TotalTokens}");
  }
  ```

  ```go Go
  client := anthropic.NewClient()

  rows := client.Beta.Organization.Analytics.Usage.ListAutoPaging(context.Background(), anthropic.BetaOrganizationAnalyticsUsageListParams{
  	StartingAt:      time.Date(2026, time.September, 1, 0, 0, 0, 0, time.UTC),
  	EndingAt:        anthropic.Time(time.Date(2026, time.September, 8, 0, 0, 0, 0, time.UTC)),
  	TimeBucketWidth: anthropic.BetaAnalyticsTimeBucketWidthDay,
  	GroupBy:         []anthropic.BetaAnalyticsUsageGroupBy{anthropic.BetaAnalyticsUsageGroupByModel},
  	Limit:           anthropic.Int(1000),
  })

  for rows.Next() {
  	row := rows.Current()
  	fmt.Printf("%s %s: %d\n", row.StartingAt.Format(time.RFC3339), row.Group.Model, row.Usage.TotalTokens)
  }
  if err := rows.Err(); err != nil {
  	log.Fatal(err)
  }
  ```

  ```java Java
  import com.anthropic.models.beta.organization.analytics.BetaAnalyticsTimeBucketWidth;
  import com.anthropic.models.beta.organization.analytics.usage.BetaAnalyticsUsageGroupBy;
  import com.anthropic.models.beta.organization.analytics.usage.UsageListParams;
  import java.time.OffsetDateTime;

  void main() {
      AnthropicClient client = AnthropicOkHttpClient.fromEnv();

      var params = UsageListParams.builder()
          .startingAt(OffsetDateTime.parse("2026-09-01T00:00:00Z"))
          .endingAt(OffsetDateTime.parse("2026-09-08T00:00:00Z"))
          .timeBucketWidth(BetaAnalyticsTimeBucketWidth.DAY)
          .addGroupBy(BetaAnalyticsUsageGroupBy.MODEL)
          .limit(1000)
          .build();
      var rows = client.beta().organization().analytics().usage().list(params);

      for (var row : rows.autoPager()) {
          IO.println(row.startingAt() + " " + row.group().model().orElse(null) + ": " + row.usage().totalTokens());
      }
  }
  ```

  ```php PHP
  $client = new Client();

  $rows = $client->beta->organization->analytics->usage->list(
      startingAt: new \DateTimeImmutable('2026-09-01T00:00:00Z'),
      endingAt: new \DateTimeImmutable('2026-09-08T00:00:00Z'),
      timeBucketWidth: '1d',
      groupBy: ['model'],
      limit: 1000,
  );

  foreach ($rows->pagingEachItem() as $row) {
      $startingAt = $row->startingAt->format(\DateTimeInterface::ATOM);
      echo "{$startingAt} {$row->group->model}: {$row->usage->totalTokens}\n";
  }
  ```

  ```ruby Ruby
  client = Anthropic::Client.new

  page = client.beta.organization.analytics.usage.list(
    starting_at: Time.utc(2026, 9, 1),
    ending_at: Time.utc(2026, 9, 8),
    time_bucket_width: :"1d",
    group_by: [:model],
    limit: 1000
  )

  page.auto_paging_each do |row|
    puts "#{row.starting_at} #{row.group.model}: #{row.usage.total_tokens}"
  end
  ```

  ```rust Rust
  use anthropic::{
      Client, Timestamp,
      types::beta::organization::analytics::{
          BetaAnalyticsTimeBucketWidth,
          usage::{BetaAnalyticsUsageGroupBy, UsageListParams},
      },
  };

  #[tokio::main]
  async fn main() -> anthropic::Result<()> {
      let client = Client::from_env()?;

      let params = UsageListParams::builder()
          .starting_at(Timestamp::try_from("2026-09-01T00:00:00Z")?)
          .ending_at(Timestamp::try_from("2026-09-08T00:00:00Z")?)
          .time_bucket_width(BetaAnalyticsTimeBucketWidth::Day)
          .group_by([BetaAnalyticsUsageGroupBy::Model])
          .limit(1000)
          .build();
      let mut rows = client
          .beta()
          .organization()
          .analytics()
          .usage()
          .list(params)
          .auto_pager();

      while let Some(row) = rows.try_next().await? {
          println!(
              "{} {}: {}",
              row.starting_at,
              row.group.model.as_deref().unwrap_or("none"),
              row.usage.total_tokens
          );
      }
      Ok(())
  }
  ```
</CodeGroup>

Daily cost by workspace, model, service tier, context window, and inference geo, split by cost type and token type:

<CodeGroup>
  ```bash cURL
  curl --globoff "https://api.anthropic.com/v1/organizations/analytics/cost?\
  starting_at=2026-09-01T00:00:00Z&\
  ending_at=2026-09-08T00:00:00Z&\
  time_bucket_width=1d&\
  group_by[]=workspace_id&\
  group_by[]=model&\
  group_by[]=service_tier&\
  group_by[]=context_window&\
  group_by[]=inference_geo&\
  group_by[]=cost_type&\
  group_by[]=token_type&\
  limit=1000" \
    -H "anthropic-version: 2026-10-21" \
    -H "anthropic-beta: analytics-usage-cost-2026-08-24" \
    -H "x-api-key: $ANTHROPIC_API_KEY"
  ```

  ```bash CLI
  ant beta:organization:analytics:cost list \
    --starting-at 2026-09-01T00:00:00Z \
    --ending-at 2026-09-08T00:00:00Z \
    --time-bucket-width 1d \
    --group-by workspace_id \
    --group-by model \
    --group-by service_tier \
    --group-by context_window \
    --group-by inference_geo \
    --group-by cost_type \
    --group-by token_type \
    --limit 1000
  ```

  ```python Python
  client = anthropic.Anthropic()

  rows = client.beta.organization.analytics.cost.list(
      starting_at="2026-09-01T00:00:00Z",
      ending_at="2026-09-08T00:00:00Z",
      time_bucket_width="1d",
      group_by=[
          "workspace_id",
          "model",
          "service_tier",
          "context_window",
          "inference_geo",
          "cost_type",
          "token_type",
      ],
      limit=1000,
  )

  for row in rows:
      group = row.group
      print(
          f"{row.starting_at} {group.workspace_id} {group.model} {group.service_tier} "
          f"{group.context_window} {group.inference_geo} {group.cost_type} {group.token_type}: "
          f"{row.cost.amount}"
      )
  ```

  ```typescript TypeScript
  const client = new Anthropic();

  const rows = await client.beta.organization.analytics.cost.list({
    starting_at: "2026-09-01T00:00:00Z",
    ending_at: "2026-09-08T00:00:00Z",
    time_bucket_width: "1d",
    group_by: [
      "workspace_id",
      "model",
      "service_tier",
      "context_window",
      "inference_geo",
      "cost_type",
      "token_type"
    ],
    limit: 1000
  });

  for await (const row of rows) {
    const { group } = row;
    console.log(
      `${row.starting_at} ${group.workspace_id} ${group.model} ${group.service_tier} ` +
        `${group.context_window} ${group.inference_geo} ${group.cost_type} ${group.token_type}: ` +
        `${row.cost.amount}`
    );
  }
  ```

  ```csharp C#
  using Anthropic.Models.Beta.Organization.Analytics;
  using Anthropic.Models.Beta.Organization.Analytics.Cost;

  AnthropicClient client = new();

  var page = await client.Beta.Organization.Analytics.Cost.List(
      new()
      {
          StartingAt = DateTimeOffset.Parse("2026-09-01T00:00:00Z"),
          EndingAt = DateTimeOffset.Parse("2026-09-08T00:00:00Z"),
          TimeBucketWidth = BetaAnalyticsTimeBucketWidth.Day,
          GroupBy =
          [
              BetaAnalyticsCostGroupBy.WorkspaceID,
              BetaAnalyticsCostGroupBy.Model,
              BetaAnalyticsCostGroupBy.ServiceTier,
              BetaAnalyticsCostGroupBy.ContextWindow,
              BetaAnalyticsCostGroupBy.InferenceGeo,
              BetaAnalyticsCostGroupBy.CostType,
              BetaAnalyticsCostGroupBy.TokenType,
          ],
          Limit = 1000,
      }
  );

  await foreach (var row in page.Paginate())
  {
      var group = row.Group;
      Console.WriteLine(
          $"{row.StartingAt} {group.WorkspaceID} {group.Model} {group.ServiceTier?.Raw()} "
              + $"{group.ContextWindow?.Raw()} {group.InferenceGeo?.Raw()} {group.CostType?.Raw()} "
              + $"{group.TokenType?.Raw()}: {row.Cost.Amount}"
      );
  }
  ```

  ```go Go
  client := anthropic.NewClient()

  rows := client.Beta.Organization.Analytics.Cost.ListAutoPaging(context.Background(), anthropic.BetaOrganizationAnalyticsCostListParams{
  	StartingAt:      time.Date(2026, time.September, 1, 0, 0, 0, 0, time.UTC),
  	EndingAt:        anthropic.Time(time.Date(2026, time.September, 8, 0, 0, 0, 0, time.UTC)),
  	TimeBucketWidth: anthropic.BetaAnalyticsTimeBucketWidthDay,
  	GroupBy: []anthropic.BetaAnalyticsCostGroupBy{
  		anthropic.BetaAnalyticsCostGroupByWorkspaceID,
  		anthropic.BetaAnalyticsCostGroupByModel,
  		anthropic.BetaAnalyticsCostGroupByServiceTier,
  		anthropic.BetaAnalyticsCostGroupByContextWindow,
  		anthropic.BetaAnalyticsCostGroupByInferenceGeo,
  		anthropic.BetaAnalyticsCostGroupByCostType,
  		anthropic.BetaAnalyticsCostGroupByTokenType,
  	},
  	Limit: anthropic.Int(1000),
  })

  for rows.Next() {
  	row := rows.Current()
  	group := row.Group
  	fmt.Printf("%s %s %s %s %s %s %s %s: %s\n",
  		row.StartingAt.Format(time.RFC3339), group.WorkspaceID, group.Model, group.ServiceTier,
  		group.ContextWindow, group.InferenceGeo, group.CostType, group.TokenType, row.Cost.Amount)
  }
  if err := rows.Err(); err != nil {
  	log.Fatal(err)
  }
  ```

  ```java Java
  import com.anthropic.models.beta.organization.analytics.BetaAnalyticsTimeBucketWidth;
  import com.anthropic.models.beta.organization.analytics.cost.BetaAnalyticsCostGroupBy;
  import com.anthropic.models.beta.organization.analytics.cost.CostListParams;
  import java.time.OffsetDateTime;

  void main() {
      AnthropicClient client = AnthropicOkHttpClient.fromEnv();

      var params = CostListParams.builder()
          .startingAt(OffsetDateTime.parse("2026-09-01T00:00:00Z"))
          .endingAt(OffsetDateTime.parse("2026-09-08T00:00:00Z"))
          .timeBucketWidth(BetaAnalyticsTimeBucketWidth.DAY)
          .addGroupBy(BetaAnalyticsCostGroupBy.WORKSPACE_ID)
          .addGroupBy(BetaAnalyticsCostGroupBy.MODEL)
          .addGroupBy(BetaAnalyticsCostGroupBy.SERVICE_TIER)
          .addGroupBy(BetaAnalyticsCostGroupBy.CONTEXT_WINDOW)
          .addGroupBy(BetaAnalyticsCostGroupBy.INFERENCE_GEO)
          .addGroupBy(BetaAnalyticsCostGroupBy.COST_TYPE)
          .addGroupBy(BetaAnalyticsCostGroupBy.TOKEN_TYPE)
          .limit(1000)
          .build();
      var rows = client.beta().organization().analytics().cost().list(params);

      for (var row : rows.autoPager()) {
          var group = row.group();
          IO.println(
              row.startingAt() + " " + group.workspaceId().orElse(null) + " " + group.model().orElse(null) + " "
                  + group.serviceTier().orElse(null) + " " + group.contextWindow().orElse(null) + " "
                  + group.inferenceGeo().orElse(null) + " " + group.costType().orElse(null) + " "
                  + group.tokenType().orElse(null) + ": " + row.cost().amount()
          );
      }
  }
  ```

  ```php PHP
  $client = new Client();

  $rows = $client->beta->organization->analytics->cost->list(
      startingAt: new \DateTimeImmutable('2026-09-01T00:00:00Z'),
      endingAt: new \DateTimeImmutable('2026-09-08T00:00:00Z'),
      timeBucketWidth: '1d',
      groupBy: [
          'workspace_id',
          'model',
          'service_tier',
          'context_window',
          'inference_geo',
          'cost_type',
          'token_type',
      ],
      limit: 1000,
  );

  foreach ($rows->pagingEachItem() as $row) {
      $startingAt = $row->startingAt->format(\DateTimeInterface::ATOM);
      $group = $row->group;
      echo "{$startingAt} {$group->workspaceID} {$group->model} {$group->serviceTier} "
          . "{$group->contextWindow} {$group->inferenceGeo} {$group->costType} {$group->tokenType}: "
          . "{$row->cost->amount}\n";
  }
  ```

  ```ruby Ruby
  client = Anthropic::Client.new

  page = client.beta.organization.analytics.cost.list(
    starting_at: Time.utc(2026, 9, 1),
    ending_at: Time.utc(2026, 9, 8),
    time_bucket_width: :"1d",
    group_by: [
      :workspace_id,
      :model,
      :service_tier,
      :context_window,
      :inference_geo,
      :cost_type,
      :token_type
    ],
    limit: 1000
  )

  page.auto_paging_each do |row|
    group = row.group
    puts "#{row.starting_at} #{group.workspace_id} #{group.model} #{group.service_tier} " \
      "#{group.context_window} #{group.inference_geo} #{group.cost_type} #{group.token_type}: " \
      "#{row.cost.amount}"
  end
  ```

  ```rust Rust
  use anthropic::{
      Client, Timestamp,
      types::beta::organization::analytics::{
          BetaAnalyticsTimeBucketWidth,
          cost::{BetaAnalyticsCostGroupBy, CostListParams},
      },
  };

  #[tokio::main]
  async fn main() -> anthropic::Result<()> {
      let client = Client::from_env()?;

      let params = CostListParams::builder()
          .starting_at(Timestamp::try_from("2026-09-01T00:00:00Z")?)
          .ending_at(Timestamp::try_from("2026-09-08T00:00:00Z")?)
          .time_bucket_width(BetaAnalyticsTimeBucketWidth::Day)
          .group_by([
              BetaAnalyticsCostGroupBy::WorkspaceId,
              BetaAnalyticsCostGroupBy::Model,
              BetaAnalyticsCostGroupBy::ServiceTier,
              BetaAnalyticsCostGroupBy::ContextWindow,
              BetaAnalyticsCostGroupBy::InferenceGeo,
              BetaAnalyticsCostGroupBy::CostType,
              BetaAnalyticsCostGroupBy::TokenType,
          ])
          .limit(1000)
          .build();
      let mut rows = client
          .beta()
          .organization()
          .analytics()
          .cost()
          .list(params)
          .auto_pager();

      while let Some(row) = rows.try_next().await? {
          let group = row.group;
          println!(
              "{} {:?} {:?} {:?} {:?} {:?} {:?} {:?}: {}",
              row.starting_at,
              group.workspace_id,
              group.model,
              group.service_tier,
              group.context_window,
              group.inference_geo,
              group.cost_type,
              group.token_type,
              row.cost.amount
          );
      }
      Ok(())
  }
  ```
</CodeGroup>

## Migrate from the Claude Enterprise usage and cost reports

This section is for Claude Enterprise organizations that call the [Claude Enterprise Analytics API](https://platform.claude.com/docs/en/manage-claude/analytics-api) report endpoints `usage_report`, `cost_report`, `user_usage_report`, and `user_cost_report` under `/v1/organizations/analytics/`. Those endpoints are legacy and remain supported. Move to `/analytics/usage` and `/analytics/cost` when you want any of the following:

* Every group in every time bucket, rather than the top 100 groups in each bucket
* Grouping by `actor` or `actor_type` together with other dimensions, on both usage and cost
* Rows ranked by a metric of your choice across the whole range, or ordered by time bucket
* One integration that also serves Claude Console organizations
* [Usage and cost by claude.ai project and project tag](https://platform.claude.com/docs/en/manage-claude/usage-cost-analytics-api/projects-and-project-tags) if your organization has access to project tags

Your key, the earliest date, the 456-day lookback and 31-day span, the filter and dimension names and values (except `user_ids[]` and the Claude Tag product value), the user `actor` fields, the metric and amount fields, `data_refreshed_at`, the cursor rules, and the [organization-level rate limit](https://platform.claude.com/docs/en/manage-claude/analytics-api#working-with-the-api) carry over. The only new header is the `analytics-usage-cost-2026-08-24` beta header. What changes:

| Claude Enterprise reports | Usage and Cost Analytics API |
| ----- | ----- |
| `usage_report` and `cost_report` return time buckets, oldest first, including empty ones, each holding at most its top 100 groups; `bucket_width` defaults to `1d` and `limit` counts buckets | Rows covering every combination with data, ranked by `order_by`, each with its own `starting_at` and `ending_at`, dimensions in `group`, and metrics in `usage` or `cost`. `time_bucket_width` is optional and `limit` counts rows. |
| The time-bucket parameter is `bucket_width` | It is `time_bucket_width`, with the same values |
| On `usage_report` and `cost_report`, `ending_at` is optional with `bucket_width` and `1m` buckets can span up to 31 days | `ending_at` required with `time_bucket_width`; `1m` buckets span at most 24 hours per request |
| `user_usage_report` and `user_cost_report` return one row per user | `group_by[]=actor&actor_types[]=user_actor`. Without the filter you also get rows for non-user identities and an `actor: null` row for unattributed usage. |
| Claude Tag usage has `product: "claude-tag"` | `product: "claude_tag"`; `products[]` accepts either spelling |
| An unrecognized `models[]` name returns a 400 error | It matches nothing |
| `user_ids[]` | `actor_ids[]` with the same tagged `user_...` IDs |
| `exclude_deleted_users` on the per-user reports | Requires `group_by[]=actor`; without it, the request returns a 400 error. It drops only rows whose `actor` is a user with `deleted: true`; rows for other identities and rows with `actor: null` stay. |

Per-user cost for a month, before:

<CodeGroup>
  ```bash cURL
  curl "https://api.anthropic.com/v1/organizations/analytics/user_cost_report?\
  starting_at=2026-09-01T00:00:00Z&\
  ending_at=2026-10-01T00:00:00Z&\
  limit=100" \
    -H "anthropic-version: 2026-10-21" \
    -H "x-api-key: $ANTHROPIC_API_KEY"
  ```

  ```bash CLI
  ant beta:organization:analytics:user-cost-report list \
    --starting-at 2026-09-01T00:00:00Z \
    --ending-at 2026-10-01T00:00:00Z \
    --limit 100
  ```

  ```python Python
  client = anthropic.Anthropic()

  rows = client.beta.organization.analytics.user_cost_report.list(
      starting_at="2026-09-01T00:00:00Z",
      ending_at="2026-10-01T00:00:00Z",
      limit=100,
  )

  for row in rows:
      if row.actor.type == "user_actor":
          print(f"{row.actor.user_id}: {row.amount}")
  ```

  ```typescript TypeScript
  const client = new Anthropic();

  const rows = await client.beta.organization.analytics.userCostReport.list({
    starting_at: "2026-09-01T00:00:00Z",
    ending_at: "2026-10-01T00:00:00Z",
    limit: 100
  });

  for await (const row of rows) {
    if (row.actor.type === "user_actor") {
      console.log(`${row.actor.user_id}: ${row.amount}`);
    }
  }
  ```

  ```csharp C#
  AnthropicClient client = new();

  var page = await client.Beta.Organization.Analytics.UserCostReport.List(
      new()
      {
          StartingAt = DateTimeOffset.Parse("2026-09-01T00:00:00Z"),
          EndingAt = DateTimeOffset.Parse("2026-10-01T00:00:00Z"),
          Limit = 100,
      }
  );

  await foreach (var row in page.Paginate())
  {
      if (row.Actor.TryPickBetaAnalyticsUser(out var user))
      {
          Console.WriteLine($"{user.UserID}: {row.Amount}");
      }
  }
  ```

  ```go Go
  client := anthropic.NewClient()

  rows := client.Beta.Organization.Analytics.UserCostReport.ListAutoPaging(context.Background(), anthropic.BetaOrganizationAnalyticsUserCostReportListParams{
  	StartingAt: time.Date(2026, time.September, 1, 0, 0, 0, 0, time.UTC),
  	EndingAt:   anthropic.Time(time.Date(2026, time.October, 1, 0, 0, 0, 0, time.UTC)),
  	Limit:      anthropic.Int(100),
  })

  for rows.Next() {
  	row := rows.Current()
  	if user, ok := row.Actor.AsAny().(anthropic.BetaAnalyticsUserActor); ok {
  		fmt.Printf("%s: %s\n", user.UserID, row.Amount)
  	}
  }
  if err := rows.Err(); err != nil {
  	log.Fatal(err)
  }
  ```

  ```java Java
  import com.anthropic.models.beta.organization.analytics.usercostreport.UserCostReportListParams;
  import java.time.OffsetDateTime;

  void main() {
      AnthropicClient client = AnthropicOkHttpClient.fromEnv();

      var params = UserCostReportListParams.builder()
          .startingAt(OffsetDateTime.parse("2026-09-01T00:00:00Z"))
          .endingAt(OffsetDateTime.parse("2026-10-01T00:00:00Z"))
          .limit(100)
          .build();
      var rows = client.beta().organization().analytics().userCostReport().list(params);

      for (var row : rows.autoPager()) {
          row.actor().user().ifPresent(user ->
              IO.println(user.userId() + ": " + row.amount())
          );
      }
  }
  ```

  ```php PHP
  $client = new Client();

  $rows = $client->beta->organization->analytics->userCostReport->list(
      startingAt: new \DateTimeImmutable('2026-09-01T00:00:00Z'),
      endingAt: new \DateTimeImmutable('2026-10-01T00:00:00Z'),
      limit: 100,
  );

  foreach ($rows->pagingEachItem() as $row) {
      echo "{$row->actor->userID}: {$row->amount}\n";
  }
  ```

  ```ruby Ruby
  client = Anthropic::Client.new

  page = client.beta.organization.analytics.user_cost_report.list(
    starting_at: Time.utc(2026, 9, 1),
    ending_at: Time.utc(2026, 10, 1),
    limit: 100
  )

  page.auto_paging_each do |row|
    if row.actor.type == :user_actor
      puts "#{row.actor.user_id}: #{row.amount}"
    end
  end
  ```

  ```rust Rust
  let client = Client::from_env()?;

  let params = UserCostReportListParams::builder()
      .starting_at(Timestamp::try_from("2026-09-01T00:00:00Z")?)
      .ending_at(Timestamp::try_from("2026-10-01T00:00:00Z")?)
      .limit(100)
      .build();
  let mut rows = client
      .beta()
      .organization()
      .analytics()
      .user_cost_report()
      .list(params)
      .auto_pager();

  while let Some(row) = rows.try_next().await? {
      if let BetaAnalyticsCostUsersItemActor::User(actor) = row.actor {
          println!("{}: {}", actor.user_id, row.amount);
      }
  }
  ```
</CodeGroup>

and after, adding a breakdown by product:

<CodeGroup>
  ```bash cURL
  curl --globoff "https://api.anthropic.com/v1/organizations/analytics/cost?\
  starting_at=2026-09-01T00:00:00Z&\
  ending_at=2026-10-01T00:00:00Z&\
  group_by[]=actor&\
  group_by[]=product&\
  actor_types[]=user_actor&\
  limit=100" \
    -H "anthropic-version: 2026-10-21" \
    -H "anthropic-beta: analytics-usage-cost-2026-08-24" \
    -H "x-api-key: $ANTHROPIC_API_KEY"
  ```

  ```bash CLI
  ant beta:organization:analytics:cost list \
    --starting-at 2026-09-01T00:00:00Z \
    --ending-at 2026-10-01T00:00:00Z \
    --actor-type user_actor \
    --group-by actor \
    --group-by product \
    --limit 100
  ```

  ```python Python
  client = anthropic.Anthropic()

  rows = client.beta.organization.analytics.cost.list(
      starting_at="2026-09-01T00:00:00Z",
      ending_at="2026-10-01T00:00:00Z",
      actor_types=["user_actor"],
      group_by=["actor", "product"],
      limit=100,
  )

  for row in rows:
      actor = row.group.actor
      if actor is not None and actor.type == "user_actor":
          print(f"{actor.user_id} {row.group.product}: {row.cost.amount}")
  ```

  ```typescript TypeScript
  const client = new Anthropic();

  const rows = await client.beta.organization.analytics.cost.list({
    starting_at: "2026-09-01T00:00:00Z",
    ending_at: "2026-10-01T00:00:00Z",
    actor_types: ["user_actor"],
    group_by: ["actor", "product"],
    limit: 100
  });

  for await (const row of rows) {
    const { actor } = row.group;
    if (actor?.type === "user_actor") {
      console.log(`${actor.user_id} ${row.group.product}: ${row.cost.amount}`);
    }
  }
  ```

  ```csharp C#
  using Anthropic.Models.Beta.Organization.Analytics;
  using Anthropic.Models.Beta.Organization.Analytics.Cost;

  AnthropicClient client = new();

  var page = await client.Beta.Organization.Analytics.Cost.List(
      new()
      {
          StartingAt = DateTimeOffset.Parse("2026-09-01T00:00:00Z"),
          EndingAt = DateTimeOffset.Parse("2026-10-01T00:00:00Z"),
          ActorTypes = [BetaAnalyticsActorType.UserActor],
          GroupBy = [BetaAnalyticsCostGroupBy.Actor, BetaAnalyticsCostGroupBy.Product],
          Limit = 100,
      }
  );

  await foreach (var row in page.Paginate())
  {
      if (row.Group.Actor is { } actor && actor.TryPickReportUser(out var user))
      {
          Console.WriteLine($"{user.UserID} {row.Group.Product}: {row.Cost.Amount}");
      }
  }
  ```

  ```go Go
  client := anthropic.NewClient()

  rows := client.Beta.Organization.Analytics.Cost.ListAutoPaging(context.Background(), anthropic.BetaOrganizationAnalyticsCostListParams{
  	StartingAt: time.Date(2026, time.September, 1, 0, 0, 0, 0, time.UTC),
  	EndingAt:   anthropic.Time(time.Date(2026, time.October, 1, 0, 0, 0, 0, time.UTC)),
  	ActorTypes: []anthropic.BetaAnalyticsActorType{anthropic.BetaAnalyticsActorTypeUserActor},
  	GroupBy:    []anthropic.BetaAnalyticsCostGroupBy{anthropic.BetaAnalyticsCostGroupByActor, anthropic.BetaAnalyticsCostGroupByProduct},
  	Limit:      anthropic.Int(100),
  })

  for rows.Next() {
  	row := rows.Current()
  	if user, ok := row.Group.Actor.AsAny().(anthropic.BetaAnalyticsReportUserActor); ok {
  		fmt.Printf("%s %s: %s\n", user.UserID, row.Group.Product, row.Cost.Amount)
  	}
  }
  if err := rows.Err(); err != nil {
  	log.Fatal(err)
  }
  ```

  ```java Java
  import com.anthropic.models.beta.organization.analytics.BetaAnalyticsActorType;
  import com.anthropic.models.beta.organization.analytics.cost.BetaAnalyticsCostGroupBy;
  import com.anthropic.models.beta.organization.analytics.cost.CostListParams;
  import java.time.OffsetDateTime;

  void main() {
      AnthropicClient client = AnthropicOkHttpClient.fromEnv();

      var params = CostListParams.builder()
          .startingAt(OffsetDateTime.parse("2026-09-01T00:00:00Z"))
          .endingAt(OffsetDateTime.parse("2026-10-01T00:00:00Z"))
          .addActorType(BetaAnalyticsActorType.USER_ACTOR)
          .addGroupBy(BetaAnalyticsCostGroupBy.ACTOR)
          .addGroupBy(BetaAnalyticsCostGroupBy.PRODUCT)
          .limit(100)
          .build();
      var rows = client.beta().organization().analytics().cost().list(params);

      for (var row : rows.autoPager()) {
          row.group().actor().flatMap(actor -> actor.user()).ifPresent(user ->
              IO.println(user.userId() + " " + row.group().product().orElse(null) + ": " + row.cost().amount())
          );
      }
  }
  ```

  ```php PHP
  use Anthropic\Beta\Organization\Analytics\AnalyticsReportUserActor;
  // ...

  $client = new Client();

  $rows = $client->beta->organization->analytics->cost->list(
      startingAt: new \DateTimeImmutable('2026-09-01T00:00:00Z'),
      endingAt: new \DateTimeImmutable('2026-10-01T00:00:00Z'),
      actorTypes: ['user_actor'],
      groupBy: ['actor', 'product'],
      limit: 100,
  );

  foreach ($rows->pagingEachItem() as $row) {
      $actor = $row->group->actor;
      if ($actor instanceof AnalyticsReportUserActor) {
          echo "{$actor->userID} {$row->group->product}: {$row->cost->amount}\n";
      }
  }
  ```

  ```ruby Ruby
  client = Anthropic::Client.new

  page = client.beta.organization.analytics.cost.list(
    starting_at: Time.utc(2026, 9, 1),
    ending_at: Time.utc(2026, 10, 1),
    actor_types: [:user_actor],
    group_by: [:actor, :product],
    limit: 100
  )

  page.auto_paging_each do |row|
    actor = row.group.actor
    if actor.is_a?(Anthropic::Models::Beta::Organization::BetaAnalyticsReportUserActor)
      puts "#{actor.user_id} #{row.group.product}: #{row.cost.amount}"
    end
  end
  ```

  ```rust Rust
  use anthropic::{
      Client, Timestamp,
      types::beta::organization::analytics::{
          BetaAnalyticsActor, BetaAnalyticsActorType,
          cost::{BetaAnalyticsCostGroupBy, CostListParams},
      },
  };

  #[tokio::main]
  async fn main() -> anthropic::Result<()> {
      let client = Client::from_env()?;

      let params = CostListParams::builder()
          .starting_at(Timestamp::try_from("2026-09-01T00:00:00Z")?)
          .ending_at(Timestamp::try_from("2026-10-01T00:00:00Z")?)
          .actor_types([BetaAnalyticsActorType::UserActor])
          .group_by([
              BetaAnalyticsCostGroupBy::Actor,
              BetaAnalyticsCostGroupBy::Product,
          ])
          .limit(100)
          .build();
      let mut rows = client
          .beta()
          .organization()
          .analytics()
          .cost()
          .list(params)
          .auto_pager();

      while let Some(row) = rows.try_next().await? {
          if let Some(BetaAnalyticsActor::User(actor)) = row.group.actor {
              let product = row.group.product.as_deref().unwrap_or("none");
              println!("{} {product}: {}", actor.user_id, row.cost.amount);
          }
      }
      Ok(())
  }
  ```
</CodeGroup>

## Frequently asked questions

### How is the default workspace represented?

A Claude Console organization’s default workspace has its own `wrkspc_` ID, like every other workspace. Rows for the default workspace have that ID in `workspace_id`, and you can filter on it with `workspace_ids[]`. [List Workspaces](https://platform.claude.com/docs/en/api/organization/workspaces/list) leaves out the default workspace unless you pass `include_default=true`. To check whether an unfamiliar `workspace_id` is the default workspace, pass it to [Get Workspace](https://platform.claude.com/docs/en/api/organization/workspaces/retrieve): the default workspace returns `"name": "Default"`.

### How do I get per-user cost for Claude Code?

Call the cost endpoint with `products[]=claude_code&group_by[]=actor`. Claude Console organizations can also use the [Claude Code Analytics API](https://platform.claude.com/docs/en/manage-claude/claude-code-analytics-api), which reports per-user Claude Code activity and estimated cost.

## See also

* [Usage and Cost API](https://platform.claude.com/docs/en/manage-claude/usage-cost-api) (legacy)
* [Analytics APIs](https://platform.claude.com/docs/en/manage-claude/analytics-api): which analytics API and key type your organization needs
* [Claude Code Analytics API](https://platform.claude.com/docs/en/manage-claude/claude-code-analytics-api)
* [Admin API reference](https://platform.claude.com/docs/en/api/beta/organization)
* [Pricing](https://platform.claude.com/docs/en/about-claude/pricing)