---
title: Usage and Cost API (legacy)
url: https://platform.claude.com/docs/en/manage-claude/usage-cost-api
description: The Usage and Cost API is the legacy API for usage and cost reports in Claude Console organizations. For new integrations, use the [Usage and Cost Analytics API](https://platform.claude.com/docs/en/manage-claude/usage-cost-analytics-api), which is in beta.
---

<Note>
  The Usage and Cost API (`/v1/organizations/usage_report/messages` and `/v1/organizations/cost_report`) is a legacy API and is supported for Claude Console organizations. For new integrations, use the [Usage and Cost Analytics API](https://platform.claude.com/docs/en/manage-claude/usage-cost-analytics-api), which is in beta and reports usage and cost with more grouping and filtering dimensions. To move an existing integration, see [Migrate from the Usage and Cost API](https://platform.claude.com/docs/en/manage-claude/usage-cost-analytics-api#migrate-from-usage-cost-api).
</Note>

The Usage and Cost API provides programmatic and granular access to historical API usage and cost data for your organization. This data is similar to what the Claude Console shows on the [Usage](https://platform.claude.com/spending/api-usage) page (`platform.claude.com/spending/api-usage`) and the [Cost](https://platform.claude.com/spending/cost) page (`platform.claude.com/spending/cost`).

This API allows you to better monitor, analyze, and optimize your Claude implementations:

* **Accurate usage tracking:** Get precise token counts and usage patterns instead of relying solely on response token counting
* **Cost reconciliation:** Match internal records with Anthropic billing for finance and accounting teams
* **Product performance and improvement:** Monitor product performance while measuring if changes to the system have improved it, or set up alerting
* **[Rate limit](https://platform.claude.com/docs/en/api/rate-limits) optimization:** Optimize features such as [prompt caching](https://platform.claude.com/docs/en/build-with-claude/prompt-caching) or specific prompts to use your allocated capacity efficiently
* **Advanced analysis:** Perform deeper data analysis than what’s available in Console

<Check>
  **Admin API credentials required.** These endpoints are part of the Admin API.
</Check>

Authenticate with a [Console Admin API key](https://platform.claude.com/docs/en/manage-claude/admin-api-keys) or an access token with the `org:admin` scope. You can also use a personal or service account key scoped to the organization. A personal or service account key has the permissions of its user or service account. Keys scoped to a single workspace, including workspace keys, don’t work. See [Admin API authentication](https://platform.claude.com/docs/en/manage-claude/admin-api#authentication).

<Tip>
  The Admin API isn’t available to organizations on the claude.ai Team plan, and an individual Claude Console account can’t create an Admin API key.
</Tip>

If your company has a Claude Console organization, you can use the Admin API with that organization; see the [Admin API keys and tokens](https://platform.claude.com/docs/en/manage-claude/admin-api-keys) page. An individual Console account must first set up an organization on the [Organization settings](https://platform.claude.com/settings/organization) page (`platform.claude.com/settings/organization`) in the Claude Console.

These endpoints are not available to Claude Enterprise organizations, which use an Analytics API key with the [Usage and Cost Analytics API](https://platform.claude.com/docs/en/manage-claude/usage-cost-analytics-api).

**Claude Platform on AWS:** Use the [Usage and Cost Analytics API](https://platform.claude.com/docs/en/manage-claude/usage-cost-analytics-api) instead of the Usage and Cost API.

**Claude Models on Google Cloud (Anthropic managed):** Of the Usage and Cost API endpoints, only the [usage endpoint](https://platform.claude.com/docs/en/manage-claude/usage-cost-api#usage-api) is available. Call it through the [organization-level base URL](https://platform.claude.com/docs/en/build-with-claude/claude-models-on-google-cloud/anthropic-managed#making-requests) with Google Cloud credentials instead of an Admin API key. The only predefined [IAM role](https://platform.claude.com/docs/en/build-with-claude/claude-models-on-google-cloud/anthropic-managed#iam-roles) that allows this call is `roles/claude.admin`. For cost data, use the [Usage and Cost Analytics API](https://platform.claude.com/docs/en/manage-claude/usage-cost-analytics-api) or the **Cost** page in the [Claude Console](https://platform.claude.com/docs/en/build-with-claude/claude-models-on-google-cloud/anthropic-managed#using-the-claude-console).

## Which API do you need?

The APIs you can call, and the key each one takes, depend on which Claude product your organization uses:

| API | Claude Console (Claude Platform) | Claude Enterprise (claude.ai) |
| ----- | ----- | ----- |
| [Usage and Cost Analytics API](https://platform.claude.com/docs/en/manage-claude/usage-cost-analytics-api) (beta) | Admin API key (`sk-ant-admin01-...`) or another [Admin API credential](https://platform.claude.com/docs/en/manage-claude/admin-api#authentication) | Analytics API key |
| Usage and Cost API (legacy), which this page documents | Admin API key or another Admin API credential | Not available |
| [Claude Enterprise Analytics API](https://platform.claude.com/docs/en/api/beta/organization/analytics) cost and usage endpoints (legacy) | Not available | Analytics API key |

Claude Enterprise parent organizations do not appear in Claude Console and carry no Admin API keys, so for them the Analytics API key is the only path to this data. With Centralized Management, an API key with the `read:analytics` scope created at the parent organization level can also read usage and cost across the parent’s child organizations in one report, through the Usage and Cost Analytics API; see [Report across a parent organization](https://platform.claude.com/docs/en/manage-claude/usage-cost-analytics-api#report-across-a-parent-organization). See [Analytics APIs](https://platform.claude.com/docs/en/manage-claude/analytics-api) for how to create each key type and which plans the Claude Enterprise cost data applies to.

## Partner solutions

Leading observability platforms offer ready-to-use integrations for monitoring your Claude API usage and cost, without writing custom code. These integrations provide dashboards, alerting, and analytics to help you manage your API usage effectively.

<CardGroup cols={3}>
  <Card title="CloudZero" icon="chart" href="https://docs.cloudzero.com/docs/connections-anthropic">
    Cloud intelligence platform for tracking and forecasting costs
  </Card>

  <Card title="Datadog" icon="chart" href="https://docs.datadoghq.com/integrations/anthropic/">
    LLM Observability with automatic tracing and monitoring
  </Card>

  <Card title="Grafana Cloud" icon="chart" href="https://grafana.com/docs/grafana-cloud/monitor-infrastructure/integrations/integration-reference/integration-anthropic/">
    Agentless integration for easy LLM observability with out-of-the-box dashboards and alerts
  </Card>

  <Card title="Harness" icon="chart" href="https://developer.harness.io/docs/cloud-cost-management/provider-integrations/ai-providers/anthropic/">
    FinOps platform for cloud and AI cost management
  </Card>

  <Card title="Honeycomb" icon="polygon" href="https://docs.honeycomb.io/integrations/anthropic-usage-monitoring/">
    Advanced querying and visualization through OpenTelemetry
  </Card>

  <Card title="Tempo" icon="chart" href="https://help.tempo.io/workforceintelligence/latest/connect-to-anthropic">
    Usage and cost attribution to Jira work items
  </Card>

  <Card title="Vantage" icon="chart" href="https://docs.vantage.sh/connecting_anthropic">
    FinOps platform for LLM cost & usage observability
  </Card>
</CardGroup>

## Quick start

Get your organization’s daily usage for the last 7 days:

```bash cURL
curl "https://api.anthropic.com/v1/organizations/usage_report/messages?\
starting_at=2025-01-08T00:00:00Z&\
ending_at=2025-01-15T00:00:00Z&\
bucket_width=1d" \
  -H "anthropic-version: 2026-10-21" \
  -H "x-api-key: $ANTHROPIC_ADMIN_KEY"
```

<Tip>
  **Set a User-Agent header for integrations**

  If you’re building an integration, set your User-Agent header to help Anthropic understand usage patterns:

  ```text wrap
  User-Agent: YourApp/1.0.0 (https://yourapp.com)
  ```
</Tip>

## Usage API

Track token consumption across your organization with detailed breakdowns by model, workspace, and service tier with the `/v1/organizations/usage_report/messages` endpoint.

### Key concepts

* **Time buckets:** Aggregate usage data in fixed intervals (`1m`, `1h`, or `1d`).
* **Token tracking:** Measure uncached input, cached input, cache creation, and output tokens.
* **Filtering & grouping:** Filter by API key, workspace, model, service tier, context window, [data residency](https://platform.claude.com/docs/en/manage-claude/data-residency), or speed, and group results by these dimensions.
* **Server tool usage:** Track usage of server-side tools such as web search.

For complete parameter details and response schemas, see the [Usage API reference](https://platform.claude.com/docs/en/api/beta/organization/usage_report/retrieve_messages).

### Basic examples

#### Daily usage by model

```bash cURL
curl "https://api.anthropic.com/v1/organizations/usage_report/messages?\
starting_at=2025-01-01T00:00:00Z&\
ending_at=2025-01-08T00:00:00Z&\
group_by[]=model&\
bucket_width=1d" \
  -H "anthropic-version: 2026-10-21" \
  -H "x-api-key: $ANTHROPIC_ADMIN_KEY"
```

#### Hourly usage with filtering

```bash cURL
curl "https://api.anthropic.com/v1/organizations/usage_report/messages?\
starting_at=2025-01-15T00:00:00Z&\
ending_at=2025-01-15T23:59:59Z&\
models[]=claude-opus-5-6&\
service_tiers[]=batch&\
context_window[]=0-200k&\
bucket_width=1h" \
  -H "anthropic-version: 2026-10-21" \
  -H "x-api-key: $ANTHROPIC_ADMIN_KEY"
```

#### Filter usage by API keys and workspaces

```bash cURL
curl "https://api.anthropic.com/v1/organizations/usage_report/messages?\
starting_at=2025-01-01T00:00:00Z&\
ending_at=2025-01-08T00:00:00Z&\
api_key_ids[]=apikey_01Rj2N8SVvo6BePZj99NhmiT&\
api_key_ids[]=apikey_01ABC123DEF456GHI789JKL&\
workspace_ids[]=wrkspc_01JwQvzr7rXLA5AGx3HKfFUJ&\
workspace_ids[]=wrkspc_01XYZ789ABC123DEF456MNO&\
bucket_width=1d" \
  -H "anthropic-version: 2026-10-21" \
  -H "x-api-key: $ANTHROPIC_ADMIN_KEY"
```

<Tip>
  To retrieve your organization’s API key IDs, use the [List API Keys](https://platform.claude.com/docs/en/api/organization/api_keys/list) endpoint.

  To retrieve your organization’s workspace IDs, use the [List Workspaces](https://platform.claude.com/docs/en/api/organization/workspaces/list) endpoint, or find your organization’s workspace IDs in the Claude Console.
</Tip>

#### Data residency

Track your [data residency controls](https://platform.claude.com/docs/en/manage-claude/data-residency) by grouping and filtering usage with the `inference_geo` dimension. This is useful for verifying geographic routing across your organization.

```bash cURL
curl "https://api.anthropic.com/v1/organizations/usage_report/messages?\
starting_at=2026-02-01T00:00:00Z&\
ending_at=2026-02-08T00:00:00Z&\
group_by[]=inference_geo&\
group_by[]=model&\
bucket_width=1d" \
  -H "anthropic-version: 2026-10-21" \
  -H "x-api-key: $ANTHROPIC_ADMIN_KEY"
```

You can also filter to a specific geo. Valid values are `global`, `us`, and `not_available`:

```bash cURL
curl "https://api.anthropic.com/v1/organizations/usage_report/messages?\
starting_at=2026-02-01T00:00:00Z&\
ending_at=2026-02-08T00:00:00Z&\
inference_geos[]=us&\
group_by[]=model&\
bucket_width=1d" \
  -H "anthropic-version: 2026-10-21" \
  -H "x-api-key: $ANTHROPIC_ADMIN_KEY"
```

<Note>
  Models released before February 2026 (prior to Claude Opus 4.6 and Claude Sonnet 4.6) don’t support the `inference_geo` request parameter, so their usage reports return `"not_available"` for this dimension. You can use `not_available` as a filter value in `inference_geos[]` to target those models.
</Note>

#### Fast mode

Track [fast mode](https://platform.claude.com/docs/en/build-with-claude/fast-mode) usage by grouping and filtering with the `speed` dimension. This is useful for monitoring standard versus fast mode usage.

```bash cURL
curl "https://api.anthropic.com/v1/organizations/usage_report/messages?\
starting_at=2026-02-01T00:00:00Z&\
ending_at=2026-02-08T00:00:00Z&\
group_by[]=speed&\
group_by[]=model&\
bucket_width=1d" \
  -H "anthropic-version: 2026-10-21" \
  -H "x-api-key: $ANTHROPIC_ADMIN_KEY"
```

You can also filter to a specific speed. Valid values are `standard` and `fast`:

```bash cURL
curl "https://api.anthropic.com/v1/organizations/usage_report/messages?\
starting_at=2026-02-01T00:00:00Z&\
ending_at=2026-02-08T00:00:00Z&\
speeds[]=fast&\
group_by[]=model&\
bucket_width=1d" \
  -H "anthropic-version: 2026-10-21" \
  -H "x-api-key: $ANTHROPIC_ADMIN_KEY"
```

### Time granularity limits

| Granularity | Default limit | Maximum limit | Use case |
| ----- | ----- | ----- | ----- |
| `1m` | 60 buckets | 1,440 buckets | Minute-level analysis |
| `1h` | 24 buckets | 168 buckets | Daily patterns |
| `1d` | 7 buckets | 31 buckets | Weekly/monthly reports |

## Cost API

Retrieve service-level cost breakdowns in USD with the `/v1/organizations/cost_report` endpoint.

### Key concepts

* **Currency:** All costs are in USD, reported as decimal strings in lowest units (cents).
* **Cost types:** Track token usage, web search, and code execution costs.
* **Grouping:** Group costs by workspace or description for detailed breakdowns. When grouping by `description`, responses include parsed fields such as `model` and `inference_geo`.
* **Time buckets:** Only daily granularity (`1d`) is available.

For complete parameter details and response schemas, see the [Cost API reference](https://platform.claude.com/docs/en/api/beta/organization/cost_report/retrieve).

<Warning>
  Priority Tier costs use a different billing model and are not included in the cost endpoint. Track Priority Tier usage through the usage endpoint instead.
</Warning>

### Basic example

```bash cURL
curl "https://api.anthropic.com/v1/organizations/cost_report?\
starting_at=2025-01-01T00:00:00Z&\
ending_at=2025-01-31T00:00:00Z&\
group_by[]=workspace_id&\
group_by[]=description" \
  -H "anthropic-version: 2026-10-21" \
  -H "x-api-key: $ANTHROPIC_ADMIN_KEY"
```

## Pagination

Both endpoints support pagination for large datasets:

1. Make your initial request.
2. If `has_more` is `true`, use the `next_page` value in your next request.
3. Continue until `has_more` is `false`.

```bash cURL
# First request
curl "https://api.anthropic.com/v1/organizations/usage_report/messages?\
starting_at=2025-01-01T00:00:00Z&\
ending_at=2025-01-31T00:00:00Z&\
limit=7" \
  -H "anthropic-version: 2026-10-21" \
  -H "x-api-key: $ANTHROPIC_ADMIN_KEY"

# Response includes: "has_more": true, "next_page": "page_xyz..."

# Next request with pagination
curl "https://api.anthropic.com/v1/organizations/usage_report/messages?\
starting_at=2025-01-01T00:00:00Z&\
ending_at=2025-01-31T00:00:00Z&\
limit=7&\
page=page_xyz..." \
  -H "anthropic-version: 2026-10-21" \
  -H "x-api-key: $ANTHROPIC_ADMIN_KEY"
```

## Common use cases

Explore detailed implementations in the [Claude Cookbook](https://platform.claude.com/cookbook):

* **Daily usage reports:** Track token consumption trends
* **Cost attribution:** Allocate expenses by workspace for chargebacks
* **Cache efficiency:** Measure and optimize prompt caching
* **Budget monitoring:** Set up alerts for spending thresholds
* **CSV export:** Generate reports for finance teams

## Frequently asked questions

### How fresh is the data?

Usage data typically appears within about 30 minutes after an API request completes, though delays can be longer. The API returns a time bucket only after it ends, so results leave out the current UTC minute, hour, or day. A bucket that ended in the last 30 minutes or so can be incomplete or empty until its usage arrives.

Cost data is daily, so each UTC day appears only after it ends, and the most recent day can be incomplete.

### What’s the recommended polling frequency?

The API supports polling once per minute for sustained use. For short bursts (for example, downloading paginated data), more frequent polling is acceptable. Cache results for dashboards that need frequent updates.

### How do I track code execution usage?

Code execution costs appear in the cost endpoint grouped under `Code Execution Usage` in the description field. Code execution is not included in the usage endpoint.

### How do I track Priority Tier usage?

Filter or group by `service_tier` in the usage endpoint and look for the `priority` value. Priority Tier costs are not available in the cost endpoint.

### What happens with playground usage?

API usage from playground in the Claude Console (and from the legacy Anthropic Workbench before it) is not associated with an API key, so `api_key_id` is `null` even when grouping by that dimension.

### Why does the usage report show a service account that I didn’t create?

Usage from some [Claude Managed Agents](https://platform.claude.com/docs/en/managed-agents/overview) sessions is reported under an Anthropic-managed service account (`svac_...`). It isn’t listed with the service accounts that you create. See [Find session usage across your organization](https://platform.claude.com/docs/en/managed-agents/session-observability#find-session-usage-across-your-organization).

### How is the default workspace represented?

Usage and costs attributed to the default workspace have a `null` value for `workspace_id`.

### How do I get per-user cost breakdowns for Claude Code?

Call the cost endpoint of the Usage and Cost Analytics API with `products[]=claude_code&group_by[]=actor`. For cost by API key, group by `api_key_id` instead. For details, see [How do I get per-user cost for Claude Code?](https://platform.claude.com/docs/en/manage-claude/usage-cost-analytics-api#how-do-i-get-per-user-cost-for-claude-code) on the Usage and Cost Analytics API page. The [Claude Code Analytics API](https://platform.claude.com/docs/en/manage-claude/claude-code-analytics-api) also provides per-user estimated costs and productivity metrics.

## See also

* [Usage and Cost Analytics API](https://platform.claude.com/docs/en/manage-claude/usage-cost-analytics-api) (beta) - Report usage and cost with more grouping and filtering dimensions
* [Migrate from the Usage and Cost API](https://platform.claude.com/docs/en/manage-claude/usage-cost-analytics-api#migrate-from-usage-cost-api) - Move an existing integration to the Usage and Cost Analytics API, which is in beta
* [Admin API](https://platform.claude.com/docs/en/manage-claude/admin-api)
* [Admin API reference](https://platform.claude.com/docs/en/api/beta/organization)
* [Analytics APIs](https://platform.claude.com/docs/en/manage-claude/analytics-api) - Which analytics API and key type your organization needs
* [Pricing](https://platform.claude.com/docs/en/about-claude/pricing)
* [Prompt caching](https://platform.claude.com/docs/en/build-with-claude/prompt-caching) - Optimize costs with caching
* [Batch processing](https://platform.claude.com/docs/en/build-with-claude/batch-processing) - 50 percent discount on batch requests
* [Rate limits](https://platform.claude.com/docs/en/api/rate-limits) - Understand usage tiers
* [Rate Limits API](https://platform.claude.com/docs/en/manage-claude/rate-limits-api) - Read your configured rate limits and set workspace rate limits
* [Data residency](https://platform.claude.com/docs/en/manage-claude/data-residency) - Control inference geography
