---
title: Classify Claude Enterprise usage and cost with project tags
url: https://platform.claude.com/docs/en/manage-claude/project-tags
description: Track spend by cost center or any other category. Tag claude.ai projects through the Admin API, and reports group your Claude Enterprise usage and cost by project tag.
featureMetadata:
  status: beta
  betaHeader: ce-project-tags-2026-10-09
---

Suppose your finance team asks which cost center each project’s spend belongs to. A project tag is a label that your organization puts on a claude.ai project, such as `cost_code` set to `CC-4410`. Project tags let you classify Claude Enterprise usage and cost by the codes that your organization already uses. The Admin API lets your own systems set them.

## When to use project tags

Use project tags when you:

* Need to charge Claude spend back to a cost center, a client-matter number, or another code
* Want one total for a group of projects
* Keep your codes in another system and want claude.ai to match it
* Have too many projects to tag by hand in claude.ai

Use something else when you:

* Want to set a spend limit on each member: [Spend Limits API](https://platform.claude.com/docs/en/manage-claude/spend-limits-api)
* Want to change Claude’s settings in Slack, which aren’t related to project tags: [Claude Tag API](https://platform.claude.com/docs/en/manage-claude/claude-tag-api)

Project tags are for Claude Enterprise organizations. In a Claude Console organization, break down cost by workspace with the [Usage and Cost Analytics API](https://platform.claude.com/docs/en/manage-claude/usage-cost-analytics-api).

## How project tags work

A project tag has two parts:

* **Tag key:** The category that you report on, such as `cost_code`. In claude.ai, a tag key is called a tag.
* **Value:** The code itself, such as `CC-4410`. A tag key takes either any valid value or only the values on a list that it keeps.

A project can have several project tags, with one value for each tag key.

<Frame>
  ![An owner creates tag keys, your system sets each project's values, and a report adds up usage and cost by value](https://platform.claude.com/docs/images/project-tags-how-they-work.svg)

  The diagram runs from left to right in three columns. In the first column, an organization owner creates the tag keys cost\_code and team in claude.ai. An arrow leads down to your system, which sets each project's values through the Admin API. Arrows lead from your system to three projects in the second column. Market analysis has cost\_code CC-4410 and team research. Contract review has cost\_code CC-4410 and team legal. Hiring plans has cost\_code CC-2075 and team people. The third column is a report grouped by cost\_code. Arrows from Market analysis and Contract review lead to one total, CC-4410. An arrow from Hiring plans leads to a second total, CC-2075.
</Frame>

Usage in a project counts toward the value that the project had when the usage occurred. For the tasks that the Admin API can’t do, see [What stays in claude.ai](https://platform.claude.com/docs/en/manage-claude/project-tags/rules-and-limits#what-stays-in-claude-ai).

## Before you begin

You need the following:

* **Access to project tags:** See [Project tags availability](https://platform.claude.com/docs/en/manage-claude/project-tags#availability).

* **A tag key:** An organization owner creates it on the [tags page](https://claude.ai/admin-settings/tags) under **Organization settings** in claude.ai.

* **An Enterprise Admin API key:** Your primary owner creates it in claude.ai in the organization that holds the projects. See [Create a key for a Claude Enterprise organization](https://platform.claude.com/docs/en/manage-claude/admin-api-keys#create-a-key-for-a-claude-enterprise-organization). You can’t add a scope to an Admin API key later, so ask for every scope that you need:

  * `read:project_tags` for `GET` requests and `write:project_tags` for `POST` requests
  * `read:analytics` if you plan to get project IDs from the Analytics API (see [Sources of project IDs](https://platform.claude.com/docs/en/manage-claude/project-tags/project-ids#sources-of-project-ids))

* **The `ce-project-tags-2026-10-09` beta:** Send it in the [beta header](https://platform.claude.com/docs/en/api/beta-headers) of every request to these endpoints. The SDK and the `ant` CLI send it for you.

* **The latest SDK or `ant` CLI, if you use one:** See [Client SDKs](https://platform.claude.com/docs/en/cli-sdks-libraries/overview#client-sdks) or [CLI installation](https://platform.claude.com/docs/en/cli-sdks-libraries/cli/quickstart#installation).

The samples read the Admin API key from the `ANTHROPIC_API_KEY` environment variable.

## Tag a project

Look up the tag key, add your value if the tag key needs it, find the project’s ID, and then set the tag. Reports then count the project’s usage under that value.

### List your tag keys

This request lists your organization’s active tag keys, newest first:

<CodeGroup>
  ```bash cURL
  curl "https://api.anthropic.com/v1/organizations/apps/project_tag_keys" \
    -H "x-api-key: $ANTHROPIC_API_KEY" \
    -H "anthropic-version: 2026-10-21" \
    -H "anthropic-beta: ce-project-tags-2026-10-09"
  ```

  ```bash CLI
  ant beta:organization:apps:project-tag-keys list
  ```

  ```python Python
  client = anthropic.Anthropic()

  for tag_key in client.beta.organization.apps.project_tag_keys.list():
      print(f"{tag_key.key}: {tag_key.id}")
  ```

  ```typescript TypeScript
  const client = new Anthropic();

  for await (const tagKey of client.beta.organization.apps.projectTagKeys.list()) {
    console.log(`${tagKey.key}: ${tagKey.id}`);
  }
  ```

  ```csharp C#
  AnthropicClient client = new();

  var page = await client.Beta.Organization.Apps.ProjectTagKeys.List();

  await foreach (var tagKey in page.Paginate())
  {
      Console.WriteLine($"{tagKey.Key}: {tagKey.ID}");
  }
  ```

  ```go Go
  client := anthropic.NewClient()

  tagKeys := client.Beta.Organization.Apps.ProjectTagKeys.ListAutoPaging(
  	context.Background(),
  	anthropic.BetaOrganizationAppProjectTagKeyListParams{},
  )

  for tagKeys.Next() {
  	tagKey := tagKeys.Current()
  	fmt.Printf("%s: %s\n", tagKey.Key, tagKey.ID)
  }
  if err := tagKeys.Err(); err != nil {
  	log.Fatal(err)
  }
  ```

  ```java Java
  AnthropicClient client = AnthropicOkHttpClient.fromEnv();

  var tagKeys = client.beta().organization().apps().projectTagKeys().list();

  for (var tagKey : tagKeys.autoPager()) {
      IO.println(tagKey.key() + ": " + tagKey.id());
  }
  ```

  ```php PHP
  $client = new Client();

  $tagKeys = $client->beta->organization->apps->projectTagKeys->list();

  foreach ($tagKeys->pagingEachItem() as $tagKey) {
      echo "{$tagKey->key}: {$tagKey->id}\n";
  }
  ```

  ```ruby Ruby
  client = Anthropic::Client.new

  tag_keys = client.beta.organization.apps.project_tag_keys.list

  tag_keys.auto_paging_each do |tag_key|
    puts "#{tag_key.key}: #{tag_key.id}"
  end
  ```

  ```rust Rust
  // cargo add anthropic --features admin
  let client = Client::from_env()?;

  let params = ProjectTagKeyListParams::new();
  let mut tag_keys = client
      .beta()
      .organization()
      .apps()
      .project_tag_keys()
      .list(params)
      .auto_pager();

  while let Some(tag_key) = tag_keys.try_next().await? {
      println!("{}: {}", tag_key.key, tag_key.id);
  }
  ```
</CodeGroup>

The response has one object for each tag key:

```json
{
  "data": [
    {
      "type": "project_tag_key",
      "id": "tkey_011CBw5RtN2mKq8sHbYx3LdZ",
      "key": "team",
      "allow_any_value": true,
      "created_at": "2026-11-12T16:40:09Z",
      "archived_at": null
    },
    {
      "type": "project_tag_key",
      "id": "tkey_011CApj74oBi3YEPAowfXi4W",
      "key": "cost_code",
      "allow_any_value": false,
      "created_at": "2026-11-06T18:02:00Z",
      "archived_at": null
    }
  ],
  "next_page": null
}
```

You use three of these fields in the other tasks:

* **`key`:** The name that you send when you set or remove a project’s tags.
* **`id`:** The ID that you send when you add a value to the tag key’s list.
* **`allow_any_value`:** The values that a project can take. `false` allows only those on the tag key’s list (**Predefined values only** in claude.ai). `true` allows any valid value except [archived values](https://platform.claude.com/docs/en/manage-claude/project-tags/rules-and-limits#if-a-tag-key-or-a-value-is-archived) (**Any value** in claude.ai).

A response holds up to 20 tag keys unless you ask for more. See [List Project Tag Keys](https://platform.claude.com/docs/en/api/beta/organization/apps/project_tag_keys/list).

### Add a value to a tag key’s list

<Warning>
  Everyone in your organization can see tag key names and values, so keep sensitive information out of them.
</Warning>

Add a value when a tag key takes only the values on its list and yours isn’t there yet. Send it with the tag key’s ID:

<CodeGroup>
  ```bash cURL
  curl -X POST "https://api.anthropic.com/v1/organizations/apps/project_tag_keys/tkey_011CApj74oBi3YEPAowfXi4W/values" \
    -H "content-type: application/json" \
    -H "x-api-key: $ANTHROPIC_API_KEY" \
    -H "anthropic-version: 2026-10-21" \
    -H "anthropic-beta: ce-project-tags-2026-10-09" \
    -d '{"value": "CC-4410"}'
  ```

  ```bash CLI
  ant beta:organization:apps:project-tag-keys:values create \
    --project-tag-key-id tkey_011CApj74oBi3YEPAowfXi4W \
    --value CC-4410
  ```

  ```python Python
  client = anthropic.Anthropic()

  tag_value = client.beta.organization.apps.project_tag_keys.values.create(
      "tkey_011CApj74oBi3YEPAowfXi4W",
      value="CC-4410",
  )

  print(tag_value.value)
  ```

  ```typescript TypeScript
  const client = new Anthropic();

  const tagValue = await client.beta.organization.apps.projectTagKeys.values.create(
    "tkey_011CApj74oBi3YEPAowfXi4W",
    { value: "CC-4410" }
  );

  console.log(tagValue.value);
  ```

  ```csharp C#
  AnthropicClient client = new();

  var tagValue = await client.Beta.Organization.Apps.ProjectTagKeys.Values.Create(
      "tkey_011CApj74oBi3YEPAowfXi4W",
      new() { Value = "CC-4410" }
  );

  Console.WriteLine(tagValue.Value);
  ```

  ```go Go
  client := anthropic.NewClient()

  tagValue, err := client.Beta.Organization.Apps.ProjectTagKeys.Values.New(
  	context.Background(),
  	"tkey_011CApj74oBi3YEPAowfXi4W",
  	anthropic.BetaOrganizationAppProjectTagKeyValueNewParams{
  		Value: "CC-4410",
  	},
  )
  if err != nil {
  	log.Fatal(err)
  }

  fmt.Println(tagValue.Value)
  ```

  ```java Java
  import com.anthropic.models.beta.organization.apps.projecttagkeys.values.ValueCreateParams;

  void main() {
      AnthropicClient client = AnthropicOkHttpClient.fromEnv();

      var params = ValueCreateParams.builder()
          .projectTagKeyId("tkey_011CApj74oBi3YEPAowfXi4W")
          .value("CC-4410")
          .build();
      var tagValue = client.beta().organization().apps().projectTagKeys().values().create(params);

      IO.println(tagValue.value());
  }
  ```

  ```php PHP
  $client = new Client();

  $tagValue = $client->beta->organization->apps->projectTagKeys->values->create(
      projectTagKeyID: 'tkey_011CApj74oBi3YEPAowfXi4W',
      value: 'CC-4410',
  );

  echo "{$tagValue->value}\n";
  ```

  ```ruby Ruby
  client = Anthropic::Client.new

  tag_value = client.beta.organization.apps.project_tag_keys.values.create(
    "tkey_011CApj74oBi3YEPAowfXi4W",
    value: "CC-4410"
  )

  puts tag_value.value
  ```

  ```rust Rust
  let client = Client::from_env()?;

  let params = ValueCreateParams::builder()
      .project_tag_key_id("tkey_011CApj74oBi3YEPAowfXi4W")
      .value("CC-4410")
      .build();
  let tag_value = client
      .beta()
      .organization()
      .apps()
      .project_tag_keys()
      .values()
      .create(params)
      .await?;

  println!("{}", tag_value.value);
  ```
</CodeGroup>

The response is the value as it stands on the list:

```json
{
  "type": "project_tag_value",
  "project_tag_key_id": "tkey_011CApj74oBi3YEPAowfXi4W",
  "value": "CC-4410",
  "created_at": "2026-12-01T17:15:42Z",
  "archived_at": null
}
```

The request is safe to repeat. A value that’s already on the list comes back unchanged. If `archived_at` holds a timestamp, [the value is archived](https://platform.claude.com/docs/en/manage-claude/project-tags/rules-and-limits#if-a-tag-key-or-a-value-is-archived).

Each request adds one value. To add many values at once, an owner can import a CSV file from the [tags page](https://claude.ai/admin-settings/tags) in claude.ai.

### Find a project’s ID

The project tag endpoints don’t list projects. Where you find an ID depends on which of two kinds of project you have:

* **A project in the [new projects experience](https://code.claude.com/docs/en/claude-projects):** The project is one ongoing conversation in which Claude coordinates related work. Its ID starts with `chan_`. Anyone who can open the project can copy the ID from its claude.ai URL after `/project/` and before any question mark. Send it where the samples show a `claude_proj_` ID.
* **A classic project:** The project bundles chats. Its ID starts with `claude_proj_` and isn’t the ID in the project’s claude.ai URL. Get it from a CSV export in claude.ai, the Analytics API, or the Compliance API.

For what each source needs and lists, and for many IDs at once, see [Sources of project IDs](https://platform.claude.com/docs/en/manage-claude/project-tags/project-ids#sources-of-project-ids).

### Set a project’s tags

A project tag counts in reports only from the time that you set it. Tag a project before work starts in it.

Send the tag key name and the value of each tag that you want to set or change:

<CodeGroup>
  ```bash cURL
  curl -X POST "https://api.anthropic.com/v1/organizations/apps/projects/claude_proj_01KGp4eZNug9ri4kE35RSppq/tags" \
    -H "content-type: application/json" \
    -H "x-api-key: $ANTHROPIC_API_KEY" \
    -H "anthropic-version: 2026-10-21" \
    -H "anthropic-beta: ce-project-tags-2026-10-09" \
    -d '{"tags": {"cost_code": "CC-4410", "team": "research"}}'
  ```

  ```bash CLI
  ant beta:organization:apps:projects:tags update \
    --claude-project-id claude_proj_01KGp4eZNug9ri4kE35RSppq \
    --tags '{cost_code: CC-4410, team: research}'
  ```

  ```python Python
  client = anthropic.Anthropic()

  project_tags = client.beta.organization.apps.projects.tags.update(
      "claude_proj_01KGp4eZNug9ri4kE35RSppq",
      tags={"cost_code": "CC-4410", "team": "research"},
  )

  for key, value in project_tags.tags.items():
      print(f"{key}: {value}")
  ```

  ```typescript TypeScript
  const client = new Anthropic();

  const projectTags = await client.beta.organization.apps.projects.tags.update(
    "claude_proj_01KGp4eZNug9ri4kE35RSppq",
    { tags: { cost_code: "CC-4410", team: "research" } }
  );

  for (const [key, value] of Object.entries(projectTags.tags)) {
    console.log(`${key}: ${value}`);
  }
  ```

  ```csharp C#
  AnthropicClient client = new();

  var projectTags = await client.Beta.Organization.Apps.Projects.Tags.Update(
      "claude_proj_01KGp4eZNug9ri4kE35RSppq",
      new()
      {
          Tags = new Dictionary<string, string?>
          {
              ["cost_code"] = "CC-4410",
              ["team"] = "research",
          },
      }
  );

  foreach (var (key, value) in projectTags.Tags)
  {
      Console.WriteLine($"{key}: {value}");
  }
  ```

  ```go Go
  client := anthropic.NewClient()

  projectTags, err := client.Beta.Organization.Apps.Projects.Tags.Update(
  	context.Background(),
  	"claude_proj_01KGp4eZNug9ri4kE35RSppq",
  	anthropic.BetaOrganizationAppProjectTagUpdateParams{
  		Tags: map[string]string{
  			"cost_code": "CC-4410",
  			"team":      "research",
  		},
  	},
  )
  if err != nil {
  	log.Fatal(err)
  }

  for key, value := range projectTags.Tags {
  	fmt.Printf("%s: %s\n", key, value)
  }
  ```

  ```java Java
  import com.anthropic.core.JsonValue;
  import com.anthropic.models.beta.organization.apps.projects.tags.TagUpdateParams;

  void main() {
      AnthropicClient client = AnthropicOkHttpClient.fromEnv();

      var params = TagUpdateParams.builder()
          .claudeProjectId("claude_proj_01KGp4eZNug9ri4kE35RSppq")
          .tags(TagUpdateParams.Tags.builder()
              .putAdditionalProperty("cost_code", JsonValue.from("CC-4410"))
              .putAdditionalProperty("team", JsonValue.from("research"))
              .build())
          .build();
      var projectTags = client.beta().organization().apps().projects().tags().update(params);

      projectTags.tags()._additionalProperties().forEach((key, value) ->
          IO.println(key + ": " + value.asStringOrThrow())
      );
  }
  ```

  ```php PHP
  $client = new Client();

  $projectTags = $client->beta->organization->apps->projects->tags->update(
      claudeProjectID: 'claude_proj_01KGp4eZNug9ri4kE35RSppq',
      tags: ['cost_code' => 'CC-4410', 'team' => 'research'],
  );

  foreach ($projectTags->tags as $key => $value) {
      echo "{$key}: {$value}\n";
  }
  ```

  ```ruby Ruby
  client = Anthropic::Client.new

  project_tags = client.beta.organization.apps.projects.tags.update(
    "claude_proj_01KGp4eZNug9ri4kE35RSppq",
    tags: { cost_code: "CC-4410", team: "research" }
  )

  project_tags.tags.each do |key, value|
    puts "#{key}: #{value}"
  end
  ```

  ```rust Rust
  let client = Client::from_env()?;

  let params = TagUpdateParams::builder()
      .claude_project_id("claude_proj_01KGp4eZNug9ri4kE35RSppq")
      .tags([("cost_code", "CC-4410"), ("team", "research")])
      .build();
  let project_tags = client
      .beta()
      .organization()
      .apps()
      .projects()
      .tags()
      .update(params)
      .await?;

  for (key, value) in project_tags.tags {
      println!("{key}: {value}");
  }
  ```
</CodeGroup>

The response has all of the project’s tags after the change:

```json
{
  "type": "project_tags",
  "claude_project_id": "claude_proj_01KGp4eZNug9ri4kE35RSppq",
  "tags": {
    "cost_code": "CC-4410",
    "team": "research"
  }
}
```

The request changes only the tags that it names. If the API refuses any one of the tags, it changes nothing.

## Read a project’s tags

To check a change or to see what a project has before you change it, read its tags:

<CodeGroup>
  ```bash cURL
  curl "https://api.anthropic.com/v1/organizations/apps/projects/claude_proj_01KGp4eZNug9ri4kE35RSppq/tags" \
    -H "x-api-key: $ANTHROPIC_API_KEY" \
    -H "anthropic-version: 2026-10-21" \
    -H "anthropic-beta: ce-project-tags-2026-10-09"
  ```

  ```bash CLI
  ant beta:organization:apps:projects:tags retrieve \
    --claude-project-id claude_proj_01KGp4eZNug9ri4kE35RSppq
  ```

  ```python Python
  client = anthropic.Anthropic()

  project_tags = client.beta.organization.apps.projects.tags.retrieve(
      "claude_proj_01KGp4eZNug9ri4kE35RSppq"
  )

  for key, value in project_tags.tags.items():
      print(f"{key}: {value}")
  ```

  ```typescript TypeScript
  const client = new Anthropic();

  const projectTags = await client.beta.organization.apps.projects.tags.retrieve(
    "claude_proj_01KGp4eZNug9ri4kE35RSppq"
  );

  for (const [key, value] of Object.entries(projectTags.tags)) {
    console.log(`${key}: ${value}`);
  }
  ```

  ```csharp C#
  AnthropicClient client = new();

  var projectTags = await client.Beta.Organization.Apps.Projects.Tags.Retrieve(
      "claude_proj_01KGp4eZNug9ri4kE35RSppq"
  );

  foreach (var (key, value) in projectTags.Tags)
  {
      Console.WriteLine($"{key}: {value}");
  }
  ```

  ```go Go
  client := anthropic.NewClient()

  projectTags, err := client.Beta.Organization.Apps.Projects.Tags.Get(
  	context.Background(),
  	"claude_proj_01KGp4eZNug9ri4kE35RSppq",
  	anthropic.BetaOrganizationAppProjectTagGetParams{},
  )
  if err != nil {
  	log.Fatal(err)
  }

  for key, value := range projectTags.Tags {
  	fmt.Printf("%s: %s\n", key, value)
  }
  ```

  ```java Java
  AnthropicClient client = AnthropicOkHttpClient.fromEnv();

  var projectTags = client.beta().organization().apps().projects().tags()
      .retrieve("claude_proj_01KGp4eZNug9ri4kE35RSppq");

  projectTags.tags()._additionalProperties().forEach((key, value) ->
      IO.println(key + ": " + value.asStringOrThrow())
  );
  ```

  ```php PHP
  $client = new Client();

  $projectTags = $client->beta->organization->apps->projects->tags->retrieve(
      claudeProjectID: 'claude_proj_01KGp4eZNug9ri4kE35RSppq',
  );

  foreach ($projectTags->tags as $key => $value) {
      echo "{$key}: {$value}\n";
  }
  ```

  ```ruby Ruby
  client = Anthropic::Client.new

  project_tags = client.beta.organization.apps.projects.tags.retrieve(
    "claude_proj_01KGp4eZNug9ri4kE35RSppq"
  )

  project_tags.tags.each do |key, value|
    puts "#{key}: #{value}"
  end
  ```

  ```rust Rust
  let client = Client::from_env()?;

  let project_tags = client
      .beta()
      .organization()
      .apps()
      .projects()
      .tags()
      .retrieve("claude_proj_01KGp4eZNug9ri4kE35RSppq")
      .await?;

  for (key, value) in project_tags.tags {
      println!("{key}: {value}");
  }
  ```
</CodeGroup>

The response has the same form as when you set tags. For a project with no tags, `tags` is `{}`.

## Remove a tag from a project

<Warning>
  Usage that occurs while a project has no value for a tag key stays untagged in reports, even after you set the tag again.
</Warning>

If the tag key or the value is archived, [you can’t set the tag again](https://platform.claude.com/docs/en/manage-claude/project-tags/rules-and-limits#if-a-tag-key-or-a-value-is-archived).

To remove a tag, set its tag key to `null`:

<CodeGroup>
  ```bash cURL
  curl -X POST "https://api.anthropic.com/v1/organizations/apps/projects/claude_proj_01KGp4eZNug9ri4kE35RSppq/tags" \
    -H "content-type: application/json" \
    -H "x-api-key: $ANTHROPIC_API_KEY" \
    -H "anthropic-version: 2026-10-21" \
    -H "anthropic-beta: ce-project-tags-2026-10-09" \
    -d '{"tags": {"team": null}}'
  ```

  ```bash CLI
  ant beta:organization:apps:projects:tags update \
    --claude-project-id claude_proj_01KGp4eZNug9ri4kE35RSppq \
    --tags '{team: null}'
  ```

  ```python Python
  client = anthropic.Anthropic()

  project_tags = client.beta.organization.apps.projects.tags.update(
      "claude_proj_01KGp4eZNug9ri4kE35RSppq",
      tags={"team": None},
  )

  for key, value in project_tags.tags.items():
      print(f"{key}: {value}")
  ```

  ```typescript TypeScript
  const client = new Anthropic();

  const projectTags = await client.beta.organization.apps.projects.tags.update(
    "claude_proj_01KGp4eZNug9ri4kE35RSppq",
    { tags: { team: null } }
  );

  for (const [key, value] of Object.entries(projectTags.tags)) {
    console.log(`${key}: ${value}`);
  }
  ```

  ```csharp C#
  AnthropicClient client = new();

  var projectTags = await client.Beta.Organization.Apps.Projects.Tags.Update(
      "claude_proj_01KGp4eZNug9ri4kE35RSppq",
      new() { Tags = new Dictionary<string, string?> { ["team"] = null } }
  );

  foreach (var (key, value) in projectTags.Tags)
  {
      Console.WriteLine($"{key}: {value}");
  }
  ```

  ```go Go
  import (
  	"context"
  	"fmt"
  	"log"

  	"github.com/anthropics/anthropic-sdk-go/v2"
  	"github.com/anthropics/anthropic-sdk-go/v2/packages/param"
  )

  func main() {
  	client := anthropic.NewClient()

  	// The Tags field can't hold a null, so this sends the whole request body as a map.
  	projectTags, err := client.Beta.Organization.Apps.Projects.Tags.Update(
  		context.Background(),
  		"claude_proj_01KGp4eZNug9ri4kE35RSppq",
  		param.Override[anthropic.BetaOrganizationAppProjectTagUpdateParams](map[string]any{
  			"tags": map[string]any{"team": nil},
  		}),
  	)
  	if err != nil {
  		log.Fatal(err)
  	}

  	for key, value := range projectTags.Tags {
  		fmt.Printf("%s: %s\n", key, value)
  	}
  }
  ```

  ```java Java
  import com.anthropic.core.JsonValue;
  import com.anthropic.models.beta.organization.apps.projects.tags.TagUpdateParams;

  void main() {
      AnthropicClient client = AnthropicOkHttpClient.fromEnv();

      var params = TagUpdateParams.builder()
          .claudeProjectId("claude_proj_01KGp4eZNug9ri4kE35RSppq")
          .tags(TagUpdateParams.Tags.builder()
              .putAdditionalProperty("team", JsonValue.from(null))
              .build())
          .build();
      var projectTags = client.beta().organization().apps().projects().tags().update(params);

      projectTags.tags()._additionalProperties().forEach((key, value) ->
          IO.println(key + ": " + value.asStringOrThrow())
      );
  }
  ```

  ```php PHP
  $client = new Client();

  $projectTags = $client->beta->organization->apps->projects->tags->update(
      claudeProjectID: 'claude_proj_01KGp4eZNug9ri4kE35RSppq',
      tags: ['team' => null],
  );

  foreach ($projectTags->tags as $key => $value) {
      echo "{$key}: {$value}\n";
  }
  ```

  ```ruby Ruby
  client = Anthropic::Client.new

  project_tags = client.beta.organization.apps.projects.tags.update(
    "claude_proj_01KGp4eZNug9ri4kE35RSppq",
    tags: { team: nil }
  )

  project_tags.tags.each do |key, value|
    puts "#{key}: #{value}"
  end
  ```

  ```rust Rust
  let client = Client::from_env()?;

  let params = TagUpdateParams::builder()
      .claude_project_id("claude_proj_01KGp4eZNug9ri4kE35RSppq")
      .tags([("team", None)])
      .build();
  let project_tags = client
      .beta()
      .organization()
      .apps()
      .projects()
      .tags()
      .update(params)
      .await?;

  for (key, value) in project_tags.tags {
      println!("{key}: {value}");
  }
  ```
</CodeGroup>

The response holds the tags that are left.

## See usage and cost by project tag

To see the totals, open the [spend by project or tag](https://claude.ai/admin-settings/usage/projects) page under **Organization settings** in claude.ai and group by your tag key. To get usage and cost by project tag from your own systems, see [Report usage and cost by project and project tag](https://platform.claude.com/docs/en/manage-claude/usage-cost-analytics-api/projects-and-project-tags).

The spend page’s totals include tags on chats and sessions. To include them in your own reports, see [Include chat and session tags in a report](https://platform.claude.com/docs/en/manage-claude/usage-cost-analytics-api/projects-and-project-tags/chat-and-session-tags).

## Considerations

Before you build on project tags, plan for the following:

* **An Admin API key reaches further than a person:** It reads and sets project tags on private projects too. See [What an Admin API key can change](https://platform.claude.com/docs/en/manage-claude/project-tags/rules-and-limits#what-an-admin-api-key-can-change).
* **Changes take time to appear:** A change can take some hours to reach reports. See [When reports show a project tag](https://platform.claude.com/docs/en/manage-claude/project-tags/rules-and-limits#when-reports-show-a-tag).
* **Some usage has no project:** A project’s tags count only for usage inside that project, and only in [some Claude products](https://support.claude.com/en/articles/18251257-track-spend-by-cost-code-with-project-tags).
* **An upgrade moves new work:** After a classic project is upgraded to the new projects experience, new work runs in the upgraded project, which has its own ID. See [Upgraded projects](https://platform.claude.com/docs/en/manage-claude/project-tags/project-ids#upgraded-projects).

## Availability

The Admin API for project tags is in beta for eligible Claude Enterprise organizations. Eligible organizations have access with nothing to turn on. To find out whether your organization is eligible, see [Track spend by cost code with project tags](https://support.claude.com/en/articles/18251257-track-spend-by-cost-code-with-project-tags) in the Claude Help Center.

### Which projects can have tags

The project tag endpoints work with [both kinds of project](https://platform.claude.com/docs/en/manage-claude/project-tags#find-a-projects-id): classic projects and projects in the new projects experience. You can read and set an archived project’s tags like any other project’s.

Requests for these projects, among others, return a `404` error:

* [Projects protected with trusted devices](https://platform.claude.com/docs/en/manage-claude/project-tags/project-ids#projects-protected-with-trusted-devices)
* Deleted projects and other organizations’ projects
* Projects that claude.ai creates for a feature of its own

For what to do about the error, see [A request for one project or tag key returns a `404` error](https://platform.claude.com/docs/en/manage-claude/project-tags/troubleshooting#one-request-returns-404).

## More on project tags

<CardGroup cols={2}>
  <Card title="Project IDs for project tags" icon="key" href="https://platform.claude.com/docs/en/manage-claude/project-tags/project-ids">
    Get project IDs in bulk, and handle protected and upgraded projects
  </Card>

  <Card title="Project tags troubleshooting" icon="wrench" href="https://platform.claude.com/docs/en/manage-claude/project-tags/troubleshooting">
    Match an error or an unexpected report to its fix
  </Card>

  <Card title="Project tag rules and limits" icon="list" href="https://platform.claude.com/docs/en/manage-claude/project-tags/rules-and-limits">
    Look up limits, value rules, archiving, and report timing
  </Card>

  <Card title="Enterprise Admin API key scopes" icon="lock" href="https://platform.claude.com/docs/en/manage-claude/enterprise-admin-api-key-scopes">
    See what each scope allows and who can select it
  </Card>
</CardGroup>