---
title: OpenTelemetry tracing for the Claude API
url: https://platform.claude.com/docs/en/manage-claude/opentelemetry
description: Trace your Messages API requests, tool uses, and Managed Agents sessions with OpenTelemetry spans from the Anthropic SDK and the Claude API.
featureMetadata:
  topic:
    title: OpenTelemetry
    url: https://platform.claude.com/docs/en/manage-claude/opentelemetry
  status: stable
  supportedModels:
    - claude-fable-5-2
    - claude-mythos-5-2
    - claude-fable-5-1
    - claude-mythos-5-1
    - claude-fable-5
    - claude-mythos-5
    - claude-mythos-preview
    - claude-opus-5-6
    - claude-opus-5-5
    - claude-opus-5
    - claude-sonnet-5-6
    - claude-sonnet-5-5
    - claude-sonnet-5
    - claude-haiku-5-5
    - claude-haiku-4-5-20251001
    - claude-opus-4-8
    - claude-opus-4-7
    - claude-opus-4-6
    - claude-sonnet-4-6
    - claude-opus-4-5-20251101
  supportedPlatforms:
    Claude API: stable
    Amazon Bedrock: stable
    Amazon Bedrock (bedrock-runtime): stable
    Claude Platform on AWS: stable
    Claude Models on Google Cloud (Anthropic managed): stable
    Claude Models on Google Cloud (Google managed): stable
    Microsoft Foundry: stable
---

<video aria-label="Trace agents with OpenTelemetry on the Claude Platform">
  <source src="https://media.platform.claude.com/docs/opentelemetry/tracing/overview-1080p.mp4" type="video/mp4" media="(min-width: 1280px)" />
  <source src="https://media.platform.claude.com/docs/opentelemetry/tracing/overview-720p.mp4" type="video/mp4" media="(min-width: 640px)" />
  <source src="https://media.platform.claude.com/docs/opentelemetry/tracing/overview-480p.mp4" type="video/mp4" />
</video>

The Claude API and the SDK can trace your Messages API requests, tool uses, and Managed Agents sessions with [OpenTelemetry](https://opentelemetry.io/) (OTel). You can view these traces in the observability platform you already have. Use them to debug failed or slow requests, track token spend and latency, and build evals from real traffic. You can also see each request inside your application’s own traces, linked to the user or feature that sent it.

OpenTelemetry is a vendor-neutral standard that most observability platforms support. A *trace* is the full record of one request through your system. A *span* is one step in a trace, such as a model request or a tool use. The API and the SDK use attributes from the [GenAI semantic conventions](https://github.com/open-telemetry/semantic-conventions-genai), so platforms that support the conventions can recognize the spans without extra setup.

## Get started

You can set up SDK tracing, API tracing, or both. Set up both to see a request’s SDK and API spans in one trace, as in the [example traces](https://platform.claude.com/docs/en/manage-claude/opentelemetry#example-traces-and-how-to-read-them).

Let Claude Code set up this feature for you

```text
Set up OpenTelemetry tracing with the Claude API and Anthropic SDK
```

<CardGroup cols={3}>
  <Card title="Set up SDK tracing" icon="code-brackets" href="https://platform.claude.com/docs/en/manage-claude/opentelemetry/sdk" layout="horizontal">
    Install the SDK and register a tracer provider.
  </Card>

  <Card title="Set up API tracing" icon="cloud" href="https://platform.claude.com/docs/en/manage-claude/opentelemetry/api" layout="horizontal">
    Add a destination in the Claude Console or with the Admin API.
  </Card>

  <Card title="Span reference" icon="book" href="https://platform.claude.com/docs/en/api/opentelemetry/spans" layout="horizontal">
    Look up spans and their attributes.
  </Card>
</CardGroup>

| What you get | SDK tracing | API tracing | Both together |
| ----- | ----- | ----- | ----- |
| [Messages API](https://platform.claude.com/docs/en/api/messages/create) requests | ✅ | ✅ | ✅ |
| [Message Batches API](https://platform.claude.com/docs/en/build-with-claude/batch-processing#message-batches-api) requests | ✅ | ✅ | ✅ |
| [Sessions API](https://platform.claude.com/docs/en/managed-agents/sessions) requests | ✅ | ✅ | ✅ |
| Token usage (see [Counting tokens](https://platform.claude.com/docs/en/manage-claude/opentelemetry#count-tokens)) | ✅ | ✅ | ✅ |
| Each model run within a request | — | ✅ | ✅ |
| [Managed Agents](https://platform.claude.com/docs/en/managed-agents/overview) turns | — | ✅ | ✅ |
| [Server tools](https://platform.claude.com/docs/en/agents-and-tools/tool-use/server-tools), run by the API | — | ✅ | ✅ |
| [MCP connector](https://platform.claude.com/docs/en/agents-and-tools/mcp-connector) tools, run by the API | — | ✅ | ✅ |
| Client tools, run by the [tool runner](https://platform.claude.com/docs/en/agents-and-tools/tool-use/tool-runner) | ✅ | — | ✅ |
| Tools in a [self-hosted sandbox](https://platform.claude.com/docs/en/manage-claude/opentelemetry/sdk#trace-a-self-hosted-sandbox) | ✅ | — | ✅ |
| Other requests from the SDK, such as uploading files | ✅ | — | ✅ |
| Setup | [SDK setup in code](https://platform.claude.com/docs/en/manage-claude/opentelemetry/sdk) | [Console or Admin API](https://platform.claude.com/docs/en/manage-claude/opentelemetry/api) | Both |
| Required permission | None | [Admin](https://platform.claude.com/docs/en/manage-claude/opentelemetry/api#what-you-need) | [Admin](https://platform.claude.com/docs/en/manage-claude/opentelemetry/api#what-you-need) |
| Coverage | Clients using the SDK | Any client, including the [OpenAI SDK](https://platform.claude.com/docs/en/cli-sdks-libraries/libraries/openai-sdk) | Any client, including the [OpenAI SDK](https://platform.claude.com/docs/en/cli-sdks-libraries/libraries/openai-sdk) |
| Cloud platform support | See [Availability of SDK tracing](https://platform.claude.com/docs/en/manage-claude/opentelemetry/sdk#feature-availability) | Claude API<br />Claude Platform on AWS<br />Claude Models on Google Cloud (Anthropic managed) | Claude API<br />Claude Platform on AWS<br />Claude Models on Google Cloud (Anthropic managed) |

For Claude Code, the Agent SDK, or Cowork, see [Claude Code monitoring](https://code.claude.com/docs/en/monitoring-usage), [Agent SDK observability](https://code.claude.com/docs/en/agent-sdk/observability), or [Cowork activity monitoring](https://support.claude.com/en/articles/14477985-monitor-claude-cowork-activity-with-opentelemetry).

## Send traces to a partner platform

Send traces to any platform that accepts the OpenTelemetry Protocol (OTLP), including these partners:

<CardGroup cols={3}>
  <Card title="Amazon CloudWatch Omni" image="https://platform.claude.com/docs/images/partner-logos/aws.svg" imageDark="https://platform.claude.com/docs/images/partner-logos/aws-dark.svg" imageHeight={28} href="https://docs.aws.amazon.com/AmazonCloudWatch/latest/monitoring/CloudWatch-OTLP-ClaudePlatformTraces.html">
    Build, observe, evaluate, and optimize your agents.
  </Card>

  <Card title="Arize AI" image="https://platform.claude.com/docs/images/partner-logos/arize.svg" imageDark="https://platform.claude.com/docs/images/partner-logos/arize-dark.svg" imageOffsetLeft={2} href="https://arize.com/docs/ax/integrations/platforms/claude-managed-agents/claude-managed-agents-tracing">
    Unified observability and evaluation platform for AI.
  </Card>

  <Card title="Braintrust" image="https://platform.claude.com/docs/images/partner-logos/braintrust.svg" imageDark="https://platform.claude.com/docs/images/partner-logos/braintrust-dark.svg" imageHeight={25} imageOffsetLeft={1} href="https://www.braintrust.dev/docs/integrations/ai-providers/anthropic#export-opentelemetry-traces-from-the-claude-api">
    Active observability platform for agents.
  </Card>

  <Card title="Databricks" image="https://platform.claude.com/docs/images/partner-logos/databricks.svg" imageDark="https://platform.claude.com/docs/images/partner-logos/databricks-dark.svg" imageHeight={26} imageOffsetLeft={1} href="https://docs.databricks.com/aws/en/ai-gateway/trace-claude-requests">
    Unified AI control plane for observability and evaluation.
  </Card>

  <Card title="Datadog" image="https://platform.claude.com/docs/images/partner-logos/datadog.svg" imageDark="https://platform.claude.com/docs/images/partner-logos/datadog-dark.svg" imageHeight={28} imageOffsetLeft={2} href="https://docs.datadoghq.com/llm_observability/instrument/otel_instrumentation/?tab=python#using-claude-managed-agents">
    AI-powered observability and security.
  </Card>

  <Card title="Dynatrace" image="https://platform.claude.com/docs/images/partner-logos/dynatrace.svg" imageDark="https://platform.claude.com/docs/images/partner-logos/dynatrace-dark.svg" imageHeight={22} href="https://docs.dynatrace.com/docs/observe/dynatrace-for-ai-observability/integrations/claude-platform">
    Observability built for the age of AI.
  </Card>

  <Card title="Elastic" image="https://platform.claude.com/docs/images/partner-logos/elastic.svg" imageDark="https://platform.claude.com/docs/images/partner-logos/elastic-dark.svg" imageHeight={32} href="https://www.elastic.co/docs/reference/opentelemetry/motlp">
    Observability built on open source.
  </Card>

  <Card title="Grafana Cloud" image="https://platform.claude.com/docs/images/partner-logos/grafana.svg" imageDark="https://platform.claude.com/docs/images/partner-logos/grafana-dark.svg" imageHeight={34} imageOffsetLeft={2} href="https://grafana.com/docs/grafana-cloud/observe-and-act/agent-observability/guides/send-claude-platform-traces/">
    Fully managed open observability platform.
  </Card>

  <Card title="Honeycomb" image="https://platform.claude.com/docs/images/partner-logos/honeycomb.svg" imageDark="https://platform.claude.com/docs/images/partner-logos/honeycomb-dark.svg" imageHeight={36} imageOffsetLeft={4} href="https://docs.honeycomb.io/send-data/use-cases/claude-platform">
    Observability platform for the new shape of software.
  </Card>

  <Card title="Langfuse" image="https://platform.claude.com/docs/images/partner-logos/langfuse.svg" imageDark="https://platform.claude.com/docs/images/partner-logos/langfuse-dark.svg" imageHeight={26} imageOffsetLeft={1} href="https://langfuse.com/integrations/model-providers/claude-platform">
    Open-source agent observability and evaluation platform.
  </Card>

  <Card title="LangSmith" image="https://platform.claude.com/docs/images/partner-logos/langchain.svg" imageDark="https://platform.claude.com/docs/images/partner-logos/langchain-dark.svg" imageHeight={29} href="https://docs.langchain.com/langsmith/trace-anthropic">
    LangSmith agent engineering platform.
  </Card>

  <Card title="Mixpanel" image="https://platform.claude.com/docs/images/partner-logos/mixpanel.svg" imageDark="https://platform.claude.com/docs/images/partner-logos/mixpanel-dark.svg" imageHeight={28} href="https://docs.mixpanel.com/docs/agent-intelligence/integrations/claude">
    Send Claude OTel traces to Mixpanel, tied to your users.
  </Card>

  <Card title="New Relic" image="https://platform.claude.com/docs/images/partner-logos/new-relic.svg" imageHeight={27} imageOffsetLeft={1} href="https://docs.newrelic.com/docs/ai-monitoring/opentelemetry-ai-monitoring/#anthropic">
    Intelligent observability platform.
  </Card>

  <Card title="PostHog" image="https://platform.claude.com/docs/images/partner-logos/posthog.svg" imageDark="https://platform.claude.com/docs/images/partner-logos/posthog-dark.svg" imageHeight={29} href="https://posthog.com/docs/ai-observability/installation/anthropic?tab=Claude+Platform&utm_source=anthropic&utm_campaign=anthropic-otel">
    All-in-one platform for building successful products.
  </Card>

  <Card title="Pydantic Logfire" image="https://platform.claude.com/docs/images/partner-logos/pydantic.svg" imageDark="https://platform.claude.com/docs/images/partner-logos/pydantic-dark.svg" imageHeight={24} href="https://pydantic.dev/docs/logfire/integrations/llms/claude-platform/">
    Production-grade AI & general observability.
  </Card>

  <Card title="Raindrop" image="https://platform.claude.com/docs/images/partner-logos/raindrop.svg" imageDark="https://platform.claude.com/docs/images/partner-logos/raindrop-dark.svg" imageHeight={24} href="https://www.raindrop.ai/docs/integrations/claude-opentelemetry/">
    Agent monitoring and simulations.
  </Card>

  <Card title="Sentry" image="https://platform.claude.com/docs/images/partner-logos/sentry.svg" imageDark="https://platform.claude.com/docs/images/partner-logos/sentry-dark.svg" imageHeight={25} href="https://sentry.io/cookbook/trace-claude-platform-with-opentelemetry/">
    Debug your broken code and misbehaving agents.
  </Card>

  <Card title="Snowflake" image="https://platform.claude.com/docs/images/partner-logos/snowflake.svg" imageHeight={30} imageOffsetLeft={2} href="https://docs.snowflake.com/en/user-guide/snowflake-cortex/cortex-ai-gateway/observability#trace-claude-requests">
    Agentic control plane with built-in observability and governance.
  </Card>

  <Card title="Splunk" image="https://platform.claude.com/docs/images/partner-logos/splunk.svg" imageDark="https://platform.claude.com/docs/images/partner-logos/splunk-dark.svg" imageHeight={27} imageOffsetLeft={1} href="https://agent-observability-docs.splunk.com/sdk-api/third-party-integrations/claude">
    Observe, evaluate, and secure agents.
  </Card>
</CardGroup>

## Content modes

Each destination and each SDK client has a content mode, which sets whether spans include model prompts and responses. Set it when you [add a destination](https://platform.claude.com/docs/en/manage-claude/opentelemetry/api#add-a-destination) or [configure the SDK](https://platform.claude.com/docs/en/manage-claude/opentelemetry/sdk#configure-the-sdk).

* **Metadata only** (`metadata_only` in the SDK): The default. Spans include identifiers, timing, status, token counts, and text that you choose, such as the names and descriptions of your agents and tools and the names of your MCP servers.
* **Full content** (`content` in the SDK): Most visibility. Spans include model prompts and responses, and everything in Metadata only.

With Full content, you can also see why a run failed or was slow, read full conversations, and build evals from real traces. In the [OpenTelemetry span reference](https://platform.claude.com/docs/en/api/opentelemetry/spans), attributes that hold prompts and responses are tagged <Badge>Content</Badge>.

<Info>
  Your observability platform stores this content under its own access and retention settings, so check that they meet your organization’s requirements.
</Info>

If your organization has a HIPAA or FERPA data-handling restriction with Anthropic, destinations export only metadata regardless of their content mode. They also leave out `user.id`, batch requests’ `custom_id`, and refusal categories. SDK spans aren’t affected.

With [zero data retention](https://platform.claude.com/docs/en/manage-claude/api-and-data-retention), you can still use Full content. For Messages API requests, the API holds the exported content only in memory until it delivers it to the destination. [Claude Managed Agents](https://platform.claude.com/docs/en/managed-agents/overview) isn’t eligible for zero data retention, and its data retention stays the same when you use OpenTelemetry.

### Content limits

With Full content, each span holds up to 0.75 MB of content by default. That fits a 200k-token context window of English text and stays below the 1 MB request limit of many observability platforms and proxies. If you select a partner platform as the **Provider**, the Console sets a limit that the platform accepts.

When content is over the limit, the SDK or the API shortens it and sets `anthropic.content.truncated` to `true`. Request spans drop the system prompt and the earliest messages first, and tool spans drop blocks from the end of the result. Images and documents appear only as their type.

Change the limit in these cases:

* **Your observability platform accepts larger payloads:** Raise or remove the limit to keep long prompts and responses whole. A full 1M-token context window needs about 4 MB.
* **Your observability platform or a proxy in front of it rejects large requests:** Lower the limit.

In the SDK, set `traces.max_content_bytes` (typescript, java, php: `traces.maxContentBytes`; csharp: `Traces.MaxContentBytes`; go: `option.WithOpenTelemetryTracesMaxContentBytes()`). In the Console, set **Span content** to **Full content** when you [add a destination](https://platform.claude.com/docs/en/manage-claude/opentelemetry/api#add-a-destination), then set **Maximum content size in MB** under **Advanced** in the **Traces** section.

## Example traces and how to read them

### A Messages API request

Under the API span for a request that [creates a message](https://platform.claude.com/docs/en/api/messages/create), the API adds a span for each model request and a tool span for each use of a server tool or an MCP connector tool that the API runs.

In this example, your application calls the [tool runner](https://platform.claude.com/docs/en/agents-and-tools/tool-use/tool-runner), the SDK helper that runs your tools and sends their results back to Claude. Each request that the tool runner sends has a client span from the SDK and a server span from the API. The spans appear in the following order:

1. Your application starts the `answer_question` span and calls the Messages tool runner inside it (shown as the [`anthropic.messages.tool_runner`](https://platform.claude.com/docs/en/api/opentelemetry/spans#anthropic-messages-tool-runner) span).
2. The tool runner sends the first request (shown as the first [`anthropic.messages.create`](https://platform.claude.com/docs/en/api/opentelemetry/spans#anthropic-messages-create) client span and the spans under it). In this request, the API runs the web search tool between two model requests.
3. In the second model request, the model asks to use the custom `get_weather` tool, so the first request ends.
4. The tool runner runs `get_weather` (shown as the `anthropic.custom_tool_use get_weather` span).
5. The tool runner sends the second request with the tool result (shown as the second `anthropic.messages.create` client span and the spans under it).
6. In the second request, the model gives the final answer.

![Example Messages tool runner trace: two requests with client and server spans, model requests, web\_search, and get\_weather](https://platform.claude.com/docs/images/opentelemetry-sdk-trace-shape.svg)

A timeline with one row per span, indented under its parent span. The root span answer\_question, from your code, lasts the whole trace. Under it, anthropic.messages.tool\_runner from the SDK runs for most of that time and holds three spans, one after another. The first is an anthropic.messages.create CLIENT span from the SDK, which asks to use a tool. It holds a SERVER span of the same name from the API, and that holds, in order, an anthropic.model\_request, an anthropic.tool\_use web\_search where the API runs the tool, and a second anthropic.model\_request. The second is a short anthropic.custom\_tool\_use get\_weather span from the SDK, which runs your tool. The third is another anthropic.messages.create CLIENT span, for the final answer, holding a SERVER span with one anthropic.model\_request. The third span ends just before tool\_runner does.

The SDK in your application emits the [`anthropic.messages.tool_runner`](https://platform.claude.com/docs/en/api/opentelemetry/spans#anthropic-messages-tool-runner) span, the [`anthropic.custom_tool_use`](https://platform.claude.com/docs/en/api/opentelemetry/spans#anthropic-tool-use-anthropic-mcp-tool-use-and-anthropic-custom-tool-use) span, and each request’s client span. To get these spans, [set up SDK tracing](https://platform.claude.com/docs/en/manage-claude/opentelemetry/sdk).

Each request has its token usage on several of its spans. To count each token once, see [Counting tokens](https://platform.claude.com/docs/en/manage-claude/opentelemetry#count-tokens).

With [Full content](https://platform.claude.com/docs/en/manage-claude/opentelemetry#choose-a-content-mode), the `anthropic.messages.create` server span has the prompt and the response. The system prompt is in `gen_ai.system_instructions`, the request’s messages in `gen_ai.input.messages`, and the response in `gen_ai.output.messages`.

For each span and its attributes, see the [OpenTelemetry span reference](https://platform.claude.com/docs/en/api/opentelemetry/spans).

### A Managed Agents session

A session has a span for each Sessions API request and a turn span for each agent turn. A turn that a request starts is a child of that request’s span. A turn contains a span for each model request and each tool that the API runs, except in the [cases listed in the tool span reference](https://platform.claude.com/docs/en/api/opentelemetry/spans#anthropic-tool-use-anthropic-mcp-tool-use-and-anthropic-custom-tool-use). It also contains a span for each outcome evaluation.

This example follows one chat request, in which your application sends a message to a session and runs a custom tool. The trace has spans from both your application and the API, in the following order:

1. Your application receives a `POST /chat` request from a user.
2. Your application starts the SDK’s session tool runner, which lists and streams the session’s events (shown as the `anthropic.sessions.events.stream` and `anthropic.sessions.events.list` spans).
3. Your application sends the user’s message to the session by calling `sessions.events.send`.
4. A turn starts and includes model requests, a `bash` tool use, and a turn on another thread (shown as the first `anthropic.session.turn` span and the spans under it).
5. The model asks to use the [custom tool](https://platform.claude.com/docs/en/managed-agents/tools) `list_issues`, so the turn ends with the stop reason `requires_action`.
6. The session tool runner runs `list_issues` (shown as the `anthropic.custom_tool_use list_issues` span) and sends its result by calling `sessions.events.send`.
7. A second turn starts with the tool result (shown as the last `anthropic.session.turn` span).

![Example Managed Agents session trace: POST /chat, four session event requests, three turns, a bash tool use, and list\_issues](https://platform.claude.com/docs/images/opentelemetry-trace-shape.svg)

A timeline with one row per span, indented under its parent span. POST /chat, a SERVER span from your code, lasts the whole trace. Under it are SDK CLIENT spans for four requests, each with an API SERVER span of the same name as its child, and one SDK tool span. anthropic.sessions.events.stream runs nearly the whole trace, and anthropic.sessions.events.list runs briefly at the start. Then anthropic.sessions.events.send sends a user message. Its server span starts an anthropic.session.turn that runs on after that span ends, and stops with stop reason requires\_action. The turn holds, in order, an anthropic.model\_request, an anthropic.tool\_use bash with gen\_ai.tool.name = bash, an anthropic.session.turn on another thread with its own anthropic.model\_request, and a last anthropic.model\_request. After the turn, the SDK span anthropic.custom\_tool\_use list\_issues runs your tool, with a list\_issues span from your code inside it. Last, a second anthropic.sessions.events.send sends the tool result. Its server span starts a second anthropic.session.turn, which also runs on after that span ends and holds one long anthropic.model\_request that runs almost to the end of the trace.

The SDK in your application emits the [`anthropic.custom_tool_use`](https://platform.claude.com/docs/en/api/opentelemetry/spans#anthropic-tool-use-anthropic-mcp-tool-use-and-anthropic-custom-tool-use) span and each request’s client span. To get these spans, [set up SDK tracing](https://platform.claude.com/docs/en/manage-claude/opentelemetry/sdk).

A session’s spans can be in several traces, for example when you send a later request from a new root trace. With [multiagent orchestration](https://platform.claude.com/docs/en/managed-agents/multiagent-orchestration) on, a session can also have several threads. To find the spans you need, group them by an ID.

* **One thread:** Group spans by `gen_ai.conversation.id`, which holds the session thread ID. Sort them by start time to read the thread as a transcript.
* **A whole session, with all its threads:** Group spans by `anthropic.session.id`, across traces.

With [Full content](https://platform.claude.com/docs/en/manage-claude/opentelemetry#choose-a-content-mode), you can read a session’s content from its spans.

* To read a turn’s content, use its [turn span](https://platform.claude.com/docs/en/api/opentelemetry/spans#anthropic-session-turn). The system prompt is in `gen_ai.system_instructions` on a thread’s first turn span, the input in `gen_ai.input.messages` (your messages and tool results, `system.message` events, and messages from other threads), and the output in `gen_ai.output.messages` (the agent’s messages, tool uses, and tool results).
* To see the arguments and result of a tool use, read its [tool span](https://platform.claude.com/docs/en/api/opentelemetry/spans#anthropic-tool-use-anthropic-mcp-tool-use-and-anthropic-custom-tool-use). The arguments are in `gen_ai.tool.call.arguments`, and the result is in `anthropic.tool_result.content`.

For each span and its attributes, see the [OpenTelemetry span reference](https://platform.claude.com/docs/en/api/opentelemetry/spans).

## Counting tokens

A request’s tokens can be on several of its spans. To count each token once, sum `gen_ai.usage.input_tokens` and `gen_ai.usage.output_tokens` on only the following spans:

* **API spans:** [`anthropic.model_request`](https://platform.claude.com/docs/en/api/opentelemetry/spans#anthropic-model-request), [`anthropic.compaction`](https://platform.claude.com/docs/en/api/opentelemetry/spans#anthropic-compaction), and [`anthropic.session.outcome_evaluation`](https://platform.claude.com/docs/en/api/opentelemetry/spans#anthropic-session-outcome-evaluation).
* **SDK spans:** [`anthropic.messages.create`](https://platform.claude.com/docs/en/api/opentelemetry/spans#anthropic-messages-create) with the kind `CLIENT`, but only for requests that have no API spans. If the API [compacts a request’s context](https://platform.claude.com/docs/en/build-with-claude/compaction), also add the span’s `anthropic.usage.compaction.input_tokens` and `anthropic.usage.compaction.output_tokens`.

The input tokens already include the tokens read from and written to the prompt cache, so don’t add the cache attributes. For all usage attributes, see [Token usage](https://platform.claude.com/docs/en/api/opentelemetry/spans#token-usage).

Spans can arrive more than once, for example when a delivery is retried. If your observability platform doesn’t remove duplicates, count each span once by its trace ID and span ID.

Don’t rely on spans for a complete record of your API usage. Their delivery is [best effort](https://platform.claude.com/docs/en/manage-claude/opentelemetry/api#delivery-and-health), and a caller can leave out a request’s spans by turning off the sampled flag in its [`traceparent` header](https://platform.claude.com/docs/en/manage-claude/opentelemetry/api#connect-api-spans-to-your-own-traces). The [Usage and Cost Analytics API](https://platform.claude.com/docs/en/manage-claude/usage-cost-analytics-api) also counts requests without spans, typically [within 4 hours](https://platform.claude.com/docs/en/manage-claude/usage-cost-analytics-api#data-freshness). To track each Developer API key’s usage there, for example to spot a leaked key, group by `api_key_id`.

## Availability

OpenTelemetry is available on every model.

### API support

#### Claude API, [Claude Platform on AWS](https://platform.claude.com/docs/en/build-with-claude/claude-platform-on-aws), [Claude Models on Google Cloud (Anthropic managed)](https://platform.claude.com/docs/en/build-with-claude/claude-models-on-google-cloud/anthropic-managed)

| API | Status | Models |
| ----- | ----- | ----- |
| [Messages API](https://platform.claude.com/docs/en/build-with-claude/working-with-messages) | Available | [All models](https://platform.claude.com/docs/en/models/overview) |
| [Managed Agents](https://platform.claude.com/docs/en/managed-agents/overview) | Available | All models |

#### [Amazon Bedrock](https://platform.claude.com/docs/en/build-with-claude/claude-in-amazon-bedrock), [Amazon Bedrock (bedrock-runtime)](https://platform.claude.com/docs/en/build-with-claude/claude-on-amazon-bedrock-legacy), [Claude Models on Google Cloud (Google managed)](https://platform.claude.com/docs/en/build-with-claude/claude-models-on-google-cloud/google-managed), [Microsoft Foundry](https://platform.claude.com/docs/en/build-with-claude/claude-in-microsoft-foundry)

| API | Status | Models |
| ----- | ----- | ----- |
| [Messages API](https://platform.claude.com/docs/en/build-with-claude/working-with-messages) | Available | All models |