---
title: API and data retention
url: https://platform.claude.com/docs/en/manage-claude/api-and-data-retention
description: Learn about how Anthropic's APIs and associated features retain data, including information about zero data retention (ZDR) and HIPAA-ready API access.
---

This page covers the Claude API (`api.anthropic.com`), Claude Platform on AWS, [Claude Models on Google Cloud (Anthropic managed)](https://platform.claude.com/docs/en/build-with-claude/claude-models-on-google-cloud/anthropic-managed), and [Claude in Microsoft Foundry](https://platform.claude.com/docs/en/build-with-claude/claude-in-microsoft-foundry), where Anthropic is the data processor. On Claude Models on Google Cloud (Google managed) and Amazon Bedrock, the cloud provider is the data processor; refer to those platforms’ data retention and compliance documentation for their equivalent controls.

Anthropic now offers three data handling arrangements for the Claude API: [legacy zero data retention (Legacy ZDR)](https://platform.claude.com/docs/en/manage-claude/api-and-data-retention#zero-data-retention-zdr-scope), [HIPAA readiness](https://platform.claude.com/docs/en/manage-claude/api-and-data-retention#hipaa-readiness), and [Enterprise Frontier Safeguards (EFS ZDR)](https://platform.claude.com/docs/en/manage-claude/enterprise-frontier-safeguards/overview). The [feature eligibility table](https://platform.claude.com/docs/en/manage-claude/api-and-data-retention#feature-eligibility) lists which API features each arrangement covers. For Anthropic’s standard retention policies outside these arrangements, see the [commercial data retention policy](https://privacy.claude.com/en/articles/7996866-how-long-do-you-store-my-organization-s-data) and the [consumer data retention policy](https://privacy.claude.com/en/articles/10023548-how-long-do-you-store-my-data).

<Warning>
  EFS ZDR is in beta. While EFS ZDR rolls out, if you see references to “ZDR” in our Documentation outside the Enterprise Frontier Safeguards guide, these references refer to Legacy ZDR.
</Warning>

## How Anthropic approaches data retention

Different APIs and features have different storage needs. Where a feature does not require storage of customer prompts or responses, it might be eligible for ZDR. Where a feature necessarily requires storage, Anthropic designs for the smallest possible retention footprint under the following commitments:

* Retained data is never used for model training without your express permission.
* Only what is technically necessary for the feature to work is retained. Conversation content (your prompts and Claude’s outputs) is not retained by default. The exception is [Covered Models](https://platform.claude.com/docs/en/manage-claude/api-and-data-retention#model-specific-data-retention-requirements), which require 30-day retention unless your organization qualifies to use them with zero data retention.
* Retained data is purged on the shortest practical time to live (TTL), and Anthropic aims to give customers control over how long data is retained. What is held, and the retention duration where a specific TTL applies, is documented on each feature’s page.

Several retention models sit outside the Legacy ZDR and HIPAA arrangements described on this page. Data accessible through the [Compliance API](https://platform.claude.com/docs/en/manage-claude/compliance-api) follows its own retention model:

* **[Activity Feed](https://platform.claude.com/docs/en/manage-claude/compliance-activity-feed):** The feed retains data for 6 years.
* **Chat, file, and project content from claude.ai:** This content follows your organization’s retention policy unless a user deletes it sooner. The policy is set on the [Data and privacy](https://claude.ai/admin-settings/data-privacy-controls) page under **Organization settings** in claude.ai.
* **[Local session transcripts](https://platform.claude.com/docs/en/manage-claude/compliance-sessions#retrieve-local-sessions):** These transcripts come from sessions on users’ machines, in apps such as Cowork and Claude Code. They’re stored for 6 years by default. If your organization sets a finite custom conversation retention period (the same claude.ai setting), they’re stored for that period instead.
* **[Remote session transcripts](https://platform.claude.com/docs/en/manage-claude/compliance-sessions#retrieve-remote-sessions):** Transcripts from Cowork in the cloud and Claude Tag have no default retention period. See [Retention and deletion](https://platform.claude.com/docs/en/manage-claude/compliance-sessions#retention-and-deletion).

The Compliance API does not capture local sessions for which ZDR is in effect. For organizations with HIPAA readiness enabled, it captures Cowork and Claude Code local sessions only and stores their transcripts for 30 days.

## Legacy zero data retention (Legacy ZDR)

Under a Legacy ZDR arrangement, Anthropic does not store customer prompts or responses at rest after the API response is returned, except where needed to comply with law or combat misuse. For what Anthropic still retains under a ZDR agreement, see Anthropic’s [zero data retention article](https://privacy.claude.com/en/articles/8956058-i-have-a-zero-data-retention-agreement-with-anthropic-what-products-does-it-apply-to).

Whom to contact for ZDR depends on your platform:

* **Claude API:** Contact the [Anthropic sales team](https://claude.com/contact-sales).
* **Claude Models on Google Cloud (Anthropic managed) and Claude Platform on AWS:** Contact your Anthropic account representative.
* **Claude in Microsoft Foundry:** See [Legacy ZDR on Claude in Microsoft Foundry](https://platform.claude.com/docs/en/manage-claude/microsoft-foundry-data-handling#legacy-zero-data-retention), which also says where ZDR is enabled.

On the Claude API, Claude Platform on AWS, and Claude Models on Google Cloud (Anthropic managed), ZDR is enabled for each organization. Your Anthropic account team must enable it for each new organization. ZDR does not automatically extend to other organizations under the same account.

Organizations with a ZDR arrangement cannot call the Claude API directly from a browser: the API rejects their cross-origin (CORS) requests. To call the API from a web application, send the requests from your own back end. See [Browser-based applications](https://platform.claude.com/docs/en/manage-claude/authentication#browser-based-applications).

### What Legacy ZDR covers

* **Claude Messages and Token Counting APIs:** Legacy ZDR applies to these endpoints for eligible features listed in the [feature eligibility table](https://platform.claude.com/docs/en/manage-claude/api-and-data-retention#feature-eligibility). Features that use `/v1/messages` but are marked “No” in the table (such as code execution) are not covered.
* **Claude Code with API keys:** Legacy ZDR applies when Claude Code is used with API keys from a Commercial organization (an organization under Anthropic’s Commercial Terms of Service, as distinct from a consumer Claude account). If metrics logging is enabled in Claude Code, productivity data such as usage statistics is exempted from Legacy ZDR and may be retained. Claude Code on Claude Enterprise is not covered by this arrangement and has a separate ZDR offering; see [What Legacy ZDR does not cover](https://platform.claude.com/docs/en/manage-claude/api-and-data-retention#what-zdr-does-not-cover).
* **Claude Platform on AWS:** [Claude Platform on AWS](https://platform.claude.com/docs/en/build-with-claude/claude-platform-on-aws) follows the same data retention policy as the first-party Claude API. ZDR is available on request.
* **Claude Models on Google Cloud (Anthropic managed):** [Claude Models on Google Cloud (Anthropic managed)](https://platform.claude.com/docs/en/build-with-claude/claude-models-on-google-cloud/anthropic-managed) follows the same data retention policy as the first-party Claude API. ZDR is available on request.
* **Claude in Microsoft Foundry:** Legacy ZDR is available on [Claude in Microsoft Foundry](https://platform.claude.com/docs/en/build-with-claude/claude-in-microsoft-foundry) to eligible customers, on request and subject to Anthropic’s approval. For details, see [Legacy ZDR on Claude in Microsoft Foundry](https://platform.claude.com/docs/en/manage-claude/microsoft-foundry-data-handling#legacy-zero-data-retention).

### What Legacy ZDR does not cover

* **Claude Console:** Any usage in the Claude Console, including playground.
* **Claude Managed Agents:** Claude Managed Agents is a stateful resource; session transcripts persist until you delete them. The exception is self-hosted Claude Managed Agents, where you store the transcripts yourself, as [How long data is kept](https://platform.claude.com/docs/en/managed-agents/self-hosted-data-and-access#how-long-data-is-kept) describes.
* **Claude consumer products:** Claude Free, Pro, Max, and Ultra plans, including when customers on those plans use Claude’s web, desktop, or mobile apps or Claude Code.
* **Claude Teams and Claude Enterprise product interfaces:** These interfaces are not ZDR-eligible. The one exception is Claude Code on Claude Enterprise, which has its own ZDR offering, separate from the Legacy ZDR arrangement described on this page. That offering is available only to qualified accounts on Claude Enterprise and requires separate enablement by Anthropic. See the [Claude Code ZDR documentation](https://code.claude.com/docs/en/zero-data-retention), which applies to Claude Enterprise organizations only.
* **Claude for Excel:** Not currently ZDR-eligible.
* **Covered Models:** These models require 30-day data retention unless your organization qualifies to use them with zero data retention. For the models and the Legacy ZDR rule for each, see [Model-specific data retention requirements](https://platform.claude.com/docs/en/manage-claude/api-and-data-retention#model-specific-data-retention-requirements).
* **Third-party integrations:** Data processed by third-party websites, tools, or other integrations is not covered, though some may have similar offerings. Review each service’s data handling practices.
* **Flagged content and legal holds:** See [Retention regardless of arrangement](https://platform.claude.com/docs/en/manage-claude/api-and-data-retention#retention-regardless-of-arrangement).

<Note>
  For the most up-to-date information on which products and features are ZDR-eligible, refer to your contract terms or contact your Anthropic account representative.
</Note>

## HIPAA readiness

The Claude API supports HIPAA-ready integrations for organizations that handle protected health information (PHI). With a signed BAA and a HIPAA-enabled organization, you can use supported API features to process PHI while supporting your organization’s HIPAA compliance. Eligible organizations can review and execute the BAA and enable HIPAA readiness directly from the Claude Console. HIPAA readiness applies a broader set of privacy and security safeguards than ZDR (encryption, access controls, and audit logging that protect PHI throughout its lifecycle) rather than requiring immediate deletion. If your organization handles PHI, HIPAA readiness is the arrangement to use; you do not also need ZDR. See the [feature eligibility table](https://platform.claude.com/docs/en/manage-claude/api-and-data-retention#feature-eligibility) for which features each arrangement covers.

<Note>
  This page covers HIPAA readiness for the Claude API. For the full HIPAA Implementation Guide covering Claude Enterprise and configuration requirements, see the [Anthropic Trust Center](https://trust.anthropic.com/resources).
</Note>

### What HIPAA readiness covers

* **Claude API:** HIPAA readiness applies to the Claude API (`api.anthropic.com`) for eligible features listed in the [feature eligibility table](https://platform.claude.com/docs/en/manage-claude/api-and-data-retention#feature-eligibility).
* **Claude Platform on AWS:** HIPAA readiness applies to the [eligible features](https://platform.claude.com/docs/en/manage-claude/api-and-data-retention#feature-eligibility) that Claude Platform on AWS supports. For requirements and setup, see [HIPAA readiness on Claude Platform on AWS](https://platform.claude.com/docs/en/build-with-claude/claude-platform-on-aws#hipaa-readiness).
* **Claude Models on Google Cloud (Anthropic managed):** HIPAA readiness applies to the [eligible features](https://platform.claude.com/docs/en/manage-claude/api-and-data-retention#feature-eligibility) that Claude Models on Google Cloud (Anthropic managed) supports. For requirements and setup, see [HIPAA readiness on Claude Models on Google Cloud (Anthropic managed)](https://platform.claude.com/docs/en/build-with-claude/claude-models-on-google-cloud/anthropic-managed#hipaa-readiness).
* **Claude in Microsoft Foundry:** [Claude in Microsoft Foundry](https://platform.claude.com/docs/en/build-with-claude/claude-in-microsoft-foundry) is an eligible service when you meet the HIPAA readiness requirements for Microsoft Foundry. For those requirements, whom to ask, and where to find the covered features, see [HIPAA readiness on Claude in Microsoft Foundry](https://platform.claude.com/docs/en/manage-claude/microsoft-foundry-data-handling#hipaa-readiness).

### What HIPAA readiness does not cover

* **Claude consumer products:** Claude Free, Pro, Max, and Ultra plans.

* **Claude Console:** Usage through the Claude Console interface (enabling HIPAA readiness from Console settings is supported; processing PHI through the Console is not covered).

* **Partner-operated platforms:** Claude Models on Google Cloud (Google managed) and Amazon Bedrock. Refer to those platforms’ compliance documentation.

* **Third-party integrations:** Data processed by external tools or services connected to your application.

* **Claude Code:** Claude Code is not covered under HIPAA readiness.

* **[Enterprise Frontier Safeguards](https://platform.claude.com/docs/en/manage-claude/enterprise-frontier-safeguards/overview) (EFS):**

  EFS is not a [HIPAA-eligible service](https://platform.claude.com/docs/en/manage-claude/api-and-data-retention#hipaa-readiness) and is not covered under your Business Associate Agreement (BAA). Do not send protected health information (PHI) to a workspace that uses EFS.

* **Beta features:** Features in beta are generally not covered under the BAA unless explicitly listed as eligible in the [feature eligibility table](https://platform.claude.com/docs/en/manage-claude/api-and-data-retention#feature-eligibility).

* **Flagged content and legal holds:** See [Retention regardless of arrangement](https://platform.claude.com/docs/en/manage-claude/api-and-data-retention#retention-regardless-of-arrangement).

### PHI handling guidelines

Protected health information (PHI) includes any individually identifiable health information. In the context of the Claude API, PHI typically appears in message content (prompts and Claude’s responses), attached files (images, PDFs), and file names or metadata associated with message content. The following fields are not expected to contain PHI under the BAA: workspace names, user information (name, email, phone number), billing data, and support tickets.

When using [structured outputs](https://platform.claude.com/docs/en/build-with-claude/structured-outputs) or tools with `strict: true`, the API compiles JSON schemas into grammars that are cached separately from message content. These cached schemas do not receive the same PHI protections as prompts and responses. **Do not include PHI in JSON schema definitions.** This restriction applies to schema property names, `enum` values, `const` values, and `pattern` regular expressions. Patient-specific information should appear only in message content, where it is protected under HIPAA safeguards.

### Getting started with HIPAA readiness

There are two ways to set up HIPAA-ready API access. Eligible organizations can enable it directly in the Claude Console with Anthropic’s standard BAA; organizations that require a negotiated BAA should work with their account team.

An organization can’t turn on HIPAA readiness either way if Anthropic has a [record that it doesn’t process PHI](https://platform.claude.com/docs/en/manage-claude/enterprise-frontier-safeguards/setup-console#phi). Anthropic adds the record when your company makes that confirmation to get EFS for the organization.

<Warning>
  HIPAA readiness is enforced at the organization level. If you need both HIPAA-ready and general-purpose API access, use separate organizations for each.
</Warning>

#### Enable in the Console (standard BAA)

The self-serve HIPAA configuration isn’t available to an organization with a ZDR arrangement. For how the BAA applies to an organization with ZDR, see the [HIPAA Implementation Guide](https://trust.anthropic.com/resources).

For more requirements on cloud platforms, see [HIPAA readiness on Claude Models on Google Cloud (Anthropic managed)](https://platform.claude.com/docs/en/build-with-claude/claude-models-on-google-cloud/anthropic-managed#hipaa-readiness) or [HIPAA readiness on Claude Platform on AWS](https://platform.claude.com/docs/en/build-with-claude/claude-platform-on-aws#hipaa-readiness).

<Steps>
  <Step title="Open your organization’s HIPAA settings">
    In the Claude Console, go to the [Data privacy](https://platform.claude.com/data-controls/privacy) page (`platform.claude.com/data-controls/privacy`). Organization admins with the HIPAA management permission see a **HIPAA compliance** card there. If the address opens a different page, the card is on that page. If that page has a dropdown menu at the top and you don’t see the card, select **Organization** from it. If your organization is eligible but you can’t open the page or find the option, ask an organization admin to complete these steps.
  </Step>

  <Step title="Review and execute the BAA">
    <Warning>
      After you enable HIPAA readiness for your organization, the configuration is permanent. An administrator can’t disable it.
    </Warning>

    Download the Business Associate Agreement and the HIPAA Implementation Guide, then accept the agreement as an authorized legal representative of your organization. Each step becomes available after you download the prior document, and your enablement is bound to the exact BAA version you downloaded.
  </Step>

  <Step title="Wait for HIPAA readiness to apply">
    HIPAA readiness controls can take up to an hour to apply after you accept the agreement.
  </Step>
</Steps>

#### Get help enabling in the Console

If you’re an organization admin, what to do depends on the **HIPAA compliance** card:

* If the **Enable** button is disabled, contact [Anthropic support](https://support.claude.com) or your account team.
* If your company confirmed that the organization doesn’t process PHI, the Claude Console hides the card. Use a separate organization for workloads that process PHI.
* If you can’t see the card for another reason, contact the [Anthropic sales team](https://claude.com/contact-sales). Anthropic executes the BAA and enables HIPAA readiness for your organization.

#### Contact sales (custom BAA)

If your organization requires a negotiated or custom BAA, contact the [Anthropic sales team](https://claude.com/contact-sales). Anthropic executes the BAA and enables HIPAA readiness for your organization.

#### Build with eligible features

Your signed BAA is the official source of truth for which features are covered. Whichever path you use, check your BAA and these sources before you send PHI through a feature:

* The [HIPAA Implementation Guide](https://trust.anthropic.com/resources), which shows what features are covered and gives detailed configuration and compliance requirements
* The [feature eligibility table](https://platform.claude.com/docs/en/manage-claude/api-and-data-retention#feature-eligibility), which shows whether each feature in it is eligible for HIPAA readiness

Also, review the [PHI handling guidelines](https://platform.claude.com/docs/en/manage-claude/api-and-data-retention#phi-handling-guidelines) for features that restrict where PHI can appear.

### HIPAA error handling

For a HIPAA-enabled organization, a `400` error with a message like the following means the request includes features that aren’t eligible under HIPAA readiness:

```json wrap
{
  "type": "error",
  "error": {
    "type": "invalid_request_error",
    "message": "The requested features are not available for HIPAA-configured organizations: code_execution."
  }
}
```

The message names the features that the API refused. Remove them from the request and retry. If a workload that doesn’t require HIPAA readiness needs those features, use a separate organization for it.

A request that succeeds isn’t proof of coverage, so don’t rely on this error to catch features that aren’t covered. To check what your BAA covers before you send PHI, see [Build with eligible features](https://platform.claude.com/docs/en/manage-claude/api-and-data-retention#build-with-eligible-features).

## Model-specific data retention requirements

Covered Models require 30-day data retention unless your organization qualifies to use them with zero data retention. See the [Covered Models support article](https://support.claude.com/en/articles/15425695). The following models are designated Covered Models:

* Claude Fable 5.2, Claude Fable 5.1, and Claude Fable 5
* Claude Mythos 5.2, Claude Mythos 5.1, and Claude Mythos 5
* Claude Opus 5.6

You can use a Covered Model in the following ways:

* **With 30-day retention:** If your organization has a Legacy ZDR arrangement, [enable retention for a workspace](https://platform.claude.com/docs/en/manage-claude/api-and-data-retention#enable-30-day-retention-for-a-workspace).

* **Under EFS ZDR:** Set up [Enterprise Frontier Safeguards](https://platform.claude.com/docs/en/manage-claude/enterprise-frontier-safeguards/overview) if your organization qualifies for it. Don’t send protected health information (PHI) to a workspace that uses EFS.

* **Under Legacy ZDR:** The rule depends on the model:

  * The listed Claude Fable and Claude Mythos models are not available unless expressly authorized by Anthropic.
  * For Claude Opus 5.6, [check whether your organization is eligible](https://platform.claude.com/docs/en/manage-claude/api-and-data-retention#legacy-zdr-eligibility).

A Claude API organization with standard data retention already meets the 30-day requirement.

On the Claude API, if your data retention configuration doesn’t meet a Covered Model’s requirement, requests to that model return a 400 `invalid_request_error`:

```json
{
  "type": "error",
  "error": {
    "type": "invalid_request_error",
    "message": "In order to access this model, your organization or workspace must have data retention enabled."
  }
}
```

For Claude Mythos models, the error is a 404 `not_found_error` instead. A 404 can also mean that you don’t have access to the model, so ask your account team to confirm your access before you turn on retention.

The 30-day data retention requirement applies wherever Covered Models are offered. On the Claude API (including Claude Platform on AWS), Anthropic handles retained data. On Amazon Bedrock and Google Cloud’s Agent Platform, retained data stays within your cloud provider’s environment; review each platform’s documentation for enablement steps.

An organization that already has Legacy ZDR can [apply for a data retention exemption](https://platform.claude.com/docs/en/manage-claude/enterprise-frontier-safeguards/apply) to use supported Covered Models under it for internal use. The application covers the Claude API, Claude Platform on AWS, and Claude Models on Google Cloud (Anthropic managed).

### Enable 30-day retention for a workspace

Organizations with a Legacy ZDR arrangement can use [Covered Models](https://platform.claude.com/docs/en/manage-claude/api-and-data-retention#model-specific-data-retention-requirements) in a workspace by enabling 30-day retention for that workspace. The setting covers the workspace’s requests to every model, not only to Covered Models. Other workspaces in the organization keep Legacy ZDR.

In some organizations, such as those approved for Enterprise Frontier Safeguards, the **Standard data retention** option in these steps is named **Anthropic managed**.

<Steps>
  <Step title="Open the workspace’s data retention settings">
    In the Claude Console, go to the [Data retention](https://platform.claude.com/data-controls/retention) page (`platform.claude.com/data-controls/retention`) and select the workspace from the dropdown menu at the top of the page.

    In the default workspace, 30-day retention can also cover [requests from people who didn’t choose a workspace](https://platform.claude.com/docs/en/manage-claude/api-and-data-retention#retention-in-the-default-workspace).
  </Step>

  <Step title="Turn on 30-day data retention">
    <Warning>
      If your [Business Associate Agreement (BAA)](https://support.claude.com/en/articles/15455031) covers protected health information (PHI) only when you use ZDR, don’t send PHI through a workspace with 30-day retention.
    </Warning>

    Select **Standard data retention** (30-day retention) and click **Save**. A confirmation dialog box then asks you to review and accept the terms that apply to data retention for the workspace. Data retention turns on for the workspace only after you accept them.

    To use PHI with a model that requires 30-day retention, contact [Anthropic support](https://support.claude.com) or your account team about a separate [HIPAA-ready organization](https://platform.claude.com/docs/en/manage-claude/api-and-data-retention#hipaa-readiness). Don’t send PHI until they confirm it’s ready.
  </Step>

  <Step title="Verify">
    Reload the page and confirm that the workspace has **Standard data retention** selected. Requests to Covered Models from this workspace then succeed.
  </Step>
</Steps>

#### Retention in the default workspace

Some apps allow people to sign in with a Claude Console account without choosing a workspace. Their requests then fall back to the [default workspace](https://platform.claude.com/docs/en/manage-claude/workspaces#how-workspaces-work). If you enable 30-day retention there, it covers those requests too. To avoid retaining those requests, enable 30-day retention for a different workspace instead.

If the Claude Console says that the default workspace’s retention is managed at the organization level, use a different workspace.

### Use Claude Opus 5.6 under Legacy ZDR

Not every organization with a Legacy ZDR arrangement is eligible to use Claude Opus 5.6 under it. This section doesn’t apply to [requests that use EFS](https://platform.claude.com/docs/en/manage-claude/enterprise-frontier-safeguards/overview) or to [apps that use App Attest](https://platform.claude.com/docs/en/manage-claude/app-attest#models-and-data-retention).

Follow the first case that describes you:

* **You run a platform that offers Claude to your own customers:** Ask your account team to confirm your eligibility. You must also accept the Platform Zero Data Retention terms, unless terms that you signed earlier cover the model. See [Check which end customers are eligible](https://platform.claude.com/docs/en/manage-claude/user-profiles/check-eligibility). If your account team confirms that you have only [non-promptable offerings](https://platform.claude.com/docs/en/manage-claude/user-profiles/promptable-offerings), you don’t need the Platform Zero Data Retention terms for those offerings.
* **You use Claude through a cloud provider:** Ask your account team whether you can use the model there with zero data retention. Unless Anthropic has confirmed you’re eligible, use the model with 30-day retention. On Amazon Bedrock, [AWS can also confirm your eligibility](https://platform.claude.com/docs/en/build-with-claude/claude-on-amazon-bedrock-legacy#data-retention). If your Anthropic account team confirms you’re eligible, you don’t need to sign additional terms with Anthropic for your own internal use or for [non-promptable offerings](https://platform.claude.com/docs/en/manage-claude/user-profiles/promptable-offerings). For promptable offerings, you must first accept the Platform Zero Data Retention terms, unless terms you already signed cover the model.
* **You have an Anthropic account team:** Ask them to confirm your eligibility. You can use the model under Legacy ZDR for your own internal use and for [non-promptable offerings](https://platform.claude.com/docs/en/manage-claude/user-profiles/promptable-offerings) once they confirm you’re eligible. You don’t need to sign additional terms for these uses. For promptable offerings, you must first accept the Platform Zero Data Retention terms, unless terms you already signed cover the model.
* **You have no account team:** Unless you already qualify for Enterprise Frontier Safeguards, [apply in the Verification Portal](https://platform.claude.com/docs/en/manage-claude/enterprise-frontier-safeguards/apply). Not every applicant is approved. If you need to apply, your existing arrangement covers the model only after Anthropic approves your application.

Your eligibility might not extend to requests that you make under the Cyber Verification Program. See the [program’s rules for Legacy ZDR](https://platform.claude.com/docs/en/manage-claude/enterprise-frontier-safeguards/cyber-verification-program#legacy-zdr).

## Feature eligibility

The following tables list which Claude API features are eligible for Legacy ZDR, [Enterprise Frontier Safeguards ZDR (EFS ZDR)](https://platform.claude.com/docs/en/manage-claude/enterprise-frontier-safeguards/overview), and HIPAA readiness arrangements. They split the features as the [Features overview](https://platform.claude.com/docs/en/build-with-claude/overview) does.

Each eligibility column uses three values:

* **Yes:** The feature is fully eligible under the arrangement. For Legacy ZDR, “Yes” applies to a [Covered Model](https://platform.claude.com/docs/en/manage-claude/api-and-data-retention#model-specific-data-retention-requirements) only if your organization qualifies to use that model under Legacy ZDR.

* **Yes (qualified):** Your prompts and Claude’s outputs are not stored, but a bounded technical artifact (named in the Details column) is retained briefly for the feature to function. See [How Anthropic approaches data retention](https://platform.claude.com/docs/en/manage-claude/api-and-data-retention#how-anthropic-approaches-data-retention) for the commitments that govern these features.

* **No:** The feature is not eligible. If your organization has HIPAA readiness enabled, don’t send PHI through a feature marked “No” for HIPAA. The following rules apply unless the Details column says otherwise:

  * Under HIPAA readiness, don’t rely on the API to block the feature. If a request returns a `400` error, see [HIPAA error handling](https://platform.claude.com/docs/en/manage-claude/api-and-data-retention#hipaa-error-handling).
  * Under Legacy ZDR and EFS ZDR, don’t rely on the API to block the feature. Any data that the feature handles falls outside your arrangement and follows the feature’s documented retention policy.

For EFS ZDR, the tables cover `api.anthropic.com` only. Under EFS ZDR, “not stored” means not stored by Anthropic: [Sealed Safety Data](https://platform.claude.com/docs/en/manage-claude/enterprise-frontier-safeguards/customer-owned-storage#what-is-stored) goes to your own storage. EFS ZDR applies once your setup takes effect. See [How long changes take](https://platform.claude.com/docs/en/manage-claude/enterprise-frontier-safeguards/faq#how-long-changes-take).

ZDR eligibility is not the same as coverage under your BAA. For example, the web fetch tool is marked “Yes” for ZDR and “No” for HIPAA, and the [HIPAA Implementation Guide](https://trust.anthropic.com/resources) marks it as not covered. A ZDR arrangement doesn’t block such a feature, so a request that succeeds isn’t proof of coverage. Before you send PHI through a feature, check the guide, not only these tables, for what your BAA covers.

### Platform features

This section lists features that relate to both the [Messages API](https://platform.claude.com/docs/en/build-with-claude/working-with-messages) and [Claude Managed Agents](https://platform.claude.com/docs/en/managed-agents/overview). Some are available in only one of them. This table gives each feature’s eligibility in the Messages API. In Claude Managed Agents, no feature is eligible for Legacy ZDR or HIPAA readiness, except for self-hosted Managed Agents under Legacy ZDR. See the Claude Managed Agents row under [Managed Agents features](https://platform.claude.com/docs/en/manage-claude/api-and-data-retention#managed-agents-features).

| Feature | Endpoint | ZDR eligible (Legacy and EFS) | HIPAA eligible | Details |
| :---- | :---- | :---- | :---- | :---- |
| [Advisor tool](https://platform.claude.com/docs/en/agents-and-tools/tool-use/advisor-tool) | `/v1/messages` with `advisor` tool | Yes | No | Advisor model output is returned in the API response; nothing is stored server-side after the response. |
| [Agent Skills](https://platform.claude.com/docs/en/agents-and-tools/agent-skills/overview) | `/v1/skills`, `/v1/messages` with `skills` | No | No | Skill data retained according to standard policy. [Learn more](https://platform.claude.com/docs/en/agents-and-tools/agent-skills/overview#data-retention) |
| [Batch processing](https://platform.claude.com/docs/en/build-with-claude/batch-processing) | `/v1/messages/batches` | No | No | 29-day retention; async storage required. [Learn more](https://platform.claude.com/docs/en/build-with-claude/batch-processing#data-retention) Under EFS ZDR or with Anthropic Human Review off, the Batch API refuses new batches for some organizations. [Learn more](https://platform.claude.com/docs/en/manage-claude/enterprise-frontier-safeguards/human-review-and-access-transparency#turn-off-anthropic-human-review) |
| [Browser use tool](https://platform.claude.com/docs/en/agents-and-tools/tool-use/browser-use-tool) | `/v1/messages` with `browser` toolset | Yes | No | Client-side tool. Anthropic does not run browser actions or retain page content beyond standard API handling. [Learn more](https://platform.claude.com/docs/en/agents-and-tools/tool-use/browser-use-tool#data-retention) Not covered under HIPAA readiness; requests that include the browser use tool are not blocked. |
| [Citations](https://platform.claude.com/docs/en/build-with-claude/citations) | `/v1/messages` | Yes | Yes |  |
| [Computer use tool](https://platform.claude.com/docs/en/agents-and-tools/tool-use/computer-use-tool) | `/v1/messages` with `computer` toolset or tool | Yes | Yes | Client-side tool where screenshots and files are captured and stored in your environment, not by Anthropic. [Learn more](https://platform.claude.com/docs/en/agents-and-tools/tool-use/computer-use-tool#data-retention) |
| [Data residency](https://platform.claude.com/docs/en/manage-claude/data-residency) | `/v1/messages` with `inference_geo` | Yes | Yes |  |
| [Effort](https://platform.claude.com/docs/en/build-with-claude/effort) | `/v1/messages` with `effort` | Yes | Yes |  |
| [Fast mode](https://platform.claude.com/docs/en/build-with-claude/fast-mode) | `/v1/messages` with `speed: "fast"` | Yes | Yes | Same Messages API endpoint with faster inference. ZDR applies regardless of speed setting. |
| [Files API](https://platform.claude.com/docs/en/build-with-claude/files) | `/v1/files` | No | No | Files retained until explicitly deleted or they reach their configured expiration. [Learn more](https://platform.claude.com/docs/en/build-with-claude/files#data-retention) |
| [MCP connector](https://platform.claude.com/docs/en/agents-and-tools/mcp-connector) | `/v1/messages` with `mcp_servers` | No | No | Data retained according to standard policy. [Learn more](https://platform.claude.com/docs/en/agents-and-tools/mcp-connector#data-retention) |
| [MCP tunnels](https://platform.claude.com/docs/en/agents-and-tools/mcp-tunnels/claude-platform/overview) | `/v1/tunnels` | No | No | Research preview. The Security model section of the MCP tunnels on Claude Platform page describes the data-flow boundary and subprocessor details. |
| [Mid-conversation system messages](https://platform.claude.com/docs/en/build-with-claude/mid-conversation-system-messages) | `/v1/messages` with `role: "system"` messages | Yes | Yes | Request-shape capability of the Messages API; mid-conversation system messages flow through the standard inference path and nothing is stored server-side after the response. |
| [PDF support](https://platform.claude.com/docs/en/build-with-claude/pdf-support) | `/v1/messages` | Yes | Yes | HIPAA eligibility applies to PDFs sent inline through the Messages API, not through the Files API. |
| [Programmatic tool calling](https://platform.claude.com/docs/en/agents-and-tools/tool-use/programmatic-tool-calling) | `/v1/messages` with `code_execution` tool | No | No | Built on code execution containers; data retained up to 30 days. [Learn more](https://platform.claude.com/docs/en/agents-and-tools/tool-use/programmatic-tool-calling#data-retention) |
| [Prompt caching](https://platform.claude.com/docs/en/build-with-claude/prompt-caching) | `/v1/messages` | Yes | Yes | Your prompts and Claude’s outputs are not stored. KV cache representations and cryptographic hashes are held in memory for the cache TTL and promptly deleted after expiry. [Learn more](https://platform.claude.com/docs/en/build-with-claude/prompt-caching#data-retention) |
| ↳ [Cache diagnostics](https://platform.claude.com/docs/en/build-with-claude/cache-diagnostics) | `/v1/messages` with `diagnostics` | Yes (qualified) | No | Your prompts and Claude’s outputs are not stored. A fingerprint of cryptographic hashes and token-count estimates is retained briefly to allow comparison against the next request. [Learn more](https://platform.claude.com/docs/en/build-with-claude/cache-diagnostics#data-retention) |
| [Search results](https://platform.claude.com/docs/en/build-with-claude/search-results) | `/v1/messages` with `search_results` source | Yes | Yes |  |
| [Structured outputs](https://platform.claude.com/docs/en/build-with-claude/structured-outputs) | `/v1/messages` | Yes (qualified) | Yes | Your prompts and Claude’s outputs are not stored. Only the JSON schema is cached, for up to 24 hours since last use. This also covers strict tool use (`strict: true` on tools), which uses the same grammar pipeline. [Learn more](https://platform.claude.com/docs/en/build-with-claude/structured-outputs#data-retention) Under EFS ZDR, a customer-managed key turns off structured outputs with Claude Fable and Claude Mythos models. [Learn more](https://platform.claude.com/docs/en/manage-claude/cmek-coverage-claude-platform#turned-off-or-changed) PHI must not be included in JSON schema definitions; see PHI handling guidelines. [Learn more](https://platform.claude.com/docs/en/manage-claude/api-and-data-retention#phi-handling-guidelines) |
| [Thinking](https://platform.claude.com/docs/en/build-with-claude/thinking) | `/v1/messages` with `thinking` | Yes | Yes | Thinking titles aren’t HIPAA eligible. A request from a HIPAA-enabled organization that sends the `thinking-display-titles-2026-12-01` beta header returns a 400 error. |
| ↳ [Adaptive thinking](https://platform.claude.com/docs/en/build-with-claude/thinking/adaptive) | `/v1/messages` | Yes | Yes |  |
| ↳ [Thinking titles](https://platform.claude.com/docs/en/build-with-claude/thinking/titles) | `/v1/messages` with `display: "titles"` | Yes | No | A request from a HIPAA-enabled organization that sends the beta header returns a 400 error. |
| [Threshold compaction](https://platform.claude.com/docs/en/build-with-claude/compaction-threshold) | `/v1/messages` with `context_management` | Yes | No | Server-side compaction results are returned and round-tripped statelessly through the API response. |
| [Token counting](https://platform.claude.com/docs/en/build-with-claude/token-counting) | `/v1/messages/count_tokens` | Yes | Yes | Count tokens before sending requests. |
| [Tool search tool](https://platform.claude.com/docs/en/agents-and-tools/tool-use/tool-search-tool) | `/v1/messages` with `tool_search` tool | Yes | No | Server-side tool run by Anthropic; the tool definitions in the request are searched in memory per call and nothing is stored after the response. |
| [Web fetch tool](https://platform.claude.com/docs/en/agents-and-tools/tool-use/web-fetch-tool) | `/v1/messages` with `web_fetch` tool | Yes | No | `web_fetch_20260209` and later versions are not eligible for Legacy ZDR or EFS ZDR by default because they use dynamic filtering. To turn off dynamic filtering, set `"allowed_callers": ["direct"]` on the tool. Fetched web content returned in the API response. Website publishers might retain request data (such as fetched URLs and request metadata) according to their own policies. [Learn more](https://platform.claude.com/docs/en/agents-and-tools/tool-use/server-tools#zdr-and-allowed-callers) |
| ↳ [Dynamic filtering](https://platform.claude.com/docs/en/agents-and-tools/tool-use/web-fetch-tool#dynamic-filtering) | `/v1/messages` with `web_fetch_20260209` or later | No | No | Relies on code execution. [Learn more](https://platform.claude.com/docs/en/agents-and-tools/tool-use/code-execution-tool#data-retention) |
| [Web search tool](https://platform.claude.com/docs/en/agents-and-tools/tool-use/web-search-tool) | `/v1/messages` with `web_search` tool | Yes | Yes | `web_search_20260209` and later versions are not eligible for Legacy ZDR, EFS ZDR, or HIPAA readiness by default because they use dynamic filtering. To turn off dynamic filtering, set `"allowed_callers": ["direct"]` on the tool. Real-time web search results returned in the API response. [Learn more](https://platform.claude.com/docs/en/agents-and-tools/tool-use/server-tools#zdr-and-allowed-callers) |
| ↳ [Dynamic filtering](https://platform.claude.com/docs/en/agents-and-tools/tool-use/web-search-tool#dynamic-filtering) | `/v1/messages` with `web_search_20260209` or later | No | No | Relies on code execution. [Learn more](https://platform.claude.com/docs/en/agents-and-tools/tool-use/code-execution-tool#data-retention) |

### Messages API features

| Feature | Endpoint | ZDR eligible (Legacy and EFS) | HIPAA eligible | Details |
| :---- | :---- | :---- | :---- | :---- |
| [Async tools](https://platform.claude.com/docs/en/agents-and-tools/tool-use/async-tools) | `/v1/messages` with the wait tool or `status: "running"` tool results | Yes | No | Without a message thread, async tools add no storage of their own. On a message thread, which isn’t ZDR eligible, the thread’s own retention applies to the whole conversation, running calls included. |
| [Bash tool](https://platform.claude.com/docs/en/agents-and-tools/tool-use/bash-tool) | `/v1/messages` with `bash` tool | Yes | Yes | Client-side tool run in your environment. |
| [Code execution tool](https://platform.claude.com/docs/en/agents-and-tools/tool-use/code-execution-tool) | `/v1/messages` with `code_execution` tool | No | No | Container data retained up to 30 days. [Learn more](https://platform.claude.com/docs/en/agents-and-tools/tool-use/code-execution-tool#data-retention) |
| [Context editing](https://platform.claude.com/docs/en/build-with-claude/context-editing) | `/v1/messages` with `context_management` | Yes | No | Context edits (tool use clearing and thinking clearing) are applied in real time. |
| [Fine-grained tool streaming](https://platform.claude.com/docs/en/agents-and-tools/tool-use/fine-grained-tool-streaming) | `/v1/messages` | Yes | Yes |  |
| [Memory tool](https://platform.claude.com/docs/en/agents-and-tools/tool-use/memory-tool) | `/v1/messages` with `memory` tool | Yes | Yes | Client-side memory storage where you control data retention. |
| [Message threads](https://platform.claude.com/docs/en/build-with-claude/message-threads) | `/v1/messages` with `thread` | No | No | A thread’s contents (the conversation, system prompt, and tools) are held in memory, encrypted under a server-managed key, never written to durable storage, and deleted no more than 1 hour after the thread’s last use. Using this feature does not affect your use of other ZDR eligible features. [Learn more](https://platform.claude.com/docs/en/build-with-claude/message-threads#data-retention) Under Legacy ZDR and EFS ZDR, the API blocks some requests that include `thread` and returns a `400` `thread_unsupported_request` error. Send the full conversation without `thread` instead. |
| [Messages API](https://platform.claude.com/docs/en/build-with-claude/working-with-messages) | `/v1/messages` | Yes | Yes | Standard API calls for generating Claude responses. |
| [Text editor tool](https://platform.claude.com/docs/en/agents-and-tools/tool-use/text-editor-tool) | `/v1/messages` with `text_editor` tool | Yes | Yes | Client-side tool run in your environment. |

### Managed Agents features

| Feature | Endpoint | ZDR eligible (Legacy and EFS) | HIPAA eligible | Details |
| :---- | :---- | :---- | :---- | :---- |
| [Claude Managed Agents](https://platform.claude.com/docs/en/managed-agents/overview) | `/v1/agents`, `/v1/sessions`, `/v1/environments` | No | No | Not eligible for ZDR, except for self-hosted Managed Agents under Legacy ZDR. Sessions are stateful resources; transcripts persist until you delete them. [Learn more](https://platform.claude.com/docs/en/managed-agents/self-hosted-data-and-access#how-long-data-is-kept) Under EFS ZDR or with Anthropic Human Review off, Anthropic’s Claude Managed Agents service runs sessions only in some workspaces. [Learn more](https://platform.claude.com/docs/en/manage-claude/enterprise-frontier-safeguards/human-review-and-access-transparency#managed-agents-limits) Not eligible for HIPAA. Applies to all Managed Agents sub-features. |

### Other features

| Feature | Endpoint | ZDR eligible (Legacy and EFS) | HIPAA eligible | Details |
| ----- | ----- | ----- | ----- | ----- |
| [1M token context window](https://platform.claude.com/docs/en/build-with-claude/context-windows) | `/v1/messages` | Yes | Yes |  |
| [OpenTelemetry export](https://platform.claude.com/docs/en/manage-claude/opentelemetry) | `/v1/messages` | Yes | No | Spans have the same ZDR eligibility as the feature that produces them. HIPAA organizations can export metadata. SDK spans go directly from your environment to your exporter. After delivery, the data is held by the service that you chose, outside Anthropic, under that service’s retention and access controls. |
| [User profiles](https://platform.claude.com/docs/en/manage-claude/user-profiles) | `/v1/user_profiles` | No | No | Profiles are metadata about your end customers and don’t contain prompts or outputs. The profile data you send is retained according to standard policy until you delete the profile. HIPAA-enabled organizations can use user profiles, but the user profiles API is not a HIPAA-eligible service and PHI must not be included in the profile data you send. See [What a profile contains and how Anthropic uses it](https://platform.claude.com/docs/en/manage-claude/user-profiles#what-a-profile-contains-and-how-anthropic-uses-it). |

## Retention regardless of arrangement

Even with ZDR or HIPAA arrangements in place, Anthropic may retain data where required by law or where it has been flagged by Anthropic’s automated trust and safety systems. As a result, if a chat or session is flagged, Anthropic may retain inputs and outputs for up to 2 years.

## Frequently asked questions

<AccordionGroup>
  <Accordion title="How do I know if my organization has Legacy ZDR arrangements?">
    Check your contract terms or contact your Anthropic account representative to confirm whether your organization has Legacy ZDR arrangements in place.
  </Accordion>

  <Accordion title="Can I use ZDR-eligible (qualified) features under my Legacy ZDR arrangement?">
    Yes. These features retain a minimal, documented set of technical data, not your prompts or Claude’s outputs. See the [feature eligibility table](https://platform.claude.com/docs/en/manage-claude/api-and-data-retention#feature-eligibility) legend for what “Yes (qualified)” means and [How Anthropic approaches data retention](https://platform.claude.com/docs/en/manage-claude/api-and-data-retention#how-anthropic-approaches-data-retention) for the commitments that govern these features.
  </Accordion>

  <Accordion title="What happens if I use a feature marked &#x22;No&#x22; under Legacy ZDR?">
    Nothing blocks the request unless the [feature eligibility table](https://platform.claude.com/docs/en/manage-claude/api-and-data-retention#feature-eligibility) says otherwise. Features marked “No” for Legacy ZDR are fundamentally stateful: the Batch API stores your jobs, the Files API stores your files, and code execution runs in persistent containers. Data for these features is retained according to the feature’s documented policy. Using them is a choice to step outside your Legacy ZDR arrangement for that specific data.
  </Accordion>

  <Accordion title="Can I request deletion of data from features that are not ZDR-eligible?">
    Contact your Anthropic account representative to discuss deletion options for non-ZDR features.
  </Accordion>

  <Accordion title="How does HIPAA readiness differ from ZDR?">
    ZDR prevents customer prompts and responses from being stored at rest after the API response is returned, except where needed to comply with law or combat misuse. Under [HIPAA readiness](https://platform.claude.com/docs/en/manage-claude/api-and-data-retention#hipaa-readiness), data can be retained with safeguards that protect PHI. The two arrangements cover different feature sets. See the [feature eligibility table](https://platform.claude.com/docs/en/manage-claude/api-and-data-retention#feature-eligibility).
  </Accordion>

  <Accordion title="Do I still need ZDR if I have HIPAA readiness?">
    No. HIPAA-ready API access is designed as an alternative to ZDR for organizations handling PHI. With HIPAA readiness enabled, you get access to supported API features while maintaining the privacy and security protections that HIPAA requires.
  </Accordion>

  <Accordion title="What happens if I use a non-eligible feature under HIPAA?">
    The feature remains outside HIPAA readiness, even if the request succeeds, so don’t send PHI through it. If the request returns a `400` error, see [HIPAA error handling](https://platform.claude.com/docs/en/manage-claude/api-and-data-retention#hipaa-error-handling).
  </Accordion>

  <Accordion title="Can I use the same organization for HIPAA and non-HIPAA workloads?">
    No. HIPAA readiness is enforced at the organization level, so your non-HIPAA workloads might get the `400` error that [HIPAA error handling](https://platform.claude.com/docs/en/manage-claude/api-and-data-retention#hipaa-error-handling) describes. Use a separate organization for workloads that do not require HIPAA readiness.
  </Accordion>

  <Accordion title="How do I request HIPAA-ready API access?">
    Eligible organizations can enable HIPAA readiness directly in the Claude Console: an organization admin reviews and executes Anthropic’s standard BAA on the [Data privacy](https://platform.claude.com/data-controls/privacy) page (`platform.claude.com/data-controls/privacy`). If you can’t open that page or find the option, ask an organization admin to enable HIPAA readiness for you. For the steps, see [Getting started with HIPAA readiness](https://platform.claude.com/docs/en/manage-claude/api-and-data-retention#getting-started-with-hipaa-readiness). If your organization requires a negotiated BAA, contact the [Anthropic sales team](https://claude.com/contact-sales). If an organization admin can’t enable HIPAA readiness in the Console, see [Get help enabling in the Console](https://platform.claude.com/docs/en/manage-claude/api-and-data-retention#get-help-enabling-in-the-console).
  </Accordion>

  <Accordion title="Does this apply to Amazon Bedrock or Google Cloud?">
    It depends on who the data processor is:

    * **[Claude Models on Google Cloud (Anthropic managed)](https://platform.claude.com/docs/en/build-with-claude/claude-models-on-google-cloud/anthropic-managed):** Anthropic is the data processor, and the data retention policy is the same as for the first-party Claude API. ZDR is available on request. HIPAA readiness is also available. For its requirements, see [HIPAA readiness on Claude Models on Google Cloud (Anthropic managed)](https://platform.claude.com/docs/en/build-with-claude/claude-models-on-google-cloud/anthropic-managed#hipaa-readiness).
    * **Claude Models on Google Cloud (Google managed) and Amazon Bedrock:** The cloud provider is the data processor. Refer to those platforms’ data retention and compliance policies for their equivalent controls.
  </Accordion>

  <Accordion title="Is Claude Platform on AWS eligible for ZDR or HIPAA readiness?">
    Claude Platform on AWS follows the same data retention policy as the first-party Claude API. ZDR is available on request; contact your Anthropic account representative to enable it. HIPAA readiness is also available. For its requirements, see [HIPAA readiness on Claude Platform on AWS](https://platform.claude.com/docs/en/build-with-claude/claude-platform-on-aws#hipaa-readiness).
  </Accordion>

  <Accordion title="Is Claude Code eligible for ZDR?">
    Claude Code is eligible for ZDR under two separate offerings:

    * **API keys:** Claude Code used with pay-as-you-go API keys from a Commercial organization is covered when that organization has a Legacy ZDR arrangement for the Claude API, which this page describes.
    * **Claude Enterprise:** Claude Code used through Claude Enterprise is covered by a separate offering, ZDR for Claude Code on Claude Enterprise, when Anthropic has enabled it for the organization.

    ZDR is enabled on a per-organization basis. Each new organization requires ZDR to be enabled separately by your account team. ZDR does not automatically apply to new organizations created under the same account.

    Additionally, if you have metrics logging enabled in Claude Code, productivity data (such as usage statistics) is exempted from ZDR and may be retained.

    For full details on ZDR for Claude Code on Claude Enterprise, including disabled features and how to request enablement, see the [Claude Code ZDR documentation](https://code.claude.com/docs/en/zero-data-retention). That documentation applies to Claude Enterprise organizations only and does not describe the Legacy ZDR arrangement for the Claude API.
  </Accordion>

  <Accordion title="Does Claude for Excel support ZDR?">
    No, Claude for Excel is not currently ZDR-eligible.
  </Accordion>

  <Accordion title="How do I request ZDR?">
    On the Claude API, contact the [Anthropic sales team](https://claude.com/contact-sales). For other platforms, see [Legacy zero data retention (Legacy ZDR)](https://platform.claude.com/docs/en/manage-claude/api-and-data-retention#zero-data-retention-zdr-scope).
  </Accordion>
</AccordionGroup>

## Related resources

* [Privacy Policy](https://www.anthropic.com/legal/privacy)
* [Enterprise Frontier Safeguards](https://platform.claude.com/docs/en/manage-claude/enterprise-frontier-safeguards/overview)
* [Structured outputs](https://platform.claude.com/docs/en/build-with-claude/structured-outputs)
* [Prompt caching](https://platform.claude.com/docs/en/build-with-claude/prompt-caching)
* [Batch processing](https://platform.claude.com/docs/en/build-with-claude/batch-processing)
* [Files API reference](https://platform.claude.com/docs/en/api/files/upload)
* [Trust Center](https://trust.anthropic.com/resources)