---
title: Data handling on Claude in Microsoft Foundry
url: https://platform.claude.com/docs/en/manage-claude/microsoft-foundry-data-handling
description: Data use terms, account identifiers, retention settings, legacy zero data retention, and HIPAA readiness for calls to Claude through Microsoft Foundry.
---

This page covers calls to Claude through [Microsoft Foundry](https://platform.claude.com/docs/en/build-with-claude/claude-in-microsoft-foundry), under both hosting options: Hosted on Azure and Hosted on Anthropic. For where inference runs under each one, and where Hosted on Azure stores data, see [Hosting options for Claude in Microsoft Foundry](https://platform.claude.com/docs/en/build-with-claude/claude-in-microsoft-foundry#hosting-options).

For the data handling arrangements that Anthropic offers, such as legacy zero data retention (Legacy ZDR), and the features each one covers, see [API and data retention](https://platform.claude.com/docs/en/manage-claude/api-and-data-retention).

## Data use terms

Anthropic’s [data use terms](https://www.anthropic.com/legal) apply to these calls, and Microsoft’s terms also apply to your use of Foundry.

For Anthropic’s data use terms, see the [Commercial Terms of Service](https://www.anthropic.com/legal/commercial-terms) and the [Data Processing Addendum](https://www.anthropic.com/legal/data-processing-addendum). If you negotiated an agreement with Anthropic that covers Foundry, see that agreement instead.

## Account identifiers

On each Microsoft Foundry call, Anthropic receives identifiers for your Azure account from Microsoft. They include the tenant, subscription, and Foundry resource that the call went to.

## Retention settings

For each Azure subscription, Anthropic configures what it retains from these calls. To ask about a subscription’s retention settings, contact either your Anthropic account team or your Microsoft seller.

If you also have a Claude Console organization, its data retention settings, including any kind of ZDR, don’t apply to these calls.

For what Anthropic can retain under any arrangement, see [Retention regardless of arrangement](https://platform.claude.com/docs/en/manage-claude/api-and-data-retention#retention-regardless-of-arrangement).

## Legacy zero data retention

On Foundry, [Legacy ZDR](https://platform.claude.com/docs/en/manage-claude/api-and-data-retention#zero-data-retention-zdr-scope) is available under both hosting options to eligible customers, on request and subject to Anthropic’s approval. To request it, contact either your Anthropic account team or your Microsoft seller. Here’s how Legacy ZDR applies to these calls:

* **Where it’s enabled:** On Foundry, Legacy ZDR is off unless Anthropic has enabled it for your Azure subscription. ZDR on a Claude Console organization or on another Azure subscription doesn’t carry over.
* **What it covers:** Legacy ZDR covers the features that the [feature eligibility table](https://platform.claude.com/docs/en/manage-claude/api-and-data-retention#feature-eligibility) marks as eligible. To check which of them Microsoft Foundry offers, see [Feature support on Claude in Microsoft Foundry](https://platform.claude.com/docs/en/build-with-claude/claude-in-microsoft-foundry#feature-support). For exclusions, see [What Legacy ZDR does not cover](https://platform.claude.com/docs/en/manage-claude/api-and-data-retention#what-zdr-does-not-cover).
* **[Self-hosted Claude Managed Agents](https://platform.claude.com/docs/en/managed-agents/self-hosted):** If Legacy ZDR is enabled for the subscription that holds your Foundry resource, it covers your server’s model calls in the same way as other Foundry calls.
* **[Covered Models](https://platform.claude.com/docs/en/manage-claude/api-and-data-retention#model-specific-data-retention-requirements):** These models require 30-day data retention unless you qualify to use them with zero data retention. Even if your subscription has Legacy ZDR, ask your Anthropic account team whether you qualify. To use these models on Foundry with 30-day retention, follow the [Data retention practices for Covered Models](https://support.claude.com/en/articles/15425996-data-retention-practices-for-covered-models) support article, not the [Claude Console steps](https://platform.claude.com/docs/en/manage-claude/api-and-data-retention#enable-30-day-retention-for-a-workspace).

## HIPAA readiness

If your organization handles protected health information (PHI), [HIPAA readiness](https://platform.claude.com/docs/en/manage-claude/api-and-data-retention#hipaa-readiness) is the arrangement to use. You don’t also need Legacy ZDR.

Claude in Microsoft Foundry is an eligible service for HIPAA readiness if you have the following:

* A Business Associate Agreement (BAA) with Anthropic
* The HIPAA configuration enabled on the Azure subscription
* For deployments hosted on Azure, a BAA with Microsoft

Request the HIPAA configuration through your Anthropic account team. For requirements and covered features, see the [HIPAA Implementation Guide](https://trust.anthropic.com/resources).

HIPAA readiness doesn’t cover Claude Code through Microsoft Foundry, so keep PHI out of those sessions. Before you send PHI, check [What HIPAA readiness does not cover](https://platform.claude.com/docs/en/manage-claude/api-and-data-retention#what-hipaa-readiness-does-not-cover) for other exclusions.
