---
title: Data residency
url: https://platform.claude.com/docs/en/manage-claude/data-residency
description: Manage where model inference runs and where data is stored with geographic controls.
featureMetadata:
  status: stable
  zdr:
    eligibility: eligible
    note: Restrictions apply to [Covered Models](https://platform.claude.com/docs/en/manage-claude/api-and-data-retention#model-specific-data-retention-requirements).
  supportedModels:
    - claude-fable-5-2
    - claude-mythos-5-2
    - claude-fable-5-1
    - claude-mythos-5-1
    - claude-fable-5
    - claude-mythos-5
    - claude-mythos-preview
    - claude-opus-5-6
    - claude-opus-5-5
    - claude-opus-5
    - claude-sonnet-5-6
    - claude-sonnet-5-5
    - claude-sonnet-5
    - claude-haiku-5-5
    - claude-opus-4-8
    - claude-opus-4-7
    - claude-opus-4-6
    - claude-sonnet-4-6
  supportedPlatforms:
    Claude API: stable
    Claude Platform on AWS:
      availability: stable
      note: Workspace geo is not configurable; Managed Agents sessions there run with workspace geo "us".
    Claude Models on Google Cloud (Anthropic managed):
      availability: stable
      note: Workspace geo and the workspace's inference geo settings are not configurable.
---

**API support**: Usage differs by product.

* **Messages API**: Set `inference_geo` on each request, or set a default for the workspace.
* **Managed Agents**: Pin `inference_geo` in the agent’s model configuration; override it at session creation.

Data residency controls let you manage where your data is processed and stored. Two independent settings govern this:

* **Inference geo:** Controls where model inference runs, on a per-request basis. Set through the `inference_geo` API parameter or as a workspace default.
* **Workspace geo:** Controls where data is stored at rest and where endpoint processing (such as image transcoding and code execution) occurs. Configured at the workspace level in the [Claude Console](https://platform.claude.com/).

<Note>
  [Claude Managed Agents](https://platform.claude.com/docs/en/managed-agents/overview) supports geographic pinning at the agent level: `inference_geo` on an [agent’s model configuration](https://platform.claude.com/docs/en/managed-agents/agent-setup#pin-the-inference-geo) pins the geography that serves model requests for sessions running that agent, with [per-session overrides](https://platform.claude.com/docs/en/managed-agents/sessions#pin-the-inference-geo-for-a-session) at session create. Agents without a pin follow the workspace’s default inference geo on each request. Managed Agents also respects the Workspace geo configured in Console, and with [self-hosted sandboxes](https://platform.claude.com/docs/en/managed-agents/self-hosted-sandboxes), tool execution and the sandbox filesystem stay on infrastructure you control; the contents of attached [memory stores](https://platform.claude.com/docs/en/managed-agents/self-hosted-sandboxes-memory) remain stored by Anthropic and are copied to your sandbox for the session.
</Note>

## Inference geo

The `inference_geo` parameter controls where model inference runs for a specific API request. Add it to any `POST /v1/messages` call.

| Value | Description |
| ----- | ----- |
| `"global"` | Default. Inference may run in any available geography for optimal performance and availability. |
| `"us"` | Inference runs only in US-based infrastructure. |

### API usage

<CodeGroup>
  ```bash cURL
  curl https://api.anthropic.com/v1/messages \
    -H "x-api-key: $ANTHROPIC_API_KEY" \
    -H "anthropic-version: 2026-10-21" \
    -H "content-type: application/json" \
    -d '{
      "model": "claude-opus-5-6",
      "max_tokens": 1024,
      "inference_geo": "us",
      "messages": [{
        "role": "user",
        "content": "Summarize the key points of this document."
      }]
    }'
  ```

  ```bash CLI
  ant messages create \
    --model claude-opus-5-6 \
    --max-tokens 1024 \
    --inference-geo us \
    --message '{role: user, content: "Summarize the key points of this document."}'
  ```

  ```python Python
  client = anthropic.Anthropic()

  response = client.messages.create(
      model="claude-opus-5-6",
      max_tokens=1024,
      inference_geo="us",
      messages=[
          {"role": "user", "content": "Summarize the key points of this document."}
      ],
  )

  for block in response.content:
      if block.type == "text":
          print(block.text)
  # Check where inference actually ran
  print(f"Inference geo: {response.usage.inference_geo}")
  ```

  ```typescript TypeScript
  const client = new Anthropic();

  const response = await client.messages.create({
    model: "claude-opus-5-6",
    max_tokens: 1024,
    inference_geo: "us",
    messages: [
      {
        role: "user",
        content: "Summarize the key points of this document."
      }
    ]
  });

  const textBlock = response.content.find((block) => block.type === "text");
  console.log(textBlock?.text);
  // Check where inference actually ran
  console.log(`Inference geo: ${response.usage.inference_geo}`);
  ```

  ```csharp C#
  var client = new AnthropicClient();

  var response = await client.Messages.Create(
      new MessageCreateParams
      {
          Model = Model.ClaudeOpus5_6,
          MaxTokens = 1024,
          InferenceGeo = "us",
          Messages =
          [
              new UserMessageParam { Content = "Summarize the key points of this document." },
          ],
      }
  );

  foreach (var block in response.Content)
  {
      if (block.TryPickText(out var textBlock))
      {
          Console.WriteLine(textBlock.Text);
      }
  }

  // Check where inference actually ran
  Console.WriteLine($"Inference geo: {response.Usage.InferenceGeo}");
  ```

  ```go Go
  client := anthropic.NewClient()

  message, err := client.Messages.New(context.Background(), anthropic.MessageNewParams{
  	Model:        anthropic.ModelClaudeOpus5_6,
  	MaxTokens:    1024,
  	InferenceGeo: anthropic.String("us"),
  	Messages: []anthropic.MessageParam{
  		anthropic.NewUserMessage(anthropic.NewTextBlock("Summarize the key points of this document.")),
  	},
  })
  if err != nil {
  	log.Fatal(err)
  }

  for _, block := range message.Content {
  	if textBlock, ok := block.AsAny().(anthropic.TextBlock); ok {
  		fmt.Println(textBlock.Text)
  	}
  }
  // Check where inference actually ran
  fmt.Printf("Inference geo: %s\n", message.Usage.InferenceGeo)
  ```

  ```java Java
  AnthropicClient client = AnthropicOkHttpClient.fromEnv();

  Message response = client.messages().create(
      MessageCreateParams.builder()
          .model(Model.CLAUDE_OPUS_5_6)
          .maxTokens(1024L)
          .inferenceGeo("us")
          .addUserMessage("Summarize the key points of this document.")
          .build());

  response.content().stream()
      .flatMap(block -> block.text().stream())
      .forEach(textBlock -> IO.println(textBlock.text()));
  // Check where inference actually ran
  IO.println("Inference geo: " + response.usage().inferenceGeo().get());
  ```

  ```php PHP
  $client = new Client();

  $response = $client->messages->create(
      model: 'claude-opus-5-6',
      maxTokens: 1024,
      inferenceGeo: 'us',
      messages: [
          ['role' => 'user', 'content' => 'Summarize the key points of this document.'],
      ],
  );

  foreach ($response->content as $block) {
      if ($block->type === 'text') {
          echo $block->text, PHP_EOL;
      }
  }
  // Check where inference actually ran
  echo "Inference geo: {$response->usage->inferenceGeo}\n";
  ```

  ```ruby Ruby
  client = Anthropic::Client.new

  response = client.messages.create(
    model: Anthropic::Model::CLAUDE_OPUS_5_6,
    max_tokens: 1024,
    inference_geo: "us",
    messages: [
      {role: "user", content: "Summarize the key points of this document."}
    ]
  )

  response.content.each do |block|
    puts block.text if block.type == :text
  end
  # Check where inference actually ran
  puts "Inference geo: #{response.usage.inference_geo}"
  ```

  ```rust Rust
  let client = Client::from_env()?;

  let question = MessageParam::user("Summarize the key points of this document.");
  let params = MessageCreateParams::builder()
      .model(Model::ClaudeOpus5_6)
      .max_tokens(1024)
      .messages([question])
      .inference_geo("us")
      .build();
  let response = client.messages().create(params).await?;

  println!("{}", response.text());
  // Check where inference actually ran
  if let Some(geo) = response.usage.inference_geo {
      println!("Inference geo: {geo}");
  }
  ```
</CodeGroup>

### Response

The response `usage` object includes an `inference_geo` field indicating where inference ran:

```json Output
{
  "usage": {
    "input_tokens": 25,
    "output_tokens": 150,
    "inference_geo": "us"
  }
}
```

### Model availability

The `inference_geo` parameter is supported on Claude 4.6 and later models. Requests with `inference_geo` on earlier models return a 400 error.

<Note>
  The `inference_geo` parameter is available on the Claude API (first-party), [Claude Platform on AWS](https://platform.claude.com/docs/en/build-with-claude/claude-platform-on-aws), and [Claude Models on Google Cloud (Anthropic managed)](https://platform.claude.com/docs/en/build-with-claude/claude-models-on-google-cloud/anthropic-managed). On Claude Models on Google Cloud (Google managed) and Amazon Bedrock, the inference region is determined by the endpoint URL or inference profile, so `inference_geo` is not applicable. On [Claude in Microsoft Foundry](https://platform.claude.com/docs/en/build-with-claude/claude-in-microsoft-foundry), `inference_geo` is likewise not applicable: deployments hosted on Azure can instead use the US Data Zone Standard deployment type, which keeps inference within the United States. The `inference_geo` parameter is also not available through the [OpenAI SDK compatibility endpoint](https://platform.claude.com/docs/en/cli-sdks-libraries/libraries/openai-sdk).
</Note>

### Workspace-level restrictions

Workspace settings also support restricting which inference geos are available:

* **`allowed_inference_geos`:** Restricts which geos a workspace can use. If a request specifies an `inference_geo` not in this list, the API returns a 400 error.
* **`default_inference_geo`:** Sets the fallback geo when `inference_geo` is omitted from a request. It must be one of the allowed geos. A request can override it with any other allowed geo.

To change these settings in the Claude Console:

1. Go to the [Data residency](https://platform.claude.com/data-controls/residency) page (`platform.claude.com/data-controls/residency`). If the **Data controls** page opens instead, find its **Data residency** section.
2. Select the workspace from the dropdown menu beside the **Data residency** heading.
3. Under **Inference geo**, select the allowed geos from the **Allowed** dropdown menu and the fallback geo from the **Default** dropdown menu.
4. Click **Save**, then click **Confirm**.

If these menus are missing or disabled, your role might not allow the change. Ask an organization admin to make it.

To set them with the [Admin API](https://platform.claude.com/docs/en/manage-claude/admin-api), put both fields inside the `data_residency` object of a [Create Workspace](https://platform.claude.com/docs/en/api/organization/workspaces/create) or [Update Workspace](https://platform.claude.com/docs/en/api/organization/workspaces/update) request. In an update, a field that you leave out keeps its value.

<Note>
  **Claude Models on Google Cloud (Anthropic managed):** Every workspace allows all inference geos and uses `"global"` as its default inference geo. The Claude Console shows both settings as read-only. For US-only inference, set `inference_geo: "us"` on each request.
</Note>

## Workspace geo

Workspace geo is set when you create a workspace and can’t be changed afterward. Currently, `"us"` is the only available workspace geo.

To set workspace geo, create a new workspace in the [Console](https://platform.claude.com/):

1. Go to [Workspaces in the Claude Console](https://platform.claude.com/settings/workspaces) (`platform.claude.com/settings/workspaces`).
2. Click **Create workspace** to open the [Create workspace](https://platform.claude.com/settings/workspaces/new) page (`platform.claude.com/settings/workspaces/new`) in the Console.
3. Enter a name, confirm the value in the **Workspace geo** field, and click **Create workspace**.

<Note>
  **Claude Platform on AWS:** Workspace geo is not configurable. Claude Managed Agents sessions on this platform run with an effective Workspace geo of `"us"`, which is currently the only available workspace geo. See [Claude Platform on AWS](https://platform.claude.com/docs/en/build-with-claude/claude-platform-on-aws) for data residency considerations specific to that platform.
</Note>

<Note>
  **Claude Models on Google Cloud (Anthropic managed):** Workspace geo is not configurable. Every workspace uses `"us"` as its workspace geo, and the **Workspace geo** field doesn’t appear in the Claude Console.
</Note>

## Pricing

Data residency pricing varies by model generation:

* **Claude 4.6 and later models:** US-only inference (`inference_geo: "us"`) is priced at 1.1x the standard rate across all token pricing categories (input tokens, output tokens, cache writes, and cache reads). On Claude Haiku 5.5, the multiplier also applies to the higher prices for prompts over 100,000 tokens (see [Long context pricing](https://platform.claude.com/docs/en/about-claude/pricing#long-context-pricing)).
* **Global routing (`inference_geo: "global"`):** Standard pricing applies.
* **Older models:** Don’t support `inference_geo` (see [Model availability](https://platform.claude.com/docs/en/manage-claude/data-residency#model-availability)). Standard pricing applies. Requests that include the parameter return a 400 error.

This pricing applies to the Claude API (first-party), Claude Platform on AWS, and Claude Models on Google Cloud (Anthropic managed). On Claude in Microsoft Foundry, the same 1.1x multiplier applies to deployments hosted on Azure that use the US Data Zone Standard deployment type. Partner-operated platforms, Claude Models on Google Cloud (Google managed) and Bedrock, have their own regional pricing. See [Data residency pricing](https://platform.claude.com/docs/en/about-claude/pricing#data-residency-pricing) for details.

The same multiplier applies to [Claude Managed Agents](https://platform.claude.com/docs/en/managed-agents/overview): when an agent’s [model configuration](https://platform.claude.com/docs/en/managed-agents/agent-setup) pins `inference_geo` to `"us"`, model requests in sessions running that agent are priced at 1.1x the standard rate.

<Note>
  If you have a [Priority Tier](https://platform.claude.com/docs/en/api/service-tiers) commitment, the 1.1x multiplier for US-only inference also affects how tokens are counted against your Priority Tier capacity. Each token consumed with `inference_geo: "us"` draws down 1.1 tokens from your committed TPM, consistent with how other pricing multipliers (such as prompt caching) affect burndown rates.
</Note>

## Batch API support

The `inference_geo` parameter is supported on the [Batch API](https://platform.claude.com/docs/en/build-with-claude/batch-processing). Each request in a batch can specify its own `inference_geo` value.

## Migration from legacy opt-outs

If your organization previously opted out of global routing to keep inference in the US, your workspace has been automatically configured with `allowed_inference_geos: ["us"]` and `default_inference_geo: "us"`. No code changes are needed. Your existing data residency requirements continue to be enforced through the new geo controls.

### What changed

The legacy opt-out was an organization-level setting that restricted all requests to US-based infrastructure. The new data residency controls replace this with two mechanisms:

* **Per-request control:** The `inference_geo` parameter lets you specify `"us"` or `"global"` on each API call, giving you request-level flexibility.
* **Workspace controls:** The `default_inference_geo` and `allowed_inference_geos` settings in the Console let you enforce geo policies across all keys in a workspace.

### What happened to your workspace

Your workspace was migrated automatically:

| Legacy setting | New equivalent |
| ----- | ----- |
| Global routing opt-out (US only) | `allowed_inference_geos: ["us"]`, `default_inference_geo: "us"` |

All API requests using keys from your workspace continue to run on US-based infrastructure. No action is needed to maintain your current behavior.

### If you want to use global routing

If your data residency requirements have changed and you want to take advantage of global routing for better performance and availability, update your workspace’s inference geo settings to include `"global"` in the allowed geos and set `default_inference_geo` to `"global"`. See [Workspace-level restrictions](https://platform.claude.com/docs/en/manage-claude/data-residency#workspace-level-restrictions) for details.

### Pricing impact

Legacy models are unaffected by this migration. For current pricing on newer models, see [Pricing](https://platform.claude.com/docs/en/manage-claude/data-residency#pricing).

## Current limitations

* **Shared rate limits:** Rate limits are shared across all geos.
* **Inference geo:** Only `"us"` and `"global"` are available.
* **Workspace geo:** Only `"us"` is currently available. Workspace geo can’t be changed after workspace creation.

## Next steps

<CardGroup>
  <Card title="Data residency pricing" icon="dollar-sign" href="https://platform.claude.com/docs/en/about-claude/pricing#data-residency-pricing">
    View data residency pricing details.
  </Card>

  <Card title="Workspaces" icon="building" href="https://platform.claude.com/docs/en/manage-claude/workspaces">
    Learn about workspace configuration.
  </Card>

  <Card title="Usage and Cost Analytics API" icon="chart" href="https://platform.claude.com/docs/en/manage-claude/usage-cost-analytics-api">
    Track usage and costs by inference geo.
  </Card>
</CardGroup>

## Availability

Data residency is available on select models and eligible for zero data retention and HIPAA readiness.

### API support

* **[Messages API](https://platform.claude.com/docs/en/build-with-claude/working-with-messages)**: Set `inference_geo` on each request, or set a default for the workspace.
* **[Managed Agents](https://platform.claude.com/docs/en/managed-agents/overview)**: Pin `inference_geo` in the agent’s model configuration, and override it per session at session creation. An agent with no pin follows the workspace default.

#### Claude API

| API | Status | Models |
| ----- | ----- | ----- |
| [Messages API](https://platform.claude.com/docs/en/build-with-claude/working-with-messages) | Available | [Claude Fable 5.2](https://platform.claude.com/docs/en/models/fable-5-2/overview), [Claude Mythos 5.2](https://platform.claude.com/docs/en/models/mythos-5-2/overview), [Claude Fable 5.1](https://platform.claude.com/docs/en/models/fable-5-1/overview), [Claude Mythos 5.1](https://platform.claude.com/docs/en/models/mythos-5-1/overview), [Claude Fable 5](https://platform.claude.com/docs/en/models/fable-5/overview), [Claude Mythos 5](https://platform.claude.com/docs/en/models/mythos-5/overview), Claude Mythos Preview, [Claude Opus 5.6](https://platform.claude.com/docs/en/models/opus-5-6/overview), [Claude Opus 5.5](https://platform.claude.com/docs/en/models/opus-5-5/overview), [Claude Opus 5](https://platform.claude.com/docs/en/models/opus-5/overview), [Claude Opus 4.8](https://platform.claude.com/docs/en/models/opus-4-8/overview), [Claude Opus 4.7](https://platform.claude.com/docs/en/models/opus-4-7/overview), [Claude Opus 4.6](https://platform.claude.com/docs/en/models/opus-4-6/overview), [Claude Sonnet 5.6](https://platform.claude.com/docs/en/models/sonnet-5-6/overview), [Claude Sonnet 5.5](https://platform.claude.com/docs/en/models/sonnet-5-5/overview), [Claude Sonnet 5](https://platform.claude.com/docs/en/models/sonnet-5/overview), [Claude Sonnet 4.6](https://platform.claude.com/docs/en/models/sonnet-4-6/overview), [Claude Haiku 5.5](https://platform.claude.com/docs/en/models/haiku-5-5/overview) |
| [Managed Agents](https://platform.claude.com/docs/en/managed-agents/overview) | Available | Claude Fable 5.2, Claude Mythos 5.2, Claude Fable 5.1, Claude Mythos 5.1, Claude Fable 5, Claude Mythos 5, Claude Mythos Preview, Claude Opus 5.6, Claude Opus 5.5, Claude Opus 5, Claude Opus 4.8, Claude Opus 4.7, Claude Opus 4.6, Claude Sonnet 5.6, Claude Sonnet 5.5, Claude Sonnet 5, Claude Sonnet 4.6, Claude Haiku 5.5 |

#### [Claude Platform on AWS](https://platform.claude.com/docs/en/build-with-claude/claude-platform-on-aws)

| API | Status | Models |
| ----- | ----- | ----- |
| [Messages API](https://platform.claude.com/docs/en/build-with-claude/working-with-messages) | Available<sup>1</sup> | Claude Fable 5.2, Claude Fable 5.1, Claude Fable 5, Claude Opus 5.6, Claude Opus 5.5, Claude Opus 5, Claude Opus 4.8, Claude Opus 4.7, Claude Opus 4.6, Claude Sonnet 5.6, Claude Sonnet 5.5, Claude Sonnet 5, Claude Sonnet 4.6, Claude Haiku 5.5 |
| [Managed Agents](https://platform.claude.com/docs/en/managed-agents/overview) | Available<sup>2</sup> | Claude Fable 5.2, Claude Fable 5.1, Claude Fable 5, Claude Opus 5.6, Claude Opus 5.5, Claude Opus 5, Claude Opus 4.8, Claude Opus 4.7, Claude Opus 4.6, Claude Sonnet 5.6, Claude Sonnet 5.5, Claude Sonnet 5, Claude Sonnet 4.6, Claude Haiku 5.5 |

1. Workspace geo is not configurable.
2. Workspace geo is not configurable; Managed Agents sessions there run with workspace geo “us”.

#### [Claude Models on Google Cloud (Anthropic managed)](https://platform.claude.com/docs/en/build-with-claude/claude-models-on-google-cloud/anthropic-managed)

| API | Status | Models |
| ----- | ----- | ----- |
| [Messages API](https://platform.claude.com/docs/en/build-with-claude/working-with-messages) | Available<sup>1</sup> | Claude Fable 5.2, Claude Mythos 5.2, Claude Fable 5.1, Claude Mythos 5.1, Claude Fable 5, Claude Mythos 5, Claude Opus 5.6, Claude Opus 5.5, Claude Opus 5, Claude Opus 4.8, Claude Opus 4.7, Claude Opus 4.6, Claude Sonnet 5.6, Claude Sonnet 5.5, Claude Sonnet 5, Claude Sonnet 4.6, Claude Haiku 5.5 |

1. Workspace geo and the workspace’s inference geo settings are not configurable.

### Data handling

[Data handling overview](https://platform.claude.com/docs/en/manage-claude/api-and-data-retention#feature-eligibility)

| Item | Zero data retention | HIPAA |
| ----- | ----- | ----- |
| Status | Eligible (restrictions apply to [Covered Models](https://platform.claude.com/docs/en/manage-claude/api-and-data-retention#model-specific-data-retention-requirements)) | Eligible |

Applicable endpoints:

* `/v1/messages` with `inference_geo`