---
title: IP allowlisting
url: https://platform.claude.com/docs/en/manage-claude/ip-allowlist
description: Secure your organization by limiting access to specific IP addresses that you trust.
featureMetadata:
  status: beta
---

IP allowlisting protects your organization by only allowing [covered requests](https://platform.claude.com/docs/en/manage-claude/ip-allowlist#where-the-allowlist-applies) to come from specific IP ranges. This means that if an API key is leaked, it is much harder for an attacker to use the key. This can prevent data leaks and reduce the likelihood of being charged for abusive use.

<Note>
  IP allowlisting is available in beta under your agreement with Anthropic, such as the [Commercial Terms of Service](https://www.anthropic.com/legal/commercial-terms) and the [Service Specific Terms](https://www.anthropic.com/legal/service-specific-terms). Settings and behavior can change during the beta.
</Note>

## How it works

An organization admin or owner sets up a list of IP ranges in settings. This list of ranges covers your entire organization. For each covered request, Anthropic compares the request’s public IP address with your list, and denies it if it is not allowed. To change the list from your own systems, see [Manage the IP allowlist with the Admin API](https://platform.claude.com/docs/en/manage-claude/ip-allowlist-api).

* **API requests** to [covered endpoints](https://platform.claude.com/docs/en/manage-claude/ip-allowlist#where-the-allowlist-applies) from an address outside the list are rejected. For example, the Messages API returns a 403 `permission_error` with the message `Your IP address isn't in this organization's allowed range.`
* **People** who connect from a disallowed address see a page titled **Your current network can’t access this organization**. Organization admins are also blocked, but you can optionally [give admins a way back in](https://platform.claude.com/docs/en/manage-claude/ip-allowlist#avoid-locking-yourself-out) to avoid lockout, in which case they can access only the allowlist settings.

## Claude Platform organizations

### Where the allowlist applies

* **The Claude Console:** UI access is restricted.
* **The following Claude API endpoints:** [Messages](https://platform.claude.com/docs/en/api/messages), [Message Batches](https://platform.claude.com/docs/en/build-with-claude/batch-processing), [Token counting](https://platform.claude.com/docs/en/build-with-claude/token-counting), [Models](https://platform.claude.com/docs/en/api/models/list), [Files](https://platform.claude.com/docs/en/build-with-claude/files), and [Skills](https://platform.claude.com/docs/en/build-with-claude/skills-guide), with an API key or a Workload Identity Federation token.
* **The following Claude Managed Agents endpoints:** [Agents](https://platform.claude.com/docs/en/managed-agents/agent-setup), [Sessions](https://platform.claude.com/docs/en/managed-agents/sessions), [Environments](https://platform.claude.com/docs/en/managed-agents/environments), [Vaults](https://platform.claude.com/docs/en/managed-agents/vaults), and [Memory stores](https://platform.claude.com/docs/en/managed-agents/memory), with an API key or a Workload Identity Federation token.
* **The following organization APIs:** the [Admin API](https://platform.claude.com/docs/en/manage-claude/admin-api) and the [Compliance API](https://platform.claude.com/docs/en/manage-claude/compliance-api), with a key that covers only this organization.

See also [Limitations](https://platform.claude.com/docs/en/manage-claude/ip-allowlist#limitations).

## Claude Enterprise organizations

A Claude Enterprise organization has its own IP allowlist, which only allows access to the [apps that it covers](https://platform.claude.com/docs/en/manage-claude/ip-allowlist#apps-that-the-allowlist-covers) from specific IP ranges. This means that if a user’s sign-in is stolen, it is much harder for an attacker to use it. This list covers your entire organization, owners included. Owners and primary owners can set it up. Before you [turn on the allowlist](https://platform.claude.com/docs/en/manage-claude/ip-allowlist#turn-on-the-allowlist), read [Avoid locking yourself out](https://platform.claude.com/docs/en/manage-claude/ip-allowlist#avoid-locking-yourself-out).

### Apps that the allowlist covers

Users outside the list lose access to your organization in:

* Claude in a browser, the desktop apps, and the mobile apps
* [Claude Code](https://code.claude.com/docs/en/overview), when users sign in with their Claude account
* Claude in Chrome, the [Office add-ins](https://claude.com/docs/office-agents/overview), [Cowork](https://claude.com/docs/cowork/overview), and Remote Tools

This includes connectors and artifacts in these apps, except artifacts that a user shared outside the organization. For Claude Science, see [Identity and access in the Claude Science admin controls](https://claude.com/docs/claude-science/admin-controls#identity-and-access).

The allowlist also covers the [Admin API](https://platform.claude.com/docs/en/manage-claude/admin-api) and the [Compliance API](https://platform.claude.com/docs/en/manage-claude/compliance-api), with a [key that covers only this organization](https://platform.claude.com/docs/en/manage-claude/enterprise-admin-api-key-scopes#which-organizations-a-key-reaches).

See also [Limitations](https://platform.claude.com/docs/en/manage-claude/ip-allowlist#limitations).

### What users can expect

On the web and in the desktop apps, blocked users see a page titled **Your current network can’t access this organization**. Owners are also blocked, but you can optionally [give owners a way back in](https://platform.claude.com/docs/en/manage-claude/ip-allowlist#avoid-locking-yourself-out) to avoid lockout, in which case they can access only the allowlist settings. In Claude Code, blocked users see a 403 API error with the message `Your IP address isn't in this organization's allowed range.`

* **Other accounts:** Blocked users can still sign in and use other organizations or a personal account.
* **Remote users:** Phones on mobile data, home Wi-Fi, and laptops off the VPN are blocked until they connect through a listed network.
* **Proxies:** Some features connect through `bridge.claudeusercontent.com`: Claude in Chrome, Cowork, Remote Tools, and [work across apps](https://claude.com/docs/office-agents/work-across-apps) in the Office add-ins. If your proxy sends that host out through a different address from `claude.ai` and `api.anthropic.com`, list that address too.

## Limitations

* **Claude Platform:** The allowlist covers requests to the [Claude Managed Agents](https://platform.claude.com/docs/en/managed-agents/overview) endpoints, not the agents themselves. It doesn’t apply to any networking in the Claude Managed Agents runtime. The allowlist doesn’t apply to [Claude in Amazon Bedrock](https://platform.claude.com/docs/en/build-with-claude/claude-in-amazon-bedrock), [Claude Platform on AWS](https://platform.claude.com/docs/en/build-with-claude/claude-platform-on-aws), [Claude Models on Google Cloud](https://platform.claude.com/docs/en/build-with-claude/claude-models-on-google-cloud/overview), or [Claude in Microsoft Foundry](https://platform.claude.com/docs/en/build-with-claude/claude-in-microsoft-foundry).

* **Claude Enterprise:** The allowlist has these limits:

  * Claude Design, Claude in Slack, and Claude Academy aren’t covered.
  * If Claude is working on a task in a chat when a user is blocked, the task can continue for up to 24 hours. The user can’t open or control that chat from outside the list.
  * A blocked user’s cloud scheduled tasks keep starting runs on schedule or on GitHub events, with no time limit. This applies to scheduled tasks in Cowork and in the unified Claude experience, and to [Claude Code cloud scheduled tasks](https://code.claude.com/docs/en/routines). The user can’t open or change these scheduled tasks in the Claude apps from outside the list.
  * To stop new runs for one user, remove them from the organization or take away any custom roles that give them the scheduled tasks permission. To stop new runs for every member, an owner can turn off the **Scheduled tasks** setting. It’s in the **Remote sessions** section of the [Capabilities settings](https://claude.ai/admin-settings/capabilities) page under **Organization settings** in claude.ai. Scheduled tasks that belong to Claude in Slack can keep running.

* **Key lifetime:** The allowlist limits where a key works, but not for how long. In a Claude Platform organization, set a short [key expiration](https://platform.claude.com/docs/en/manage-claude/api-keys#key-expiration) or move to [Workload Identity Federation](https://platform.claude.com/docs/en/manage-claude/workload-identity-federation), which uses short-lived tokens instead of keys. This is safer than allowlisting alone. In a Claude Enterprise organization, an Enterprise Admin API key doesn’t expire.

## Turn on the allowlist

<Steps>
  <Step title="Turn on the toggle">
    Go to your organization’s settings page:

    * **Claude Platform:** the [Security](https://platform.claude.com/settings/security) page in the Claude Console
    * **Claude Enterprise:** the [Organization and access settings](https://claude.ai/admin-settings/organization#ip-allowlist) page in claude.ai (**Organization and access** under **Organization settings**)

    Turn on the **IP allowlist** toggle. Nothing changes until you save.
  </Step>

  <Step title="Add your ranges and save">
    Click **Add entry** (Claude Console) or **Add IP range** (claude.ai), enter one or more addresses or ranges, separated by commas, and press Enter. List each network that your servers, CI, and users connect from, including the one you’re connecting from. Anthropic recommends making sure the **Allow admins to access this settings page from any IP address** (Claude Console) or **Allow owners to access this settings page from any IP address** (claude.ai) checkbox is selected to [avoid lockout](https://platform.claude.com/docs/en/manage-claude/ip-allowlist#avoid-locking-yourself-out). Then click **Save** and confirm.
  </Step>

  <Step title="Check your traffic">
    Changes can take up to 15 minutes to apply. Watch your applications for 403 `permission_error` responses, including jobs that run only daily or weekly, and add any address that you missed. In a Claude Enterprise organization, ask users on each network to confirm that they can still open Claude. There, changes can take longer to reach connections that are already open, the Office add-ins, and Remote Tools.
  </Step>
</Steps>

### Entry format

* **Format:** You can allowlist IPv4 or IPv6 addresses. Each entry can be a single address (`203.0.113.5`) or a CIDR range (`203.0.113.0/24`, `2001:db8::/32`) no broader than `/8` for IPv4 or `/32` for IPv6. The list holds up to 1,000 entries.
* **Public addresses only:** List the addresses that your traffic leaves your network from, not private ranges such as `10.0.0.0/8`. If you add a shared proxy address, note that an attacker with a leaked key or a stolen sign-in could potentially use it through the proxy.

## Avoid locking yourself out

When you save, the settings page checks your current address against the list to make sure you aren’t about to lock yourself out. But it does not check your servers, your teammates, or the address you might connect from tomorrow.

* **Make sure to list every network first:** Include data centers, CI systems, offices, VPNs, proxies, and the workers of any [self-hosted sandboxes](https://platform.claude.com/docs/en/managed-agents/self-hosted-sandboxes), with their public IPv4 and IPv6 addresses. Note that home and mobile addresses can often change without notice.
* **Keep a way back in:** Anthropic recommends selecting the **Allow admins to access this settings page from any IP address** (Claude Console) or **Allow owners to access this settings page from any IP address** (claude.ai) checkbox. Then an admin (an owner in claude.ai) can fix the list from anywhere. The downside is that an attacker who compromises an admin’s or owner’s session could update the allowlist from a remote location. If you [set up the Compliance API](https://platform.claude.com/docs/en/manage-claude/compliance-api-access) for your organization, its [Activity Feed](https://platform.claude.com/docs/en/manage-claude/compliance-activity-feed) records changes to the allowlist, so you can audit them.

### If you are locked out

In a Claude Enterprise organization, admins can’t change the list, so “admin or owner” in these steps means an owner or primary owner.

1. **Reconnect from a listed network:** Connect to your office network or VPN, and then click **Try again**. If there is no **Try again** button, reload the page.
2. **Ask another admin or owner:** An admin or owner on a listed network can add your address.
3. **Fix the list from where you are:** If you are an admin or owner and the checkbox under [Keep a way back in](https://platform.claude.com/docs/en/manage-claude/ip-allowlist#avoid-locking-yourself-out) is selected, you can still reach the settings page. Open the Claude Console or Claude in a browser and click **Open IP allowlist**, or go to the [Security](https://platform.claude.com/settings/security) page ([Organization and access](https://claude.ai/admin-settings/organization#ip-allowlist) in claude.ai). Click **Add it** to add your current address, or turn off the allowlist, and then click **Save** and confirm. Access can take up to 15 minutes to return.
4. **Contact Anthropic:** If no admin or owner can reach the page, ask [Anthropic support](https://support.claude.com) to turn off the allowlist.