---
title: Manage the IP allowlist with the Admin API
url: https://platform.claude.com/docs/en/manage-claude/ip-allowlist-api
description: Read and replace your organization's IP allowlist from the systems that manage your networks.
featureMetadata:
  status: beta
  betaHeader: admin-ip-allowlist-2026-10-22
---

Suppose your organization’s [IP allowlist](https://platform.claude.com/docs/en/manage-claude/ip-allowlist) is on and your office moves to a new IP address. The allowlist blocks requests from that address until someone adds it. With the Admin API, your own systems can make that change or any other change to the list, such as removing ranges that you no longer use. They can also read the list to audit it.

The API changes the same list as the settings page in the Claude Console or claude.ai. It can’t turn the allowlist on or off. Someone who manages the allowlist, such as an admin or owner, does that in settings: see [Turn on the allowlist](https://platform.claude.com/docs/en/manage-claude/ip-allowlist#turn-on-the-allowlist).

## Before you begin

Get a credential for the organization whose list you want to manage. The credential depends on the type of organization.

### Claude Console organizations

If you have an individual account in the Claude Console, first [set up an organization](https://platform.claude.com/docs/en/manage-claude/admin-api#availability). Then, use any of the [Admin API credentials](https://platform.claude.com/docs/en/manage-claude/admin-api#authentication) to read the list:

* An [access token with the `org:admin` scope](https://platform.claude.com/docs/en/manage-claude/admin-api-keys#get-a-token-with-the-org-admin-scope), which the examples on this page use
* A [personal key or service account key](https://platform.claude.com/docs/en/manage-claude/api-keys#key-types)
* A [Console Admin API key](https://platform.claude.com/docs/en/manage-claude/admin-api-keys#create-a-key-for-a-claude-console-organization)

If you use a personal key or service account key, choose one that isn’t scoped to a workspace and whose linked account has the admin role.

To replace the list, use an access token.

### Claude Enterprise organizations

Your primary owner [creates an Enterprise Admin API key](https://platform.claude.com/docs/en/manage-claude/admin-api-keys#create-a-key-for-a-claude-enterprise-organization) in claude.ai, in the organization whose list you want to manage. The key reaches only that organization’s list and needs one of these scopes:

| Scope | What it allows |
| ----- | ----- |
| `read:ip_allowlist` | Read the list |
| `write:ip_allowlist` | Read and replace the list |
| `read:org_audit` | Read the list and [other organization data](https://platform.claude.com/docs/en/manage-claude/enterprise-admin-api-key-scopes#across-several-apis) |

## Update the list

A write replaces the whole list, so read the list first, and then send the full list that you want. If you’re replacing a range that is in use, follow the steps in [If you move traffic to a new range](https://platform.claude.com/docs/en/manage-claude/ip-allowlist-api#if-you-move-traffic-to-a-new-range) instead.

Every request must include the [`anthropic-version` header](https://platform.claude.com/docs/en/api/versioning) and the [beta header](https://platform.claude.com/docs/en/api/beta-headers) `anthropic-beta: admin-ip-allowlist-2026-10-22`. While the allowlist is on, send requests from an address that is on the list. IPv4 and IPv6 each need their own range. The SDK and the `ant` CLI send the beta header for you. They read a token from `ANTHROPIC_AUTH_TOKEN` or a key from `ANTHROPIC_API_KEY`. When both are set, they send the key, so unset it to use a token.

<Steps>
  <Step title="Read the current list">
    Send `GET /v1/organizations/ip_allowlist`:

    <CodeGroup>
      <CodeGroupItem>
        Set the `ANTHROPIC_AUTH_TOKEN` environment variable to your [access token](https://platform.claude.com/docs/en/manage-claude/admin-api-keys#get-a-token-with-the-org-admin-scope). To use a key, such as an Enterprise Admin API key, send it in the `x-api-key` header in place of `authorization`.

        ```bash cURL
        curl "https://api.anthropic.com/v1/organizations/ip_allowlist" \
          -H "authorization: Bearer $ANTHROPIC_AUTH_TOKEN" \
          -H "anthropic-version: 2026-10-21" \
          -H "anthropic-beta: admin-ip-allowlist-2026-10-22"
        ```
      </CodeGroupItem>

      ```bash CLI
      ant beta:organization:ip-allowlist retrieve
      ```

      ```python Python
      client = anthropic.Anthropic()

      allowlist = client.beta.organization.ip_allowlist.retrieve()

      print(f"ranges: {', '.join(allowlist.ip_ranges)}")
      print(f"version: {allowlist.ip_ranges_version}")
      ```

      ```typescript TypeScript
      const client = new Anthropic();

      const allowlist = await client.beta.organization.ipAllowlist.retrieve();

      console.log(`ranges: ${allowlist.ip_ranges.join(", ")}`);
      console.log(`version: ${allowlist.ip_ranges_version}`);
      ```

      ```csharp C#
      AnthropicClient client = new();

      var allowlist = await client.Beta.Organization.IPAllowlist.Retrieve();

      Console.WriteLine($"ranges: {string.Join(", ", allowlist.IPRanges)}");
      Console.WriteLine($"version: {allowlist.IPRangesVersion}");
      ```

      ```go Go
      client := anthropic.NewClient()

      allowlist, err := client.Beta.Organization.IPAllowlist.Get(context.Background(), anthropic.BetaOrganizationIPAllowlistGetParams{})
      if err != nil {
      	log.Fatal(err)
      }

      fmt.Printf("ranges: %s\n", strings.Join(allowlist.IPRanges, ", "))
      fmt.Printf("version: %s\n", allowlist.IPRangesVersion)
      ```

      ```java Java
      AnthropicClient client = AnthropicOkHttpClient.fromEnv();

      var allowlist = client.beta().organization().ipAllowlist().retrieve();

      IO.println("ranges: " + String.join(", ", allowlist.ipRanges()));
      IO.println("version: " + allowlist.ipRangesVersion());
      ```

      ```php PHP
      $client = new Client();

      $allowlist = $client->beta->organization->ipAllowlist->retrieve();

      echo 'ranges: ' . implode(', ', $allowlist->ipRanges) . "\n";
      echo "version: {$allowlist->ipRangesVersion}\n";
      ```

      ```ruby Ruby
      client = Anthropic::Client.new

      allowlist = client.beta.organization.ip_allowlist.retrieve

      puts "ranges: #{allowlist.ip_ranges.join(", ")}"
      puts "version: #{allowlist.ip_ranges_version}"
      ```

      ```rust Rust
      // cargo add anthropic --features admin
      let client = Client::from_env()?;

      let params = IpAllowlistRetrieveParams::new();
      let allowlist = client
          .beta()
          .organization()
          .ip_allowlist()
          .retrieve(params)
          .await?;

      println!("ranges: {}", allowlist.ip_ranges.join(", "));
      println!("version: {}", allowlist.ip_ranges_version);
      ```
    </CodeGroup>

    The response has the ranges, a version that identifies this list, and the state of the allowlist:

    ```json
    {
      "type": "ip_allowlist",
      "ip_ranges": ["198.51.100.0/24", "203.0.113.0/24"],
      "ip_ranges_version": "09b7842f4c2732d8848f1d4c2fa72b037903aaa8568c48d3db55a3c7bed395a8",
      "enforcement": {
        "type": "enabled",
        "admin_access": { "type": "any_address" }
      }
    }
    ```

    `enforcement.type` is `enabled` when the allowlist is on. When the allowlist is off, `enforcement` is `{ "type": "disabled" }`. Before your first write, use `admin_access` to check that you have [a way back in](https://platform.claude.com/docs/en/manage-claude/ip-allowlist-api#keep-a-way-back-in).
  </Step>

  <Step title="Send the new list">
    <Warning>
      Any range that you leave out is removed, so one request can block your users and your other systems.
    </Warning>

    The API checks only that the list keeps the address you send the request from, and only while the allowlist is on. You can’t add back a removed range that is over the [allowlist limits](https://platform.claude.com/docs/en/manage-claude/ip-allowlist-api#limits).

    Send `POST /v1/organizations/ip_allowlist` with every range that the list should hold and the `ip_ranges_version` from your read. Both fields are required. Write each range in the allowlist’s [entry format](https://platform.claude.com/docs/en/manage-claude/ip-allowlist#entry-format). This example keeps both ranges and adds one:

    <CodeGroup>
      ```bash cURL
      curl "https://api.anthropic.com/v1/organizations/ip_allowlist" \
        -H "authorization: Bearer $ANTHROPIC_AUTH_TOKEN" \
        -H "anthropic-version: 2026-10-21" \
        -H "anthropic-beta: admin-ip-allowlist-2026-10-22" \
        -H "content-type: application/json" \
        -d '{
          "ip_ranges": ["198.51.100.0/24", "203.0.113.0/24", "2001:db8::/48"],
          "ip_ranges_version": "09b7842f4c2732d8848f1d4c2fa72b037903aaa8568c48d3db55a3c7bed395a8"
        }'
      ```

      ```bash CLI
      ant beta:organization:ip-allowlist update \
        --ip-range 198.51.100.0/24 \
        --ip-range 203.0.113.0/24 \
        --ip-range 2001:db8::/48 \
        --ip-ranges-version 09b7842f4c2732d8848f1d4c2fa72b037903aaa8568c48d3db55a3c7bed395a8
      ```

      ```python Python
      client = anthropic.Anthropic()

      allowlist = client.beta.organization.ip_allowlist.update(
          ip_ranges=["198.51.100.0/24", "203.0.113.0/24", "2001:db8::/48"],
          ip_ranges_version="09b7842f4c2732d8848f1d4c2fa72b037903aaa8568c48d3db55a3c7bed395a8",
      )

      print(f"ranges: {', '.join(allowlist.ip_ranges)}")
      print(f"version: {allowlist.ip_ranges_version}")
      ```

      ```typescript TypeScript
      const client = new Anthropic();

      const allowlist = await client.beta.organization.ipAllowlist.update({
        ip_ranges: ["198.51.100.0/24", "203.0.113.0/24", "2001:db8::/48"],
        ip_ranges_version: "09b7842f4c2732d8848f1d4c2fa72b037903aaa8568c48d3db55a3c7bed395a8"
      });

      console.log(`ranges: ${allowlist.ip_ranges.join(", ")}`);
      console.log(`version: ${allowlist.ip_ranges_version}`);
      ```

      ```csharp C#
      AnthropicClient client = new();

      var allowlist = await client.Beta.Organization.IPAllowlist.Update(new()
      {
          IPRanges = ["198.51.100.0/24", "203.0.113.0/24", "2001:db8::/48"],
          IPRangesVersion = "09b7842f4c2732d8848f1d4c2fa72b037903aaa8568c48d3db55a3c7bed395a8"
      });

      Console.WriteLine($"ranges: {string.Join(", ", allowlist.IPRanges)}");
      Console.WriteLine($"version: {allowlist.IPRangesVersion}");
      ```

      ```go Go
      client := anthropic.NewClient()

      allowlist, err := client.Beta.Organization.IPAllowlist.Update(context.Background(), anthropic.BetaOrganizationIPAllowlistUpdateParams{
      	IPRanges:        []string{"198.51.100.0/24", "203.0.113.0/24", "2001:db8::/48"},
      	IPRangesVersion: "09b7842f4c2732d8848f1d4c2fa72b037903aaa8568c48d3db55a3c7bed395a8",
      })
      if err != nil {
      	log.Fatal(err)
      }

      fmt.Printf("ranges: %s\n", strings.Join(allowlist.IPRanges, ", "))
      fmt.Printf("version: %s\n", allowlist.IPRangesVersion)
      ```

      ```java Java
      import com.anthropic.models.beta.organization.ipallowlist.IpAllowlistUpdateParams;

      void main() {
          AnthropicClient client = AnthropicOkHttpClient.fromEnv();

          var params = IpAllowlistUpdateParams.builder()
              .addIpRange("198.51.100.0/24")
              .addIpRange("203.0.113.0/24")
              .addIpRange("2001:db8::/48")
              .ipRangesVersion("09b7842f4c2732d8848f1d4c2fa72b037903aaa8568c48d3db55a3c7bed395a8")
              .build();
          var allowlist = client.beta().organization().ipAllowlist().update(params);

          IO.println("ranges: " + String.join(", ", allowlist.ipRanges()));
          IO.println("version: " + allowlist.ipRangesVersion());
      }
      ```

      ```php PHP
      $client = new Client();

      $allowlist = $client->beta->organization->ipAllowlist->update(
          ipRanges: ['198.51.100.0/24', '203.0.113.0/24', '2001:db8::/48'],
          ipRangesVersion: '09b7842f4c2732d8848f1d4c2fa72b037903aaa8568c48d3db55a3c7bed395a8',
      );

      echo 'ranges: ' . implode(', ', $allowlist->ipRanges) . "\n";
      echo "version: {$allowlist->ipRangesVersion}\n";
      ```

      ```ruby Ruby
      client = Anthropic::Client.new

      allowlist = client.beta.organization.ip_allowlist.update(
        ip_ranges: ["198.51.100.0/24", "203.0.113.0/24", "2001:db8::/48"],
        ip_ranges_version: "09b7842f4c2732d8848f1d4c2fa72b037903aaa8568c48d3db55a3c7bed395a8"
      )

      puts "ranges: #{allowlist.ip_ranges.join(", ")}"
      puts "version: #{allowlist.ip_ranges_version}"
      ```

      ```rust Rust
      let client = Client::from_env()?;

      let params = IpAllowlistUpdateParams::builder()
          .ip_ranges(["198.51.100.0/24", "203.0.113.0/24", "2001:db8::/48"])
          .ip_ranges_version("09b7842f4c2732d8848f1d4c2fa72b037903aaa8568c48d3db55a3c7bed395a8")
          .build();
      let allowlist = client
          .beta()
          .organization()
          .ip_allowlist()
          .update(params)
          .await?;

      println!("ranges: {}", allowlist.ip_ranges.join(", "));
      println!("version: {}", allowlist.ip_ranges_version);
      ```
    </CodeGroup>

    The request saves all of its changes or none of them. The response has the new list, sorted as text, and its new version:

    ```json
    {
      "type": "ip_allowlist",
      "ip_ranges": ["198.51.100.0/24", "2001:db8::/48", "203.0.113.0/24"],
      "ip_ranges_version": "689c039da40902589d41bbc4bfddb1afce63a936dfdc53d9a5243dd68cab4c91",
      "enforcement": {
        "type": "enabled",
        "admin_access": { "type": "any_address" }
      }
    }
    ```

    If the version no longer matches the stored list and the request would change it, the request returns 409 and saves nothing. Read the list again, apply your change to it, and send the result.
  </Step>

  <Step title="Wait for the change to apply">
    Changes, including removals, can take up to 15 minutes to reach your traffic. In Claude Enterprise, some connections take longer: see [Turn on the allowlist](https://platform.claude.com/docs/en/manage-claude/ip-allowlist#turn-on-the-allowlist). Watch your applications for 403 responses, and add any address that you missed.
  </Step>
</Steps>

## Keep a way back in

While the allowlist is on, `enforcement.admin_access.type` shows where the people who manage it, such as admins or owners, can open the settings page to fix a bad write. To change this setting, see [Avoid locking yourself out](https://platform.claude.com/docs/en/manage-claude/ip-allowlist#avoid-locking-yourself-out).

| Value | Where they can open the settings page |
| ----- | ----- |
| `any_address` | From any address, if the page is available to your organization. Test this from outside the list before you rely on it. |
| `listed_addresses_only` | Only from an address on the list |

A credential that can replace the list can also fix the list from an address that is still on it. If neither works, contact [Anthropic support](https://support.claude.com).

## Protect the write credential

A credential that can replace the list can widen it to admit every IPv4 address. It can also block every system that the allowlist covers except its own, including your production API traffic in a Claude Console organization. An Enterprise Admin API key with `write:ip_allowlist` [keeps working after its creator changes role or leaves](https://platform.claude.com/docs/en/manage-claude/user-management#what-happens-to-an-admin-api-key-when-the-person-who-created-it-leaves). To reduce these risks, follow these practices:

* **Store fewer keys:** In a Claude Console organization, an automated job whose platform has an identity provider can use a short-lived token instead of a stored key. See [Manage WIF with the Admin API](https://platform.claude.com/docs/en/manage-claude/wif-admin-api#workload-ci-and-automation).
* **Limit who holds a key:** Store it in a secrets manager, and delete it when you no longer use it. That includes Console Admin API keys that you created before you used this API. In Claude Enterprise, give `read:ip_allowlist` to tools that only read the list.
* **Review the list before you turn on the allowlist:** While the allowlist is off, a stolen credential can change the list from any address, and that list applies when someone turns on the allowlist.
* **Watch for changes:** If you [set up the Compliance API](https://platform.claude.com/docs/en/manage-claude/compliance-api-access), its [Activity Feed](https://platform.claude.com/docs/en/manage-claude/compliance-activity-feed) records each range that a request adds or removes. Without it, a Claude Console organization has no record of who changed the list. A write can also block the system that reads the feed, so alert when that system gets a 403.

## Rules and special cases

### Limits

These limits apply to the list and to your requests:

| Limit | Value |
| ----- | ----- |
| Ranges in the list | 1,000 |
| Ranges added plus ranges removed in one request | 450 |
| Broadest range that you can add | `/8` for IPv4, `/32` for IPv6 |
| Reads | 300 requests per minute for each organization |
| Writes | 60 requests per minute for each organization |

These rate limits are separate from those of other Admin API endpoints. A write that changes nothing still counts. A range or list that is already over these limits can stay.

### If you move traffic to a new range

Keep both ranges on the list until the move is done:

1. Add the new range, and keep the old one.
2. Wait about 15 minutes, and confirm that the apps and traffic you’re moving work from the new range. These endpoints follow a change within seconds, so a successful call to them isn’t proof.
3. Move the traffic.
4. Remove the old range with a request from an address that stays on the list.

### If you need more than 450 changes

Each range that you add or remove is one change. Every list that you save along the way takes effect, so keep your own address in each one.

1. Read the list, and choose up to 450 changes toward your target. Add ranges before you remove the ones they replace.
2. Send the list with those changes.
3. Repeat from the response until the list matches your target.

A full list has no room to hold old and new ranges together. First, remove ranges that nothing uses, or combine several into one broader range.

### If you compare the list with your own copy

The API normalizes each range:

| You send | The list holds |
| ----- | ----- |
| `203.0.113.5/24` | `203.0.113.0/24` |
| `203.0.113.5` | `203.0.113.5/32` |
| `2001:DB8:0:0::/48` | `2001:db8::/48` |

`ip_ranges_version` depends only on the ranges, so identical lists have the same version, whether the allowlist is on or off.

### If a request fails

A refused request saves nothing. After a timeout, a 503, or an automatic retry, an earlier attempt might have been saved. Wait a few seconds and read the list before you try again. If nothing else changed the list, repeating a write that was saved changes nothing.

Errors follow the format in [Claude API errors](https://platform.claude.com/docs/en/api/errors). The code is in `error.details.error_code`, and the other fields named here are beside it in `error.details`.

| Status and code | Cause and solution |
| ----- | ----- |
| 400 | The body, a range, a query parameter, or the `anthropic-version` header isn’t valid. Fix the field that the message names. |
| 400 `ip_allowlist_would_lock_out` | The allowlist is on, and the new list leaves out your address. Add a range that covers the address returned in `current_ip`. |
| 400 `ip_allowlist_cannot_remove_last_range` | The allowlist is on, and the new list is empty. Keep a range, or turn off the allowlist in settings first. |
| 400 `ip_allowlist_duplicate_range` | Two entries are the same network. Keep one entry for the network returned in `ip_range`. |
| 400 `ip_allowlist_range_too_broad` | A range that you add is broader than the [broadest allowed range](https://platform.claude.com/docs/en/manage-claude/ip-allowlist-api#limits). Split the range returned in `ip_range` into narrower ones. |
| 400 `ip_allowlist_too_many_ranges` | The list would grow past the [list size limit](https://platform.claude.com/docs/en/manage-claude/ip-allowlist-api#limits). Remove or combine ranges. |
| 400 `ip_allowlist_too_many_changes` | The request makes too many changes. [Use several requests](https://platform.claude.com/docs/en/manage-claude/ip-allowlist-api#if-you-need-more-than-450-changes). |
| 400 `organization_type_not_supported` | These endpoints don’t serve the organization’s type, such as an organization that is no longer on Claude Enterprise. Use a credential from a Claude Console or Claude Enterprise organization. |
| 401 | The credential is missing or not valid, it’s scoped to a workspace, or it was created for a parent organization and not in one of its organizations. Use a credential for this organization from [Before you begin](https://platform.claude.com/docs/en/manage-claude/ip-allowlist-api#before-you-begin). |
| 403 | The Enterprise Admin API key lacks the scope, or the linked account’s role can’t manage the allowlist. Use a credential that has the access. |
| 403 `sandbox_egress_restricted` | The request came from a Claude sandbox with restricted network access. Send the request from outside the sandbox. |
| 403 or 404 | A cloud platform manages the organization. These endpoints aren’t available there: see [IP allowlist limitations](https://platform.claude.com/docs/en/manage-claude/ip-allowlist#limitations). |
| 403 `ip_not_in_allowed_range` | The allowlist is on, and your address isn’t on it. Send the request from a listed address. If you just added its range, try again later. |
| 403 `ip_allowlist_changes_disabled` | Anthropic sets this organization’s list, so you can read it but not replace it. Contact [Anthropic support](https://support.claude.com). |
| 404 | The beta header is missing, the access token lacks the `org:admin` scope, or the credential doesn’t match your organization type. Individual Claude Console accounts and organizations that can’t use these endpoints also get this error. Send the header with a credential from [Before you begin](https://platform.claude.com/docs/en/manage-claude/ip-allowlist-api#before-you-begin). If that fails, contact [Anthropic support](https://support.claude.com). |
| 409 `ip_allowlist_version_mismatch` | The version doesn’t match the stored list. Read the list, apply your change, and send it again. |
| 409 `ip_allowlist_busy` | Another change to the organization was in progress. Wait a few seconds, and send the request again. |
| 429 | You are over a rate limit. Wait for the time in the `retry-after` header. |
| 503 | The list couldn’t be read or saved, or the save couldn’t be confirmed. Read the list, and then try again. |
