---
title: Access Transparency
url: https://platform.claude.com/docs/en/manage-claude/access-transparency
description: Receive an audit record of human access to your organization's data by Anthropic personnel through the Compliance API.
---

Learn how Access Transparency creates a record of human access to your organization’s data by Anthropic personnel, what it covers, and how to receive events through the Compliance API.

<Note>
  When Access Transparency is enabled for your organization:

  * Each human view of your retained data (see [covered content](https://platform.claude.com/docs/en/manage-claude/access-transparency#what-access-transparency-covers)) by an Anthropic employee writes an `anthropic_access` activity to your [Compliance API Activity Feed](https://platform.claude.com/docs/en/manage-claude/compliance-activity-feed).
  * Access occurs only for safety review or incident response. See [Reason codes](https://platform.claude.com/docs/en/manage-claude/access-transparency#reason-codes).

  Access Transparency is available to eligible customers. For eligibility, refer to your contract terms or contact your Anthropic account representative. You can’t turn Access Transparency off in the Claude Console or through the API.
</Note>

## How Access Transparency works

Anthropic personnel access customer content only under defined conditions. Access Transparency is designed to make such access visible to you. The design rests on the following principles:

* **Human access occurs only under a published reason code.**
* **Human views of your covered content are recorded.** Anthropic’s internal tooling that can reach your covered content is instrumented to emit an event on each view.
* **Events represent human access, not automated processing.** Anthropic’s automated safety systems process your content in a secured pipeline with no interactive human access; that processing does not generate `anthropic_access` events. The one event automated processing can initiate is a `cmek_preserve` preservation record (see [CMEK content preservation](https://platform.claude.com/docs/en/manage-claude/access-transparency#cmek-content-preservation)).
* **Events arrive on your existing feed.** Activities are accessible through your [Compliance API Activity Feed](https://platform.claude.com/docs/en/manage-claude/compliance-activity-feed). Existing credentials, audit, export, and SIEM integrations for the Compliance API still apply.
* **Events are tamper-evident.** Each event recorded after your organization’s [transparency log](https://platform.claude.com/docs/en/manage-claude/access-transparency-log) (beta) is created is also committed to that log. The log is an append-only, signed record that you can verify independently of Anthropic’s serving systems.

## What Access Transparency covers

* **Covered content:** Access Transparency covers prompt and response content sent through the Claude Messages API or Claude Code sessions. Two lists narrow this, and the exclusions in [What Access Transparency does not cover](https://platform.claude.com/docs/en/manage-claude/access-transparency#what-access-transparency-does-not-cover) also apply:

  * **APIs and features:** The same ones that zero data retention (ZDR) covers. The [feature eligibility table](https://platform.claude.com/docs/en/manage-claude/api-and-data-retention#feature-eligibility) in Anthropic’s data retention guide marks them as ZDR eligible.
  * **Products and platforms:** Only those that the [Surface eligibility](https://platform.claude.com/docs/en/manage-claude/access-transparency#surface-eligibility) table lists as covered.

* **Manual views by Anthropic personnel:** Manual views of your covered content by Anthropic reviewers generate events.

## What Access Transparency does not cover

* **Automated processing:** Model serving, safety classifiers, and abuse-detection pipelines process your content as part of normal operation and do not generate `anthropic_access` events. Preservation initiated by automated processing does generate a `cmek_preserve` event (see [CMEK content preservation](https://platform.claude.com/docs/en/manage-claude/access-transparency#cmek-content-preservation)).
* **Your own organization’s activity:** Your API calls, admin actions, and Compliance API reads are covered by standard [Activity Feed](https://platform.claude.com/docs/en/manage-claude/compliance-activity-feed) event types.
* **Claude for Enterprise and Claude Apps:** claude.ai Enterprise seats, Claude for Work, Cowork, and Claude in Chrome are not covered.
* **Claude consumer products:** Claude Free, Pro, Max, or Ultra plans.
* **Partner-operated platforms:** Claude Models on Google Cloud (Google managed) and Amazon Bedrock. Refer to those platforms’ transparency controls.
* **Anything ZDR does not cover:** APIs, features, and products such as the Files API, Anthropic-hosted stateful applications, and the Message Batches API.
* **Data in customer-owned storage:** On Claude Platform (the Claude API), Access Transparency has no record for data in [customer-owned storage](https://platform.claude.com/docs/en/manage-claude/enterprise-frontier-safeguards/customer-owned-storage).
* **Workspaces without Access Transparency:** If Access Transparency is on for only some of your workspaces, your other workspaces get no records.

## Getting started

If your organization has [Enterprise Frontier Safeguards](https://platform.claude.com/docs/en/manage-claude/enterprise-frontier-safeguards/overview) or Enterprise Data Controls, you don’t need to request Access Transparency. On Claude Platform, Claude Platform on AWS, and Claude Models on Google Cloud (Anthropic managed), it turns on automatically for a workspace when you take certain steps there. [Check Access Transparency](https://platform.claude.com/docs/en/manage-claude/enterprise-frontier-safeguards/human-review-and-access-transparency#check-access-transparency) says which steps.

To enable Access Transparency for your whole organization:

<Steps>
  <Step title="Request Access Transparency">
    Contact your Anthropic account representative.
  </Step>

  <Step title="Anthropic reviews eligibility">
    Anthropic confirms your organization meets the eligibility criteria and enables the capability at the organization level.
  </Step>

  <Step title="Receive events through the Compliance API">
    `anthropic_access` activities appear in your existing Activity Feed under your existing Compliance Access Key; no new endpoint or credentials are required. If the Compliance API is off for your organization, see [Set up the Compliance API](https://platform.claude.com/docs/en/manage-claude/compliance-api-access#set-up-the-compliance-api) to turn it on and create a key.
  </Step>
</Steps>

When Anthropic enables Access Transparency for your organization, it covers all workspaces.

### Access Transparency with customer-managed keys

Before you attach a [customer-managed encryption key](https://platform.claude.com/docs/en/manage-claude/cmek) (CMEK), [turn on the Compliance API](https://platform.claude.com/docs/en/manage-claude/compliance-api-access#set-up-the-compliance-api) and check that Anthropic has approved your organization for Access Transparency. Without both, Anthropic can refuse to attach the key. Enterprise Frontier Safeguards and Enterprise Data Controls include that approval. To ask for the approval without them, contact your Anthropic account representative. The approval alone doesn’t turn on Access Transparency.

Attaching a key can turn on Access Transparency. The first case that fits your organization says where:

* **Offering Enterprise Frontier Safeguards to your customers:** This case covers the organization that carries your customers’ traffic. Attaching a key doesn’t turn on Access Transparency for that whole organization. It turns on for one workspace at a time. See [When and where Access Transparency turns on](https://platform.claude.com/docs/en/manage-claude/enterprise-frontier-safeguards/platforms-workspace-rules#when-it-turns-on).
* **Claude Platform, Claude Platform on AWS, or Claude Models on Google Cloud (Anthropic managed):** It turns on only for the workspace that you attach the key to.
* **Claude Enterprise:** It turns on for your whole organization, but it doesn’t cover content in claude.ai. See [What Access Transparency does not cover](https://platform.claude.com/docs/en/manage-claude/access-transparency#what-access-transparency-does-not-cover).

Attaching a key doesn’t turn on Access Transparency for other organizations under your [parent organization](https://platform.claude.com/docs/en/manage-claude/compliance-api-access#which-key-do-you-need).

If you already have a key attached, Access Transparency might not be on. To check, contact your Anthropic account representative.

Anthropic records Access Transparency events even while the Compliance API is off, but you can read them only while it’s on. To read them:

1. [Turn on the Compliance API](https://platform.claude.com/docs/en/manage-claude/compliance-api-access#set-up-the-compliance-api).
2. Read the [Activity Feed](https://platform.claude.com/docs/en/manage-claude/compliance-activity-feed) with a [Compliance Access Key or an Admin API key](https://platform.claude.com/docs/en/manage-claude/compliance-api-access#which-key-do-you-need). Create an Admin API key after you turn on the Compliance API, because a key created earlier can’t read the feed.

On Claude Platform on AWS, sign in to the Claude Console from the AWS Console with the Admin role. Turn on the **Compliance API** toggle on the [Compliance](https://platform.claude.com/data-controls/compliance) page. Then, read the feed. Your IAM policy must allow `UpdateComplianceSettings` for the toggle and [`ListComplianceActivities`](https://platform.claude.com/docs/en/api/claude-platform-on-aws-iam-actions#compliance) for the feed. The `AnthropicFullAccess` policy includes both.

## Receiving Access Transparency events

Access Transparency events are delivered as the `anthropic_access` activity type on the Compliance API Activity Feed. Filter with `activity_types[]`:

```bash
curl --fail-with-body -sS -G \
  "https://api.anthropic.com/v1/compliance/activities" \
  --data-urlencode "activity_types[]=anthropic_access" \
  --data-urlencode "limit=50" \
  -H "x-api-key: $ANTHROPIC_COMPLIANCE_ACCESS_KEY" \
  -H "anthropic-version: 2026-10-21"
```

Pagination, date-range filtering (`created_at.gte` / `.lt`), and the response envelope (`has_more`, `first_id`, `last_id`) are shared with the rest of the Activity Feed. See [Query the Activity Feed](https://platform.claude.com/docs/en/manage-claude/compliance-activity-feed).

Turning the Compliance API off stops your access to Access Transparency events, not their recording. The Activity Feed returns them after the Compliance API is turned back on.

Each `anthropic_access` activity carries the standard Activity fields plus the following:

| Field | Type | Description |
| ----- | ----- | ----- |
| `id` | string | Unique identifier for this activity |
| `accessed_at` | RFC 3339 string | When the access occurred. Might be earlier than when the activity becomes visible in your feed |
| `created_at` | RFC 3339 string | When Anthropic recorded the event. An event usually becomes visible in your feed shortly after; see [Transparency log timing](https://platform.claude.com/docs/en/manage-claude/access-transparency-log#timing) for when it can lag |
| `actor` | object | Always `{ "type": "anthropic_actor", "email_address": null }`. Individual employee identity is not disclosed |
| `accessor_department` | string | The Anthropic team that performed the access (for example, `Safeguards`) |
| `reason_code` | enum | See [Reason codes](https://platform.claude.com/docs/en/manage-claude/access-transparency#reason-codes) |
| `resource_details.type` | enum | A resource type, currently only `message`. Extensible for future resource types |
| `resource_details.id` | string or null | Identifier of the content accessed |
| `resource_details.parent` | string or null | Identifier of the content’s parent, for example the conversation ID containing a message. Currently `null` or omitted until resources with parents are supported |
| `organization_id` | string | The organization the content belongs to. Tagged ID format (`org_...`) |
| `organization_uuid` | string | The organization the content belongs to. UUID format |
| `workspace_id` | string or null | The workspace the content belongs to |
| `workspace_uuid` | string | The workspace the content belongs to. UUID format. Present when the access was scoped to a workspace, and absent otherwise. Not one of the transparency log’s [leaf fields](https://platform.claude.com/docs/en/manage-claude/access-transparency-log#how-an-event-becomes-a-leaf), so an inclusion proof does not cover it |
| `transparency_log_leaf_index` | integer | The event’s zero-based position in your organization’s transparency log (beta). Present whenever the event has a leaf, and absent otherwise. See [Verify Access Transparency events with the transparency log](https://platform.claude.com/docs/en/manage-claude/access-transparency-log) |
| `user_profile_id` | string | The [user profile](https://platform.claude.com/docs/en/manage-claude/user-profiles) the accessed or preserved content was created under. Tagged ID format (`uprof_...`). Present only when the content was created under a user profile |

Example JSON message:

```json
{
  "id": "activity_013b013744txqZtFHLUaRqLr",
  "type": "anthropic_access",
  "created_at": "2026-06-08T17:12:09.812446Z",
  "accessed_at": "2026-06-08T17:12:06.478035Z",
  "organization_id": "org_0910d9133038914eta7i3vt",
  "actor": { "type": "anthropic_actor", "email_address": null },
  "resource_details": { "type": "message", "id": "msg_1234ABCD" },
  "accessor_department": "Safeguards",
  "reason_code": "safety_review",
  "organization_uuid": "5b236db4-3fb4-4bf3-a560-b5e266038a15",
  "transparency_log_leaf_index": 41
}
```

## CMEK content preservation

In rare cases, Anthropic preserves specific content beyond the standard retention window (for example, when a safety review confirms severely harmful content that must be retained for an ongoing investigation). Preservation is itself a logged, customer-visible action:

* **A preservation event is written to your feed.** When content is preserved, an event with type `cmek_preserve` is written to your Compliance API Activity Feed. Preservation events carry the same fields as an `anthropic_access` event; only the event type differs, so a parser that handles one handles both. See [Reason codes](https://platform.claude.com/docs/en/manage-claude/access-transparency#reason-codes).
* **A preservation event is written regardless of how the preservation was initiated.** Preservation ordinarily follows human review of the content, but the event is written whether the preservation was initiated by a human reviewer or by an automated safety pipeline: the record reflects that your content’s retention state changed, independent of who changed it.
* **For CMEK organizations, preservation is a visible key movement.** Preserved content is re-encrypted outside your customer-managed key so that the investigation can continue independent of your key. The preservation event is your record that this occurred. All other retained content remains under your key.

Filter for preservation events the same way as access events:

```bash
curl --fail-with-body -sS -G \
  "https://api.anthropic.com/v1/compliance/activities" \
  --data-urlencode "activity_types[]=cmek_preserve" \
  --data-urlencode "limit=50" \
  -H "x-api-key: $ANTHROPIC_COMPLIANCE_ACCESS_KEY" \
  -H "anthropic-version: 2026-10-21"
```

Example JSON message:

```json
{
  "id": "activity_01AbCdEfGhJkMnPqRsTuVwXy",
  "type": "cmek_preserve",
  "created_at": "2026-07-02T09:41:53.204118Z",
  "accessed_at": "2026-07-02T09:41:50.118764Z",
  "organization_id": "org_0123456789abcdefghijklmn",
  "actor": { "type": "anthropic_actor", "email_address": null },
  "resource_details": { "type": "message", "id": "msg_0ExampleExampleExample" },
  "accessor_department": "Safeguards",
  "reason_code": "policy_violation_investigation",
  "organization_uuid": "00000000-1111-2222-3333-444444444444",
  "transparency_log_leaf_index": 57
}
```

For preservation events, `accessed_at` records when the content was preserved.

## Reason codes

The set of reason codes is closed. Anthropic will update this page in the event it introduces a new code.

| Code | Meaning |
| ----- | ----- |
| `safety_review` | Content was viewed as part of a usage-policy or safety investigation |
| `incident_response` | Content was viewed while investigating an incident affecting your organization |
| `policy_violation_investigation` | Content was preserved during a Trust and Safety policy-violation investigation |
| `csae_report` | Content was preserved as evidence for a child safety (CSAE) report |

## Surface eligibility

The following table lists which surfaces are covered by Access Transparency. Coverage means human access to content from that surface generates `anthropic_access` events.

| Surface | Covered | Details |
| ----- | ----- | ----- |
| Claude API (`api.anthropic.com`) | Yes | Prompts, completions, and data directly embedded in the API inputs |
| Claude Code (using an API key) | Yes | API traffic from Claude Code is covered as Claude API traffic |
| Claude Platform on AWS | Yes | Claude Platform on AWS generates Access Transparency events within the Compliance API (not AWS CloudTrail) |
| Claude Models on Google Cloud (Anthropic managed) | Yes | Claude Models on Google Cloud (Anthropic managed) generates Access Transparency events within the Compliance API, which you [read with Google Cloud credentials](https://platform.claude.com/docs/en/manage-claude/compliance-api-access#set-up-the-compliance-api) |
| Message Batches API and Files API (`api.anthropic.com`) | No | As with ZDR, these APIs are not covered |
| Claude for Enterprise (claude.ai seats) | No | Not covered |
| Claude for Work | No | Not covered |
| Claude Free, Pro, Max, Ultra | No | Consumer plans are not eligible |
| Playground (Claude Console) | No | Not covered |
| Microsoft Foundry | No | Not available |
| Amazon Bedrock, Claude Models on Google Cloud (Google managed) | No | Partner-operated platforms; refer to those platforms’ transparency controls |

## Limitations and exclusions

### Coverage timing

Access Transparency applies from the time it is enabled for your organization or workspace. Content already in your retention window at enablement might also generate events when accessed, but Anthropic does not guarantee coverage for content written before enablement. Treat your enablement date as the start of reliable coverage. There might be a delay of up to 2 hours between enabling Access Transparency and your content being covered.

### Notification timing

`anthropic_access` and `cmek_preserve` events are delivered to your Compliance API feed within 2 business days of the access or preservation they record. Do not treat this feed as a real-time alerting channel. The `accessed_at` timestamp reflects when the access occurred, which might be up to 2 business days before the activity becomes visible in your feed. The `created_at` field reflects the time Anthropic recorded the event, and the event usually becomes visible in your feed shortly after that time. These events do not follow the Activity Feed’s usual 1-minute [indexing lag](https://platform.claude.com/docs/en/manage-claude/compliance-integration-patterns#window-polling): an event can become visible up to 2 business days after its `created_at`. If you poll the feed by `created_at` window, overlap consecutive windows by at least 2 business days for `anthropic_access` and `cmek_preserve` events so that a late-indexed event is not dropped.

### Automated processing does not generate access events

`anthropic_access` events record human access only. Anthropic’s automated safety systems and classifiers continue to process your content as part of normal operation, and that processing does not generate `anthropic_access` events. The one event automated processing can initiate is a `cmek_preserve` preservation record (see [CMEK content preservation](https://platform.claude.com/docs/en/manage-claude/access-transparency#cmek-content-preservation)). An empty feed means no human at Anthropic has viewed your covered content; it does not mean your content was not processed by automated systems.

### Access Transparency does not change what Anthropic can access

Access Transparency records access; it does not grant or restrict it. The purposes for which Anthropic personnel may access your content are governed by your agreement with Anthropic and the [Usage Policies](https://www.anthropic.com/legal/aup), and are the same regardless of whether Access Transparency is enabled.

### CMEK key-use logs are not a per-read record

For organizations that also enable CMEK, your cloud KMS audit log (CloudTrail, Cloud Audit Logs, or Azure Monitor) records Anthropic’s use of your key. Because keys are cached for short periods during operation, an individual human read does not necessarily produce a distinct KMS decryption entry. Use the Access Transparency feed as the per-access record; your KMS log independently confirms key usage patterns.

## Frequently asked questions

<AccordionGroup>
  <Accordion title="How do I know if my organization has Access Transparency enabled?">
    Contact your Anthropic account representative.
  </Accordion>

  <Accordion title="Will I see an event each time a safety classifier runs on my traffic?">
    No. Automated processing does not generate `anthropic_access` events; you will see an `anthropic_access` event only if a human reviewer subsequently views the content. Separately, a `cmek_preserve` event is written when content is preserved, whether the preservation was initiated by a human reviewer or an automated safety pipeline.
  </Accordion>

  <Accordion title="Can a platform that serves Claude to its own end users enable Access Transparency?">
    Access Transparency is not available on request for platform deployments. [Attaching a customer-managed key](https://platform.claude.com/docs/en/manage-claude/access-transparency#access-transparency-with-customer-managed-keys) can turn it on. If you offer Enterprise Frontier Safeguards to your customers, see [When and where Access Transparency turns on](https://platform.claude.com/docs/en/manage-claude/enterprise-frontier-safeguards/platforms-workspace-rules#when-it-turns-on) instead. Contact your Anthropic account representative to discuss your use case.
  </Accordion>

  <Accordion title="Will I see events for access that occurred before my organization enrolled, or for its older data?">
    Access Transparency is not guaranteed to be retroactive. It covers human access to content written to the Claude API on or after your enrollment date. You might see events for access to content that was written before enrollment.
  </Accordion>

  <Accordion title="How soon after an access will I see the event?">
    Within 2 business days of the access. Configure any SIEM alerting or scheduled exports with a matching lookback window rather than assuming real-time arrival.
  </Accordion>

  <Accordion title="How do I know which request an anthropic_access event refers to?">
    Use the `resource_details.id` field. It contains the same message ID (`msg_...`) that the [Messages API](https://platform.claude.com/docs/en/api/messages/create) returns in the `id` field of every response body. To make this useful, log `id` in your own systems alongside your internal metadata, such as the application, end user, or conversation that produced the request. When an event arrives, join its `resource_details.id` against your logs to identify exactly which request was viewed.
  </Accordion>

  <Accordion title="How does Access Transparency relate to CMEK?">
    Access Transparency does not require CMEK. Attaching a key can turn it on. See [Access Transparency with customer-managed keys](https://platform.claude.com/docs/en/manage-claude/access-transparency#access-transparency-with-customer-managed-keys). With CMEK, safety preservation outside your key emits a separate `cmek_preserve` event on the same feed. See [CMEK content preservation](https://platform.claude.com/docs/en/manage-claude/access-transparency#cmek-content-preservation) and [Limited preservation outside your key](https://platform.claude.com/docs/en/manage-claude/cmek-data-retention#limited-preservation-outside-your-key).
  </Accordion>

  <Accordion title="How can I tell that my Access Transparency record has not been altered?">
    Verify your organization’s transparency log (beta): an append-only, signed record of your Access Transparency events, with inclusion and consistency proofs you check on your own infrastructure. See [Verify Access Transparency events with the transparency log](https://platform.claude.com/docs/en/manage-claude/access-transparency-log).
  </Accordion>

  <Accordion title="How do I request Access Transparency?">
    Contact your Anthropic account representative.
  </Accordion>
</AccordionGroup>

## Related resources

* [Verify Access Transparency events with the transparency log (beta)](https://platform.claude.com/docs/en/manage-claude/access-transparency-log)
* [Compliance API overview](https://platform.claude.com/docs/en/manage-claude/compliance-api)
* [Activity Feed](https://platform.claude.com/docs/en/manage-claude/compliance-activity-feed)
* [API and data retention](https://platform.claude.com/docs/en/manage-claude/api-and-data-retention)
* [Customer-managed encryption keys (CMEK)](https://platform.claude.com/docs/en/manage-claude/cmek)
* [Enterprise Frontier Safeguards](https://platform.claude.com/docs/en/manage-claude/enterprise-frontier-safeguards/overview)
* [Claude Code data usage](https://code.claude.com/docs/en/data-usage)
* [Trust Center](https://trust.anthropic.com/resources)