---
title: Verify Access Transparency events with the transparency log
url: https://platform.claude.com/docs/en/manage-claude/access-transparency-log
description: Use signed checkpoints and Merkle proofs from the Compliance API to verify that no Access Transparency event was removed or altered after it was committed to the log.
featureMetadata:
  status: beta
---

Learn how to cryptographically verify that no [Access Transparency](https://platform.claude.com/docs/en/manage-claude/access-transparency) event was removed or altered after it was committed to your organization’s transparency log.

<Note>
  The transparency log is in beta, and its endpoints and response shapes can change during the beta. It is part of Access Transparency, which is available to eligible customers (see [Access Transparency](https://platform.claude.com/docs/en/manage-claude/access-transparency)). Anthropic maintains one for your organization once Access Transparency is enabled. You read it through the Compliance API with the same key and scope you use for the [Activity Feed](https://platform.claude.com/docs/en/manage-claude/compliance-activity-feed).

  Your log is created when the first Access Transparency event is recorded for your organization after enablement. Until then, every transparency log endpoint returns `404`.

  If you already run `axt-verify` on a schedule, see [Upgrade for a new leaf version](https://platform.claude.com/docs/en/manage-claude/access-transparency-log#upgrade-for-a-new-leaf-version).

  The transparency log is provided for your information. It is not designed or certified to satisfy any security, privacy, or regulatory requirement. You are responsible for determining whether it fits your own obligations.
</Note>

## How the transparency log works

A transparency log is a technique for making a record tamper-evident. Entries are only ever appended. Each time the log grows, its operator signs a short statement, called a checkpoint, that commits to every entry so far through a Merkle tree hash. Anyone who keeps a checkpoint can later demand proof that the current log still contains everything that checkpoint covered, unchanged and in the same order. Removing or rewriting an entry therefore cannot go unnoticed by a verifier who kept a checkpoint that covered that entry. Certificate Transparency and the Go module checksum database are built on the same technique. [C2SP tlog-tiles](https://c2sp.org/tlog-tiles) is an open specification for serving such a log as signed checkpoints plus static, cacheable tiles of hashes and entries, so that clients can fetch the hashes and compute every proof themselves.

When Access Transparency is enabled, Anthropic maintains a transparency log for your organization. It is an append-only, cryptographically signed record of Access Transparency events (`anthropic_access` and `cmek_preserve`). Each such event recorded for your organization after the log was created is appended to it. The log follows the C2SP tlog-tiles format, so tooling built for that standard can parse its checkpoints, tiles, and proofs.

* **One log for each organization.** Each organization’s log has a fixed origin string: `axt.anthropic.com/<your organization UUID>`. The origin never changes for the life of the organization.
* **Every new event becomes a leaf.** When an Access Transparency event becomes eligible to appear on your Activity Feed, it is first appended to your log as a leaf, and only then served on the feed. A leaf is a deterministic serialization of the event’s documented fields. The event on your feed carries `transparency_log_leaf_index`, its zero-based position in your log.
* **Checkpoints commit to the whole history.** The log is a Merkle tree. Whenever it grows, Anthropic publishes a signed checkpoint. A checkpoint is a short text document that states the log’s origin, its current size, and the root hash that commits to every leaf. Each checkpoint carries a signature from one or more of the log’s signing keys.
* **Two proofs follow.** An inclusion proof shows that a specific event is present at its position under a checkpoint. A consistency proof shows that a later checkpoint is an append-only extension of an earlier one you saved, so nothing between them was removed or changed.
* **Verification keys are served in-band.** The [verifier keys endpoint](https://platform.claude.com/docs/en/manage-claude/access-transparency-log#read-the-verifier-keys) returns the public keys that sign checkpoints. In a planned key rotation, the new key is added to that list before it starts signing, and earlier keys stay listed. Checkpoints you already hold therefore keep verifying.

### What the transparency log proves

* The leaf fields of an event you hold (listed in [How an event becomes a leaf](https://platform.claude.com/docs/en/manage-claude/access-transparency-log#how-an-event-becomes-a-leaf)) are, byte for byte, what Anthropic committed to the log.
* The log for your organization only ever grows. Verification against a checkpoint you hold fails if an event committed to the log is later deleted or rewritten there. It also fails if you are served a different history from the one you were served before.
* New entries can only be appended. An event cannot be inserted into history you have already verified.

### What it does not prove or change

* It does not prove that every access was recorded, or that a recorded event accurately describes the access. It proves only that what Anthropic committed to the log has not changed since.
* It does not change [what Access Transparency covers](https://platform.claude.com/docs/en/manage-claude/access-transparency#what-access-transparency-covers) or when events arrive.
* Served fields that no [leaf version](https://platform.claude.com/docs/en/manage-claude/access-transparency-log#how-an-event-becomes-a-leaf) includes, such as `workspace_uuid`, are not covered by the proof. A field added to events later is covered only once a leaf version includes it.
* An inclusion proof speaks for an event you were served. It does not by itself prove that the feed listed every leaf the log holds. The log’s [entry bundles](https://platform.claude.com/docs/en/manage-claude/access-transparency-log#read-an-entry-bundle) contain every leaf, so you can read the complete set of committed events directly when you need it.
* The presence of `transparency_log_leaf_index` on an event is a pointer, not a proof. Always verify inclusion before treating an event as committed in the log.
* The protection against a rewritten history comes from the checkpoints you keep. A checkpoint’s signature by a key listed in [Published key fingerprints](https://platform.claude.com/docs/en/manage-claude/access-transparency-log#published-key-fingerprints) proves that it came from Anthropic’s log. A consistency proof from the checkpoint you saved last time proves that the history you already observed only grew.

## Before you start

You need:

* A Compliance Access Key with the `read:compliance_activities` scope, the same key and scope you use for the [Activity Feed](https://platform.claude.com/docs/en/manage-claude/compliance-activity-feed). A parent-organization key can read each enrolled child organization’s log by naming the child organization on every request.
* Your organization’s UUID. Find it on the [Organization](https://platform.claude.com/settings/organization) page (`platform.claude.com/settings/organization`) in the Claude Console. It is the same value the Activity Feed serves as `organization_uuid`, but take it from the Console. This value is what makes a checkpoint yours, so it must not come from the API you are verifying. You derive your log’s origin from it as `axt.anthropic.com/<organization UUID>`. Derive this string yourself. Do not read it from an API response.
* Somewhere durable to keep the last checkpoint you verified. That saved checkpoint is what turns “the log is consistent today” into “the log has been consistent since you started watching.”

## Timing

* **Events:** Access Transparency events appear on your Activity Feed within 2 business days of the access. An event enters the log only once it is eligible to be served, so the log never reveals an event early. Because the log is written before the feed serves the event, an entry can briefly appear in the log before its event appears on your feed. That gap is not a discrepancy.
* **Checkpoints:** A new checkpoint is published whenever your log grows.
* **Inclusion proofs:** A proof for a newly served event is available once a checkpoint covering the event’s position is published, normally very shortly after the event appears. If you request one sooner, you receive a `404` and retry after a short delay.
* **Verification cadence:** Run your verification at least daily. Hourly is reasonable.
* **Disenrollment:** If your organization stops using Access Transparency, nothing is deleted. Your log stays readable through the same endpoints. If Access Transparency is enabled again later, the same log continues.

## Retention and deletion

* **Transparency log:** Anthropic does not delete entries from your log, and the log has no expiry. It is kept if your organization stops using Access Transparency and after your organization is deleted, because removing entries is the change the log exists to detect. [Entry bundles](https://platform.claude.com/docs/en/manage-claude/access-transparency-log#read-an-entry-bundle) hold the [leaf fields](https://platform.claude.com/docs/en/manage-claude/access-transparency-log#how-an-event-becomes-a-leaf) of each event, so those fields are kept for as long as the log is.
* **Activity Feed:** Access Transparency events on the Activity Feed follow the feed’s retention. Activities are retained for 6 years. See [Query the Activity Feed](https://platform.claude.com/docs/en/manage-claude/compliance-activity-feed).
* **No deletion by you:** The transparency log endpoints are read-only. There is no way to delete or amend an entry.

## Transparency log endpoints

Six read-only endpoints are served under `https://api.anthropic.com/v1/compliance/transparency_log/`:

| Endpoint | Returns |
| ----- | ----- |
| [`GET /checkpoint`](https://platform.claude.com/docs/en/manage-claude/access-transparency-log#read-the-latest-checkpoint) | The latest signed checkpoint |
| [`GET /keys`](https://platform.claude.com/docs/en/manage-claude/access-transparency-log#read-the-verifier-keys) | The verifier key set |
| [`GET /inclusion`](https://platform.claude.com/docs/en/manage-claude/access-transparency-log#fetch-an-inclusion-proof) | An inclusion proof for one event |
| [`GET /consistency`](https://platform.claude.com/docs/en/manage-claude/access-transparency-log#fetch-a-consistency-proof) | A consistency proof from a checkpoint you hold to the latest one |
| [`GET /tile/{level}/{index}`](https://platform.claude.com/docs/en/manage-claude/access-transparency-log#read-a-hash-tile) | A Merkle hash tile |
| [`GET /tile/entries/{index}`](https://platform.claude.com/docs/en/manage-claude/access-transparency-log#read-an-entry-bundle) | An entry bundle of leaf bytes |

Checkpoints, tiles, and entry bundles follow the C2SP tlog-tiles wire format exactly. The two proof endpoints are conveniences: every proof is also computable from tiles, so you never have to trust a proof endpoint’s output. You verify the hashes it returns against a signed checkpoint.

### Authentication and scoping

Send your Compliance Access Key in the `x-api-key` header and the `anthropic-version` header, as for every Compliance API request (see [Versioning](https://platform.claude.com/docs/en/manage-claude/compliance-api#versioning)). The Compliance API must be enabled for your organization.

There is no separate transparency log permission. Any key that can read your organization’s Activity Feed, for your organization or its parent, can read your whole log, including the event fields in its entry bundles.

Every request reads exactly one organization’s log:

* An organization-level key reads its own organization’s log. The `organization_id` query parameter is optional. If present, it must name the key’s own organization.
* A parent-organization-level key must pass `organization_id`, naming one child organization.
* `organization_id` accepts the `org_...` tagged ID or the organization UUID.

With a valid key, a `404` can mean that there is no log this key can read. An organization outside the key’s scope, a nonexistent organization, and an organization whose log has not been created yet are deliberately indistinguishable. The log of an organization that has since stopped using Access Transparency is not this case: it continues to be served.

### Errors

Errors use the standard Compliance API JSON error envelope on every endpoint, including the text and binary ones. See [Handle Compliance API errors](https://platform.claude.com/docs/en/manage-claude/compliance-errors) for the envelope and the shared error types.

| Status | Meaning on this surface |
| ----- | ----- |
| `400` | One of these is true:- The `anthropic-version` value is empty or is not an available version.
- `organization_id` is malformed, or is omitted with a parent-organization key.
- A query parameter is unknown, or one of the endpoint’s own parameters is not valid.
- The Compliance API is not enabled.
- The Compliance API is enabled for your organization but not for its parent, and the key covers the whole parent organization. See [Key not restricted to the organization](https://platform.claude.com/docs/en/manage-claude/compliance-errors#key-not-restricted-to-the-organization). |
| `401` | The key is invalid, deactivated, or expired. See [401 Unauthorized](https://platform.claude.com/docs/en/manage-claude/compliance-errors#401-unauthorized). |
| `403` | The key lacks the required scope. See [Insufficient scope: Activity Feed](https://platform.claude.com/docs/en/manage-claude/compliance-errors#insufficient-scope-activity-feed). |
| `404` | No key was sent, or the key is not a Compliance Access Key or Console Admin API key. See [Request not authenticated](https://platform.claude.com/docs/en/manage-claude/compliance-errors#request-not-authenticated). A valid key gets this error if it has no log to read or the requested position is not available. |
| `429` | Rate limited. These endpoints share the Compliance API’s rate limit for each parent organization. Honor `retry-after`. See [429 Too Many Requests](https://platform.claude.com/docs/en/manage-claude/compliance-errors#429-too-many-requests). |
| `503` | The log is temporarily unavailable. Retry with backoff. |

### Caching

Responses are cacheable only by the requesting client. `Cache-Control` always includes `private`, and responses carry `Vary: x-api-key`. Do not put a shared cache in front of these endpoints. Full tiles and full entry bundles never change and are served with `Cache-Control: private, max-age=604800, immutable`. Everything else, including checkpoints, proofs, keys, partial tiles, and errors, is served with `Cache-Control: private, no-store`.

### Read the latest checkpoint

`GET /v1/compliance/transparency_log/checkpoint`

```bash
curl --fail-with-body -sS \
  "https://api.anthropic.com/v1/compliance/transparency_log/checkpoint" \
  -H "x-api-key: $ANTHROPIC_COMPLIANCE_ACCESS_KEY" \
  -H "anthropic-version: 2026-10-21"
```

The response is `text/plain`: a C2SP [signed note](https://c2sp.org/signed-note). The body lines are the origin, the tree size in decimal, and the base64 root hash. After a blank line, there is one signature line for each key that signed the checkpoint. A signature line starts with an em dash (U+2014), names the origin, and ends with a base64 value. The values in this example are illustrative, and it shows only one signature line:

```text wrap
axt.anthropic.com/25f6429a-3293-49bf-afed-cb312911554b
1207
C6C4HzGRqDNlbu54LWCvpDX0NcB5DRTmLcjM4u5vWUI=

— axt.anthropic.com/25f6429a-3293-49bf-afed-cb312911554b q83vATBFAiEAvL8m…(base64)…
```

* Decode the base64 value of a signature line. The first 4 bytes are the signing key’s `key_hash`, which tells you which entry in the [verifier key set](https://platform.claude.com/docs/en/manage-claude/access-transparency-log#read-the-verifier-keys) to verify with. The remaining bytes are the signature.

* The signature covers the note body: every byte before the blank line, including the body’s trailing newline. Its form depends on the key’s `algorithm`:

  * `ecdsa_p256_sha256`: an ASN.1 DER ECDSA P-256 signature over the SHA-256 of the note body
  * `ml_dsa_65`: an ML-DSA-65 signature ([FIPS 204](https://csrc.nist.gov/pubs/fips/204/final)) over the note body with an empty context string

* A checkpoint can carry additional lines after the root hash. Ignore lines you do not understand. They are covered by the signature.

* Ignore a signature line whose name is not your origin or whose key hash you do not hold.

* Never cache a checkpoint. A stale one hides the log’s current size, so newly served events look uncovered.

### Read the verifier keys

`GET /v1/compliance/transparency_log/keys`

```bash
curl --fail-with-body -sS \
  "https://api.anthropic.com/v1/compliance/transparency_log/keys" \
  -H "x-api-key: $ANTHROPIC_COMPLIANCE_ACCESS_KEY" \
  -H "anthropic-version: 2026-10-21"
```

```json
{
  "type": "transparency_log_keys",
  "origin": "axt.anthropic.com/25f6429a-3293-49bf-afed-cb312911554b",
  "log_keys": [
    {
      "verifier_key": "axt.anthropic.com/25f6429a-3293-49bf-afed-cb312911554b+<key_hash>+<base64 key>",
      "key_hash": "<8 lowercase hex digits>",
      "fingerprint": "<64 lowercase hex digits>",
      "algorithm": "ecdsa_p256_sha256",
      "public_key": "<base64 DER SubjectPublicKeyInfo>"
    }
  ]
}
```

| Field | Type | Description |
| ----- | ----- | ----- |
| `type` | string | Always `transparency_log_keys` |
| `origin` | string | The origin line every checkpoint of this log carries. Informational: compare checkpoints against the origin you derive yourself, not against this field |
| `log_keys` | array | The ECDSA keys, then the keys of other algorithms. For each algorithm, the key that signs new checkpoints comes first. The rest follow, newest first. Never empty |
| `log_keys[].verifier_key` | string | The key as a C2SP note-verifier string, `<origin>+<key_hash>+<base64 key>` |
| `log_keys[].key_hash` | string | Eight lowercase hex digits. The 4-byte selector that matches this key to a checkpoint’s signature line. It is the first 4 bytes of `fingerprint` and is not an identity |
| `log_keys[].fingerprint` | string | 64 lowercase hex digits: the SHA-256 of the DER `SubjectPublicKeyInfo` |
| `log_keys[].algorithm` | string | The key type, such as `ecdsa_p256_sha256` or `ml_dsa_65`. Skip a key whose algorithm you do not support |
| `log_keys[].public_key` | string | The public key as base64 DER `SubjectPublicKeyInfo` |

The base64 part of `verifier_key` decodes to a type identifier followed by the DER-encoded public key:

* `ecdsa_p256_sha256`: The type identifier is the byte `0x02`. Any tlog-tiles tooling that supports ECDSA note keys, such as the Go `github.com/transparency-dev/formats` module, accepts the string.
* `ml_dsa_65`: The type identifier is the byte `0xff` followed by the text `axt.anthropic.com/ml-dsa-65`.

The `key_hash` covers only the key bytes: it is the first 4 bytes of SHA-256 over the DER `SubjectPublicKeyInfo`, which is the rule the ECDSA note-verifier encoding uses. It is not the name-dependent key ID that the base signed-note format defines for Ed25519 keys, so it does not change with the origin. A valid signature by a key listed in [Published key fingerprints](https://platform.claude.com/docs/en/manage-claude/access-transparency-log#published-key-fingerprints) proves the checkpoint came from Anthropic’s transparency log service. The origin line inside the signed checkpoint is what binds it to your organization. That is why you compare that line against the origin you derive yourself.

Keys can change:

* A rotation is a cutover. From some checkpoint on, the new key signs new checkpoints in place of the key it replaces.
* Anthropic can also add a key beside the current one. `log_keys` lists that key after it starts signing.
* In a planned rotation, the new key appears in `log_keys` before it signs anything, and earlier keys stay listed. A checkpoint you saved before the rotation therefore keeps verifying.
* A verifier can fetch the key set on every run or hold it locally. A verifier that holds it locally re-reads this endpoint when it meets a signature whose `key_hash` it does not hold.

#### Published key fingerprints

Anthropic publishes the fingerprint of every key that signs checkpoints here, outside the API. This lets you check a key you hold locally against a source the serving path cannot alter. The key you hold might come from an earlier `GET /keys` response or from tooling that pins the key.

| Key hash | SHA-256 fingerprint | Algorithm | Signing since | Status |
| ----- | ----- | ----- | ----- | ----- |
| `1dff5fe4` | `1dff5fe420d49743fe444a04fc17f818eea856699dec2ebbc24df15602c74a58` | `ecdsa_p256_sha256` | 2026-08-17 | Current signing key |
| `acf4766b` | `acf4766bb0f726acbfadbd97c1234eaafdc2ff8442dbc7e56f4b8ac8528d336a` | `ml_dsa_65` | 2027-02-05 | Signs alongside `1dff5fe4` from 2027-02-05 |

Checkpoints the log serves from February 5, 2027, have two signatures: one from the ECDSA key and one from the ML-DSA-65 key. Earlier checkpoints have only the ECDSA signature. `log_keys` lists the ML-DSA-65 key once it starts signing. What to do depends on how you verify:

* **You run `axt-verify`:** You have nothing to do. It checks the signatures from the keys that your release has built in.
* **You maintain your own verifier:** It must accept a checkpoint with more than one signature line. It must also skip a key whose `algorithm` it does not support before it parses the `verifier_key`. Make any changes it needs before February 5, 2027. If your verifier supports ML-DSA-65, require that signature too. Before February 12, 2027, accept a checkpoint without it.

These rules apply to every key:

* **New keys:** Anthropic announces a planned new key in this table at least 30 days before the key signs its first checkpoint. In a planned rotation, `log_keys` also lists it during that time.
* **Retired keys:** They stay listed with their service dates.
* **Unlisted keys:** A key that does not appear in this table is not legitimate, whatever `GET /keys` returns.
* **Failed checks:** Treat a checkpoint that fails the signature check in [Verify your log](https://platform.claude.com/docs/en/manage-claude/access-transparency-log#verify-your-log) as a verification failure. Report it to your Anthropic account representative or [Anthropic support](https://support.claude.com).

When a new key replaces the ECDSA key, Anthropic does all of this on the same date, the switch date:

* It starts signing with the new key.
* It publishes the `axt-verify` release that carries the new key. Each release has its keys built in and never reads a key from the API (see [Verify with axt-verify](https://platform.claude.com/docs/en/manage-claude/access-transparency-log#verify-with-axt-verify)).
* It reissues every organization’s latest checkpoint under the new key. This includes logs that have not grown.

Upgrade `axt-verify` on the switch date. A release that does not carry the key in use fails with exit status `1`. The failure clears after you run the matching release. If you maintain your own verifier, add the new fingerprint and its switch date before that date.

### Fetch an inclusion proof

`GET /v1/compliance/transparency_log/inclusion?leaf_index={index}`

| Parameter | Type | Description |
| ----- | ----- | ----- |
| `leaf_index` | integer, required | The event’s position in the log: the `transparency_log_leaf_index` the Activity Feed served on the event. Must be zero or greater |
| `organization_id` | string, optional | See [Authentication and scoping](https://platform.claude.com/docs/en/manage-claude/access-transparency-log#authentication-and-scoping) |

```bash
curl --fail-with-body -sS -G \
  "https://api.anthropic.com/v1/compliance/transparency_log/inclusion" \
  --data-urlencode "leaf_index=41" \
  -H "x-api-key: $ANTHROPIC_COMPLIANCE_ACCESS_KEY" \
  -H "anthropic-version: 2026-10-21"
```

```json
{
  "type": "transparency_log_inclusion_proof",
  "leaf_index": 41,
  "hashes": [
    "mUdyOWMp0zXIq0CDMvSYDUSBl9yAvnTZzdm51RwWpUM=",
    "yR6tDHkAhKvdQSLqQATVjXOo4GM3FDyiKF2XCKTtMUI=",
    "..."
  ],
  "checkpoint": "axt.anthropic.com/25f6429a-3293-49bf-afed-cb312911554b\n42\nCsRlS31ITFHrX9GR5XjyPw8n0MkfrB8Yh2UDHl3Lr3E=\n\n— axt.anthropic.com/25f6429a-3293-49bf-afed-cb312911554b q83vATBEAiB0…(base64)…\n"
}
```

| Field | Type | Description |
| ----- | ----- | ----- |
| `type` | string | Always `transparency_log_inclusion_proof` |
| `leaf_index` | integer | The event’s position in the log, echoed from the request |
| `hashes` | array of strings | The base64 sibling hashes of the audit path, ordered from the leaf up to the root |
| `checkpoint` | string | The latest signed checkpoint, the one the proof verifies against. It carries the tree size |

There is no lookup by activity ID. You always hold the index, because it arrives on the event, and you check the proof against the event bytes you fetched from the feed.

A `404` means the latest published checkpoint does not cover the supplied position:

* For an index you read off a served event, this is transient. A covering checkpoint is published shortly, so retry after a short delay.
* The same `404` answers any other uncovered position, such as an index the feed never served. For such a position there is no promise that a covering checkpoint is ever published. The response does not say which case you are in.

A `leaf_index` that is missing or is not a non-negative integer returns `400`.

### Fetch a consistency proof

`GET /v1/compliance/transparency_log/consistency?from={size}`

| Parameter | Type | Description |
| ----- | ----- | ----- |
| `from` | integer, required | The tree size of the earlier checkpoint you hold. Must be at least 1 and at most the latest checkpoint’s tree size |
| `organization_id` | string, optional | See [Authentication and scoping](https://platform.claude.com/docs/en/manage-claude/access-transparency-log#authentication-and-scoping) |

```bash
curl --fail-with-body -sS -G \
  "https://api.anthropic.com/v1/compliance/transparency_log/consistency" \
  --data-urlencode "from=1180" \
  -H "x-api-key: $ANTHROPIC_COMPLIANCE_ACCESS_KEY" \
  -H "anthropic-version: 2026-10-21"
```

```json
{
  "type": "transparency_log_consistency_proof",
  "hashes": [
    "dGw0aPzu2N0pdc4C5ZAvNIbkXF7J6F9ZQLkPpV6v8Vg=",
    "9PSWm1T9RUmhjF6z6YQzB9CW6E2m2n3mK0aVgqf5Qm0=",
    "..."
  ],
  "checkpoint": "axt.anthropic.com/25f6429a-3293-49bf-afed-cb312911554b\n1207\nC6C4HzGRqDNlbu54LWCvpDX0NcB5DRTmLcjM4u5vWUI=\n\n— axt.anthropic.com/25f6429a-3293-49bf-afed-cb312911554b q83vATBFAiEAvL8m…(base64)…\n"
}
```

| Field | Type | Description |
| ----- | ----- | ----- |
| `type` | string | Always `transparency_log_consistency_proof` |
| `hashes` | array of strings | The base64 proof hashes, in RFC 9162 order |
| `checkpoint` | string | The latest signed checkpoint, the one the proof extends to. It carries the tree size |

* The proof always extends to the latest published checkpoint. This API never serves historical checkpoints: you keep the ones you are served.
* A `from` equal to the latest checkpoint’s tree size returns the empty proof.
* A held checkpoint of tree size 0 needs no consistency proof, because every log extends the empty log. Adopt the latest checkpoint directly in that case.
* A `from` less than 1, or greater than the latest checkpoint’s tree size, returns `400`.
* If the log can no longer prove that it extends a checkpoint it once signed for you, treat that as a verification failure, not a usage error.

### Read a hash tile

`GET /v1/compliance/transparency_log/tile/{level}/{index}`

Returns `application/octet-stream`: concatenated 32-byte SHA-256 hashes, as tlog-tiles specifies. Tile addressing follows tlog-tiles exactly, including the `{level}` and `{index}` path grammar, the `x001/234` index form for large trees, and the partial-tile suffix `.p/{width}`. Hash tiles are the unit from which tlog-tiles clients compute proofs themselves.

* Full tiles are immutable and are served with `Cache-Control: private, max-age=604800, immutable`.
* Partial tiles are superseded as the tree grows and are served with `Cache-Control: private, no-store`. Once a tile fills, a request for its earlier partial form can return `404` even though the full tile exists. Falling back from the partial tile to the full tile is the client’s job, as tlog-tiles specifies, and standard clients already do it.
* A malformed `level`, `index`, or partial-tile width returns `400`. A tile position beyond the current tree size returns `404`.

### Read an entry bundle

`GET /v1/compliance/transparency_log/tile/entries/{index}`

Returns `application/octet-stream`: consecutive leaf entries, each prefixed with its big-endian `uint16` length, as tlog-tiles specifies. Entry bundles contain event plaintext: the [canonical bytes](https://platform.claude.com/docs/en/manage-claude/access-transparency-log#how-an-event-becomes-a-leaf) of each Access Transparency event. That is why the whole surface requires the Activity Feed’s scope. Addressing, the partial form, caching, and errors are identical to hash tiles.

## The `transparency_log_leaf_index` field on Activity Feed events

`anthropic_access` and `cmek_preserve` events on `GET /v1/compliance/activities` carry `transparency_log_leaf_index`, an integer, whenever the event has a leaf. Other activity types never carry it.

* **The key is absent, not `null`, when the event has no leaf.** A robust verifier treats an absent key and a `null` value the same way.
* **An event is served without `transparency_log_leaf_index` in only two cases.** The first is while your organization is not enrolled in Access Transparency, that is, before enrollment or between an un-enrollment and a re-enrollment. The second is when the event was recorded before your organization’s log was created. For an organization enrolled before the transparency log was introduced, that includes its earlier history. Once your log exists and while you are enrolled, every event is appended to the log before the feed serves it. If a fault prevents the feed from obtaining the index, the feed delays the event rather than serving it without one. The event is not lost: it is already in the log and appears on the feed, index included, once the fault is remediated. An index-less event is not expected when it is dated after your log was created and falls inside a period when you were enrolled.
* **A present index is a pointer, not a proof.** Verify inclusion before treating the event as committed in the log. The anomaly worth escalating is a present index whose inclusion proof still cannot be fetched long after a covering checkpoint should have been published.
* The index is assigned when the event is appended to the log and is not one of the fields that make up the leaf.

## How an event becomes a leaf

A leaf entry is one schema-version byte followed by canonical JSON of that version’s fields. The JSON follows [RFC 8785](https://www.rfc-editor.org/rfc/rfc8785) (JSON Canonicalization Scheme), and the fields are taken from the event exactly as the Activity Feed serves it.

A leaf version is a fixed set of fields, and each field is either required or optional.

Version `0x01` has 11 required fields and no optional field:

* `id`, `type`, `created_at`, `accessed_at`, `organization_id`, `organization_uuid`, `workspace_id`, `accessor_department`, and `reason_code`
* `actor`, with its nested `type` and `email_address`
* `resource_details`, with its nested `type`, `id`, and `parent`

Version `0x02` has the same 11 required fields and one optional field:

* `user_profile_id`, the ID of the [user profile](https://platform.claude.com/docs/en/api/beta/user_profiles) the accessed or preserved data was created under

Once your log starts writing a version, it writes every new leaf under that version until it starts writing the next one, even when the event has none of the version’s optional fields. [Upgrade for a new leaf version](https://platform.claude.com/docs/en/manage-claude/access-transparency-log#upgrade-for-a-new-leaf-version) says when your log can start writing a new version. A leaf never changes once it is written, so it keeps its version for good. One log can therefore hold leaves of more than one version. Nothing the Activity Feed or the proof endpoints serve says which version a leaf has (only the leaf’s own bytes in an [entry bundle](https://platform.claude.com/docs/en/manage-claude/access-transparency-log#read-an-entry-bundle) do), and you do not need to know: the last of the following rules says which entries to rebuild for an event.

The rules:

* Served fields outside a version’s set, such as `workspace_uuid` and `transparency_log_leaf_index` itself, are ignored.

* A required field that the served event omits, or serves as `null`, enters the leaf as `null`. An empty string is distinct from `null`.

* An optional field enters the leaf only when the served event has it as a string, the empty string included, and it enters as that string. When the served event omits it or serves it as `null`, the leaf has no such key at all. An optional field is never `null` in a leaf. Reject a served event that has any other JSON value for an optional field.

* `actor` and `resource_details` are objects with exactly their documented keys when the served event carries them. `actor.email_address` and `resource_details.parent` are always `null`. When the served event omits one of these objects or serves it as `null`, the whole value is `null` in the leaf, not an object of `null` fields. Many access events carry no `resource_details`.

* String values, including both timestamps and `reason_code`, are taken byte for byte as served. If you re-derive a timestamp from another representation, reproduce the served rendering exactly:

  * RFC 3339 UTC with a `Z` suffix.
  * `created_at` has no fractional digits when its microseconds are zero, and exactly six otherwise.
  * `accessed_at` has zero, three, six, or nine fractional digits, the shortest that preserves its nanoseconds exactly.

* Canonical JSON means object keys sorted, no insignificant whitespace, and minimal string escaping. No numbers appear anywhere in the leaf.

* The leaf hash is RFC 6962’s `SHA-256(0x00 || entry)`. Interior nodes hash as `SHA-256(0x01 || left || right)`.

* A verifier that reads leaf entries, for example from an [entry bundle](https://platform.claude.com/docs/en/manage-claude/access-transparency-log#read-an-entry-bundle), rejects an unknown version byte, and a leaf whose `type` is not one of the two Access Transparency types. New fields, new event types, and rule changes ship under a new version byte. Existing leaves never re-hash.

* Rebuild a served event’s entry under each leaf version whose fields include every optional field the served event has as a string (every version, when it has none), and under no other version. The event verifies if its inclusion proof matches the leaf hash of any one of them. If an optional field is removed from, added to, or changed in the event you are served, the event fails verification on any verifier that rebuilds a leaf version with that field, whichever leaf the log holds.

For example, this access event as the Activity Feed serves it:

```json
{
  "id": "activity_01GPXmAhizavrUuoXNn3tzeA",
  "type": "anthropic_access",
  "created_at": "2025-07-08T18:40:00Z",
  "accessed_at": "2025-07-08T18:39:58Z",
  "organization_id": "org_015gtSHLz269eTwgrH8NX5yk",
  "organization_uuid": "25f6429a-3293-49bf-afed-cb312911554b",
  "workspace_id": "wrkspc_01PaGUP2rbg1XDh7Z9W1CEpd",
  "workspace_uuid": "b6ce2143-1083-d4a7-247c-17530f55a076",
  "accessor_department": "Trust & Safety",
  "reason_code": "safety_review",
  "actor": { "type": "anthropic_actor", "email_address": null },
  "resource_details": { "type": "message", "id": "msg_01HXAMPLE12345678" },
  "transparency_log_leaf_index": 17
}
```

becomes this canonical JSON. It has exactly the 11 required keys, sorted, on one line. `workspace_uuid` and `transparency_log_leaf_index` drop out, and `resource_details.parent`, absent from the served event, enters as `null`:

```json
{"accessed_at":"2025-07-08T18:39:58Z","accessor_department":"Trust & Safety","actor":{"email_address":null,"type":"anthropic_actor"},"created_at":"2025-07-08T18:40:00Z","id":"activity_01GPXmAhizavrUuoXNn3tzeA","organization_id":"org_015gtSHLz269eTwgrH8NX5yk","organization_uuid":"25f6429a-3293-49bf-afed-cb312911554b","reason_code":"safety_review","resource_details":{"id":"msg_01HXAMPLE12345678","parent":null,"type":"message"},"type":"anthropic_access","workspace_id":"wrkspc_01PaGUP2rbg1XDh7Z9W1CEpd"}
```

This event has no optional field, so its version `0x02` and version `0x01` entries hold the same JSON and differ only in the first byte. The version `0x02` entry is the byte `0x02` followed by those UTF-8 bytes. Its leaf hash, `SHA-256(0x00 || entry)`, is `1iKC1LbEakcNTfp8OwW4LtItQu4+/K/pzaDDLVIA5XE=` in base64. The version `0x01` entry is the byte `0x01` followed by the same bytes, with leaf hash `6ro7vTcFq+sYDZiiGvZaFetUIoMSLig3DGDrCKK1HFU=`.

The same event served with an optional field, here `"user_profile_id": "uprof_01H7Z9W1CEpdPaGUP2rbg1XD"`, has 12 keys in its version `0x02` JSON. The optional key sorts with the others, between `type` and `workspace_id`:

```json
{"accessed_at":"2025-07-08T18:39:58Z","accessor_department":"Trust & Safety","actor":{"email_address":null,"type":"anthropic_actor"},"created_at":"2025-07-08T18:40:00Z","id":"activity_01GPXmAhizavrUuoXNn3tzeA","organization_id":"org_015gtSHLz269eTwgrH8NX5yk","organization_uuid":"25f6429a-3293-49bf-afed-cb312911554b","reason_code":"safety_review","resource_details":{"id":"msg_01HXAMPLE12345678","parent":null,"type":"message"},"type":"anthropic_access","user_profile_id":"uprof_01H7Z9W1CEpdPaGUP2rbg1XD","workspace_id":"wrkspc_01PaGUP2rbg1XDh7Z9W1CEpd"}
```

Its version `0x02` entry, the only one to rebuild, is the byte `0x02` followed by those UTF-8 bytes, with leaf hash `onAlpkDfdXmHPvbffiTpHAgBacf/mJCzTfNDibDrYp4=`. Use these three hashes as test vectors for your own canonicalization code.

## Verify your log

Verification runs on your own infrastructure. Everything the API returns is untrusted until it verifies against two things you hold yourself. The first is the origin you derive from your organization UUID. The second is the checkpoint you saved on your last run. A complete verification run does the following, in order:

1. Fetch the [verifier key set](https://platform.claude.com/docs/en/manage-claude/access-transparency-log#read-the-verifier-keys). Compute each key’s fingerprint yourself as the SHA-256 of its base64-decoded `public_key`. Keep only the keys whose algorithm you support and whose fingerprint appears in [Published key fingerprints](https://platform.claude.com/docs/en/manage-claude/access-transparency-log#published-key-fingerprints). Keep each key’s dates from that table too.

2. Establish the latest checkpoint. On the first run, fetch it from the [checkpoint endpoint](https://platform.claude.com/docs/en/manage-claude/access-transparency-log#read-the-latest-checkpoint). On every later run, request a [consistency proof](https://platform.claude.com/docs/en/manage-claude/access-transparency-log#fetch-a-consistency-proof) from the tree size you saved. The response carries the latest checkpoint together with the proof.

3. Check the checkpoint’s origin line first. Compare its first line, byte for byte, with the origin you derived. Reject any checkpoint whose origin differs, before doing anything else.

4. Verify the checkpoint’s signatures. The required keys are the ones that [Published key fingerprints](https://platform.claude.com/docs/en/manage-claude/access-transparency-log#published-key-fingerprints) lists as signing on the date of the fetch, whatever the key set contains. Leave out a key whose algorithm you do not support. Before February 12, 2027, also leave out the ML-DSA-65 key. On the switch date of a planned rotation, require the old ECDSA key or the new one, whichever the checkpoint names.

   * **A newly fetched checkpoint** needs a valid signature from every required key. Find the signature line named for your origin whose first 4 decoded bytes equal the key’s `key_hash`. Verify the remaining bytes with that key’s `public_key`, as [Read the latest checkpoint](https://platform.claude.com/docs/en/manage-claude/access-transparency-log#read-the-latest-checkpoint) describes.
   * **A checkpoint you saved earlier** needs only one valid signature from a key that was signing when you saved it.

   Reject a newly fetched checkpoint in any of these cases:

   * A required key is missing from the key set.
   * A required key has no signature line, or its signature does not verify.
   * No key is required (for example, because you support none of the algorithms).

5. Prove append-only. If the new tree size is smaller than the one you saved, fail. If it is equal, the root hashes must match. If it is larger, verify the RFC 9162 consistency proof from your saved size and root hash to the new size and root hash.

6. Prove each event is included. Read every Access Transparency event the Activity Feed serves. For each new one, rebuild each [leaf to rebuild for it](https://platform.claude.com/docs/en/manage-claude/access-transparency-log#how-an-event-becomes-a-leaf), hash each, and fetch its [inclusion proof](https://platform.claude.com/docs/en/manage-claude/access-transparency-log#fetch-an-inclusion-proof). Walk the audit path from each leaf hash at the event’s index up to the checkpoint’s root hash. The event verifies if one of them reproduces the root hash. If none does, the event you were served is not the event the log committed. The proof response can carry a different checkpoint from the one you hold. Check its origin line and signatures (steps 3 and 4), and link it into your history with a consistency proof (step 5), before you verify anything against it.

7. Re-check what you saw before. Whenever you read an event again, it must be served with the same index and the same leaf bytes as when you verified it. No event may lose the index it had, and while you are enrolled no event may newly appear without one. The events served without an index on your first run are your pre-log history. A run that re-reads only recent events re-checks only those. To re-check older ones, verify the copies you kept (step 8) again.

8. Save the checkpoint you verified and a record of each event you verified. They are your evidence and your starting point for the next run.

### Upgrade for a new leaf version

Each `axt-verify` release rebuilds only [leaf versions](https://platform.claude.com/docs/en/manage-claude/access-transparency-log#how-an-event-becomes-a-leaf) that were defined when it was released. Assume that your log can start writing a new version at any time once a release that rebuilds it is published. Install that release as soon as it is published.

| Leaf version | `axt-verify` releases that rebuild it |
| ----- | ----- |
| `0x01` | Every release |
| `0x02` | `v0.2.0` and later |

`axt-verify version` prints the release you run. A new installation gets the newest release. If the table’s last row does not include your release, upgrade to a release in that row. If none is published yet, upgrade as soon as one is:

1. Install the newest release the way you installed before (the `go install` line in [Verify with axt-verify](https://platform.claude.com/docs/en/manage-claude/access-transparency-log#verify-with-axt-verify)).
2. Keep running it as before: same `--org`, same `--state` file, same schedule.

What to expect:

* **Before your log starts writing the new version.** The newer release verifies your log as before, because it also rebuilds the earlier leaf versions.
* **After your log starts writing the new version, on a release that does not rebuild it.** The release reports every event whose leaf has that version as a verification failure, with exit status `1`, even when the event has none of the version’s optional fields. Leaves of the versions your release rebuilds are not affected. They verify as they did before. The failures clear once you run a release that rebuilds the version on the same `--state` file, and the append-only check continues from where your last run ended.
* **If you return to an earlier release.** Do not give an earlier release a state file that a newer release has saved. The earlier release reports every event that was waiting for a checkpoint as a verification failure. If you may need to return to the earlier release, copy the state file before the first run of the newer one, and give the earlier release that copy.

A verifier you maintain yourself needs a new version’s fields, and the rule for which entries to rebuild, from [How an event becomes a leaf](https://platform.claude.com/docs/en/manage-claude/access-transparency-log#how-an-event-becomes-a-leaf) before your log starts writing that version.

### Verify with axt-verify

If you already run `axt-verify` on a schedule, read [Upgrade for a new leaf version](https://platform.claude.com/docs/en/manage-claude/access-transparency-log#upgrade-for-a-new-leaf-version) first.

[`axt-verify`](https://github.com/anthropics/axt-verify) is Anthropic’s open-source verifier for this log. It is a single Go binary that you run on your own infrastructure. Each release has one or more log signing keys from [Published key fingerprints](https://platform.claude.com/docs/en/manage-claude/access-transparency-log#published-key-fingerprints) built in, so it never asks the API which key to trust. When Anthropic rotates a key, you upgrade to the release that carries the new one on the switch date. `axt-verify` derives your origin from the organization UUID you pass with `--org`, which is the one you took from the Console in [Before you start](https://platform.claude.com/docs/en/manage-claude/access-transparency-log#before-you-begin). It rejects any checkpoint whose origin line differs.

Install it with Go 1.27 or newer. It reads your Compliance Access Key from the `ANTHROPIC_COMPLIANCE_ACCESS_KEY` environment variable, never from a flag or a file. The `run` command is the one to schedule:

```bash
go install github.com/anthropics/axt-verify/cmd/axt-verify@latest

export ANTHROPIC_COMPLIANCE_ACCESS_KEY="<your Compliance Access Key>"
axt-verify --org 25f6429a-3293-49bf-afed-cb312911554b \
  --state /var/lib/axt-verify/25f6429a-3293-49bf-afed-cb312911554b.state \
  run
```

Each `run` fetches the latest checkpoint and verifies its signature and origin line. It then proves the log is an append-only extension of the checkpoint the previous run saved. Next it pages through the Access Transparency events on your Activity Feed. It starts 7 days (by `created_at`) before the newest event the previous run read, so that events listed late or out of order are still picked up. It rebuilds each [leaf to rebuild for the event](https://platform.claude.com/docs/en/manage-claude/access-transparency-log#how-an-event-becomes-a-leaf), verifies an inclusion proof against them, and compares any event it verified before against what it recorded then. Finally, it saves the new checkpoint and its progress to the `--state` file, which the next run starts from. Run it at least daily. Hourly is reasonable. With a parent-organization key, run one copy for each child organization, each with its own `--org` and `--state` file. Each child organization’s UUID also comes from the Claude Console, not from the Compliance API responses you are verifying. To find it, switch to the child organization in the account menu at the bottom of the Console sidebar, then open the [Organization](https://platform.claude.com/settings/organization) page (`platform.claude.com/settings/organization`). You can also find it in your parent organization’s list of organizations in the Console. `axt-verify checkpoint` does only the checkpoint and append-only steps. `axt-verify events FILE` verifies events you already hold, such as an auditor’s sample or your own export. It proves that each event in the file is still committed in the log under the current checkpoint. It does not read the feed or touch the state file.

One limit follows from that window: `run` re-reads only the last 7 days of events, so it re-checks recently served events (step 7), not your whole history. Keep the events you export (see [Keep your own checkpoint archive](https://platform.claude.com/docs/en/manage-claude/access-transparency-log#keep-your-own-checkpoint-archive)). `axt-verify events FILE` proves at any later date that those copies are still committed in the log, but it does not re-read the feed. To detect an older event removed from or rewritten on the feed, re-export that range from the Activity Feed and compare it with the copies you kept. You can also verify the re-export itself with `axt-verify events FILE`. The 7-day overlap is longer than the feed’s 2-business-day delivery time, so a late-arriving event still falls inside a later run’s window. `--overlap` changes the duration if you need to.

If you need your own implementation instead, follow the preceding checklist with a tlog-tiles library that supports ECDSA note keys.

### Interpret the result

`axt-verify` prints your origin, the tree size and root hash of the checkpoint it verified, the tree size the append-only check started from, and a count of events by outcome. Pass `--json` to get the same report as one JSON object on each line. Each event has one of four outcomes:

* **Verified:** a leaf rebuilt from the served event is committed at the event’s index in the signed log.
* **Pending:** the event’s index is beyond the latest published checkpoint. This is normal for a short time after an event appears. In `run`, `axt-verify` records the event, verifies it on a later run once a checkpoint covers it, and fails it if that takes longer than 24 hours. `events FILE` has no later run to settle it, so it waits up to a minute for a covering checkpoint to be published. If none arrives, it reports the event as not yet covered and ends with exit status `3`. Run it again later. If `events FILE` reports the same event as not yet covered on two runs at least a day apart, treat it as a verification failure and escalate as for exit status `1`.
* **Not logged:** the event was served without an index. An event is served without `transparency_log_leaf_index` only while your organization is not enrolled in Access Transparency, or when it was recorded before your organization’s log was created (see [The `transparency_log_leaf_index` field on Activity Feed events](https://platform.claude.com/docs/en/manage-claude/access-transparency-log#the-transparency-log-leaf-index-field-on-activity-feed-events)). `axt-verify` reports such events as not logged and does not fail the run on them. An index-less event is not expected when it is dated after your log was created and falls inside a period when you were enrolled. Review the not-logged list in the run’s summary or `--json` output rather than relying on the exit status alone.
* **Failed:** see exit status `1`.

The exit status tells your scheduler what occurred:

* **`0`:** Nothing failed. Not-logged events are reported, not failed, and so are pending events in `run`.

* **`1`:** A verification failure. If every new event fails because its inclusion proof does not reproduce the signed root hash, first rule out a release that does not rebuild your log’s newest leaf version, as that item in this list describes. If that is not the cause, and for any other failure, treat it as a security finding, not a transient error. Keep the state file and the output, and report it to your Anthropic account representative or [Anthropic support](https://support.claude.com). The causes are:

  * A checkpoint with the wrong origin or without a valid signature from every key built into your `axt-verify` release. On a signature failure, `axt-verify` prints the key hash of every signature on the served checkpoint. It also prints the key hash of the trusted key whose signature is missing or invalid. Each hash is 8 hex digits. Look for each hash in [Published key fingerprints](https://platform.claude.com/docs/en/manage-claude/access-transparency-log#published-key-fingerprints):

    * Find the ECDSA key that the table lists as signing on the date of the run. On the switch date of a planned rotation, use the old key or the new one, whichever the checkpoint names. If the checkpoint has that key’s hash and `axt-verify` prints a different ECDSA key as the one it trusts, install the release that carries the signing key.
    * In every other case, including a hash that is not listed there, the failure is a security finding. Checkpoints signed from February 5, 2027, also have the ML-DSA-65 key’s hash. That hash never explains this failure unless your release has that key built in.

  * A checkpoint that is not a well-formed signed note, for example one whose root hash is not 32 bytes.

  * A log that shrank, or that cannot prove it extends the checkpoint you saved. The output then carries both checkpoints and the proof, so the evidence stands on its own.

  * Two signed checkpoints for the same tree size with different root hashes. The output carries both checkpoints.

  * A checkpoint file passed with `--from` whose signature does not verify under the ECDSA key built into your `axt-verify` release. A `--from` or `--from-trusted` file whose origin is not yours also fails. For an archive signed before a key rotation, see [Keep your own checkpoint archive](https://platform.claude.com/docs/en/manage-claude/access-transparency-log#keep-your-own-checkpoint-archive).

  * An inclusion proof that does not reproduce the signed root hash for the event you were served. A release that does not rebuild a leaf version reports this for every event whose leaf has that version. If every new event fails this way at once, check first that you run the newest `axt-verify` release (see [Upgrade for a new leaf version](https://platform.claude.com/docs/en/manage-claude/access-transparency-log#upgrade-for-a-new-leaf-version)). If you do not, copy the state file, keep the copy and the output, and run the newest release on the original `--state` file. The failures clear once you run a release that rebuilds the version. If you already run the newest release, or the failures remain after you upgrade, it is a security finding.

  * An event inside the run’s window served differently from how an earlier run recorded it: different leaf bytes, a different index, or no index where it had one.

  * An event still pending 24 hours after the run first saw it.

  * A refused inclusion proof (`400`, `401`, or `403`) for an event the feed served you.

  * An inclusion proof returned for a different `leaf_index` from the one requested.

  * In `events FILE`, an event at an index the latest checkpoint already covered when the check started, for which no inclusion proof is served before the wait runs out.

  * An event whose `organization_uuid` is not the organization UUID you passed with `--org`. When a parent organization runs `events FILE` on an export that covers several child organizations, every other organization’s event fails this way, so split the export by organization first and verify each part with its own `--org`.

  * The same activity `id` at two different indices, or twice at one index with different content, within one run or one `events FILE` input.

  * An event whose leaf cannot be rebuilt: for example, a documented field that is not a string, a field name that appears twice, or a `type` that is missing or is an unrecognized variant of an Access Transparency type. `events FILE` skips rows of other activity types and does not fail them.

* **`2`:** A usage or configuration error. The causes are:

  * A missing or malformed flag.
  * No `ANTHROPIC_COMPLIANCE_ACCESS_KEY`.
  * A key the API rejects (`401` or `403`) before any checkpoint has verified.
  * A state file that cannot be read or belongs to another origin.

* **`3`:** The run could not complete. In `run`, what had already been verified is saved to the state file. Run again. The causes are:

  * An event in `events FILE` whose index no published checkpoint covered within the wait. For such an event the **Pending** outcome says when to stop re-running and escalate.
  * Network errors, rate limiting, or server errors that outlasted the retries.
  * An unexpected response.
  * A state or `--save` file that could not be written.

  An exit status `3` with `404` responses is expected until Anthropic has recorded a first Access Transparency event for your organization, because every transparency log endpoint returns `404` until that event creates the log. Escalate if the transparency log endpoints still return `404` more than a few days after your Activity Feed first shows an Access Transparency event, regardless of whether that event carries a `transparency_log_leaf_index`. That combination is not expected. Once a run has succeeded, escalate an exit status `3` that persists.

### Keep your own checkpoint archive

The strongest evidence you can hold is your own record of what the log said on a given day. `axt-verify --save FILE` writes the checkpoint a run verified, verbatim, and `--from FILE` on a later run makes the log prove it still extends that checkpoint. Archive a saved checkpoint in storage you control, for example daily. Months later, a [consistency proof](https://platform.claude.com/docs/en/manage-claude/access-transparency-log#fetch-a-consistency-proof) from that archived checkpoint’s tree size must still lead to whatever checkpoint the log serves, or verification fails. Earlier keys stay listed in the [verifier key set](https://platform.claude.com/docs/en/manage-claude/access-transparency-log#read-the-verifier-keys) after a planned rotation, so an archived checkpoint keeps verifying. With `axt-verify`, if the key that signed an archived checkpoint has since rotated out, pass that archive with `--from-trusted` instead of `--from`. Keep the events too. The Access Transparency events you export from the feed are valid input to `axt-verify events FILE`, which proves at any later date that those copies are still committed in the log under its current checkpoint. Because `events FILE` does not re-read the feed, your kept export is also the reference you compare a later re-export of the same range against.

## Frequently asked questions

<AccordionGroup>
  <Accordion title="Do I have to verify the transparency log?">
    No. Anthropic maintains the log for your organization whether anyone verifies it. Verification is how you check the log for yourself. An auditor can verify a sample of events you hand them with the same steps, given an API key with the Activity Feed scope.
  </Accordion>

  <Accordion title="Why did an inclusion proof return 404 for an event I was just served?">
    The event was served moments before a checkpoint covering its position was published. A covering checkpoint follows shortly, so retry after a short delay. An event whose proof is still unavailable a day later is the anomaly to escalate.
  </Accordion>

  <Accordion title="What happens when Anthropic rotates the signing key?">
    Anthropic announces a planned rotation and its switch date in [Published key fingerprints](https://platform.claude.com/docs/en/manage-claude/access-transparency-log#published-key-fingerprints) at least 30 days ahead. That section says what changes on the switch date and when to upgrade `axt-verify`. The effect on what you already have is as follows:

    * **Saved checkpoints:** They stay valid starting points. The append-only proof from a saved checkpoint to a new one does not depend on which key signed the saved one.
    * **Archived checkpoints:** They keep verifying against the [verifier key set](https://platform.claude.com/docs/en/manage-claude/access-transparency-log#read-the-verifier-keys) because earlier keys stay in it. With `axt-verify`, use `--from-trusted` for an archive that a retired key signed (see [Keep your own checkpoint archive](https://platform.claude.com/docs/en/manage-claude/access-transparency-log#keep-your-own-checkpoint-archive)).
    * **A verifier of your own that pins the published fingerprints:** It needs the new fingerprint and its switch date before that date.
    * **A verifier that holds the key set locally:** It fetches the set again when it meets a signature whose key hash it does not hold.

    A checkpoint commits to the whole history. Verify one checkpoint signed by the new key, and verify a consistency proof that leads to it from your saved checkpoint. Together, they also cover every earlier entry.
  </Accordion>

  <Accordion title="What is a leaf version, and do I need to track which one a leaf has?">
    A leaf version is the first byte of a leaf entry. It says which set of fields the leaf commits to (see [How an event becomes a leaf](https://platform.claude.com/docs/en/manage-claude/access-transparency-log#how-an-event-becomes-a-leaf)). You do not need to track it. Your log can hold leaves of more than one version, and a verifier rebuilds the entries that the last rule in that section names for an event, and accepts the event if its inclusion proof matches one. What you do need is an `axt-verify` release that rebuilds the newest version your log writes (see [Upgrade for a new leaf version](https://platform.claude.com/docs/en/manage-claude/access-transparency-log#upgrade-for-a-new-leaf-version)).
  </Accordion>

  <Accordion title="Can I compute proofs myself instead of calling the proof endpoints?">
    Yes. Hash tiles are the primary interface, and a tlog-tiles client that supports ECDSA note keys can compute inclusion and consistency proofs from them. The proof endpoints are a convenience. A generic client needs a thin wrapper to send the `x-api-key` and `anthropic-version` headers and, for a parent-organization key, the `organization_id` parameter.
  </Accordion>

  <Accordion title="What if my organization stops using Access Transparency?">
    Nothing is deleted. Your log stays readable and verifiable through the same endpoints, so keep verifying it as before. If your organization enables Access Transparency again later, the same log continues, and consistency proofs span the gap.
  </Accordion>

  <Accordion title="Can I verify all of my child organizations with one key?">
    Yes. A parent-organization key reads any enrolled child organization’s log by passing `organization_id`. Each child organization has its own log, origin, and saved checkpoint. Run a separate verification, with its own state, for each child organization.
  </Accordion>
</AccordionGroup>

## Related resources

* [Access Transparency](https://platform.claude.com/docs/en/manage-claude/access-transparency)
* [Query the Activity Feed](https://platform.claude.com/docs/en/manage-claude/compliance-activity-feed)
* [Compliance API overview](https://platform.claude.com/docs/en/manage-claude/compliance-api)
* [Handle Compliance API errors](https://platform.claude.com/docs/en/manage-claude/compliance-errors)
* [axt-verify](https://github.com/anthropics/axt-verify), Anthropic’s open-source verifier for the transparency log
* [C2SP tlog-tiles](https://c2sp.org/tlog-tiles) and [C2SP signed note](https://c2sp.org/signed-note), the wire formats for tiles, entry bundles, and checkpoints
* [RFC 9162](https://www.rfc-editor.org/rfc/rfc9162), the Merkle tree, inclusion proof, and consistency proof algorithms
* [RFC 8785](https://www.rfc-editor.org/rfc/rfc8785), the JSON Canonicalization Scheme used for leaves
