---
title: Customer-managed encryption keys
url: https://platform.claude.com/docs/en/manage-claude/cmek
description: Use a key you hold in your own cloud to encrypt data that Claude stores.
---

Ask Claude about this feature

```text
Read https://platform.claude.com/docs/en/manage-claude/cmek and explain customer-managed encryption keys
```

With customer-managed encryption keys (CMEK), you create a key in your own AWS KMS, Google Cloud KMS, or Azure Key Vault. Anthropic uses it to encrypt certain data at rest. The key stays under your control, so you can rotate it, audit its use, and remove Anthropic’s access.

## Choose your setup page

Choose the service that holds your key. [Claude Models on Google Cloud (Anthropic managed)](https://platform.claude.com/docs/en/build-with-claude/claude-models-on-google-cloud/anthropic-managed) uses Google Cloud KMS keys. Claude Platform on AWS uses AWS KMS but has its own page.

<CardGroup cols={2}>
  <Card title="AWS KMS" href="https://platform.claude.com/docs/en/manage-claude/cmek-aws-kms">
    For Claude Platform and Claude Enterprise.
  </Card>

  <Card title="Google Cloud KMS" href="https://platform.claude.com/docs/en/manage-claude/cmek-google-cloud-kms">
    For Claude Platform, Claude Enterprise, and Claude Models on Google Cloud (Anthropic managed).
  </Card>

  <Card title="Azure Key Vault" href="https://platform.claude.com/docs/en/manage-claude/cmek-azure-key-vault">
    For Claude Platform and Claude Enterprise.
  </Card>

  <Card title="Claude Platform on AWS" href="https://platform.claude.com/docs/en/manage-claude/cmek-claude-platform-on-aws">
    For organizations whose Claude Console sidebar shows **Account managed by AWS**.
  </Card>
</CardGroup>

On Claude Platform, you can also [add and attach an encryption key with the Admin API](https://platform.claude.com/docs/en/manage-claude/cmek-admin-api).

## Understand CMEK before you set it up

Which product you use decides what your key encrypts, what stays under Anthropic’s key, and which features turn off or change.

<CardGroup cols={2}>
  <Card title="How CMEK works" href="https://platform.claude.com/docs/en/manage-claude/cmek-how-it-works">
    How your key protects data, when it takes effect, and what you can see.
  </Card>

  <Card title="CMEK, data retention, and ZDR" href="https://platform.claude.com/docs/en/manage-claude/cmek-data-retention">
    Using a key with zero data retention (ZDR), and what Anthropic can preserve outside your key.
  </Card>

  <Card title="What CMEK covers on Claude Platform" href="https://platform.claude.com/docs/en/manage-claude/cmek-coverage-claude-platform">
    Look up a feature or a kind of data.
  </Card>

  <Card title="What CMEK covers on Claude Enterprise" href="https://platform.claude.com/docs/en/manage-claude/cmek-coverage-claude-enterprise">
    Look up a feature, and see what your users will notice.
  </Card>
</CardGroup>

## What you commit to

* Once you attach a key, you [can’t remove or replace it](https://platform.claude.com/docs/en/manage-claude/cmek-key-lifecycle#what-each-action-does).
* Your key protects only data written [after it takes effect](https://platform.claude.com/docs/en/manage-claude/cmek-how-it-works#when-your-key-takes-effect).
* If your key is deleted, Anthropic can’t recover the data it protects. Within about an hour of disabling your key, Anthropic can no longer decrypt that data. See [What each action does](https://platform.claude.com/docs/en/manage-claude/cmek-key-lifecycle#what-each-action-does).
* On Claude Platform, a workspace with a key [must retain data](https://platform.claude.com/docs/en/manage-claude/cmek-data-retention#data-retention).
* Attaching a key can turn on [Access Transparency](https://platform.claude.com/docs/en/manage-claude/access-transparency#access-transparency-with-customer-managed-keys) for your whole organization or one workspace.

## Who can use CMEK

CMEK is optional. To turn it on for an eligible organization, contact your Anthropic account team. You need one of these roles to set it up:

* Claude Platform: Organization Admin
* Claude Platform on AWS: Admin
* Claude Models on Google Cloud (Anthropic managed): [Claude Admin](https://platform.claude.com/docs/en/build-with-claude/claude-models-on-google-cloud/anthropic-managed#iam-roles) (`roles/claude.admin`)
* Claude Enterprise: Owner or Primary Owner

## After setup

* [What happens when you rotate, disable, or delete your encryption key](https://platform.claude.com/docs/en/manage-claude/cmek-key-lifecycle)
* [Troubleshoot CMEK](https://platform.claude.com/docs/en/manage-claude/cmek-troubleshooting)
