---
title: CMEK, data retention, and ZDR
url: https://platform.claude.com/docs/en/manage-claude/cmek-data-retention
description: Why a workspace with a key retains data, what that means for ZDR, and what Anthropic can preserve outside your key.
---

On Claude Platform, customer-managed encryption keys (CMEK) and [legacy zero data retention (Legacy ZDR)](https://platform.claude.com/docs/en/manage-claude/api-and-data-retention) can’t share a workspace. On Claude Enterprise, an organization can use CMEK and Claude Code ZDR together.

However, on Claude Platform you can attach a key to a workspace that uses [Enterprise Frontier Safeguards](https://platform.claude.com/docs/en/manage-claude/enterprise-frontier-safeguards/overview) (EFS). EFS is ZDR, and the workspace’s Sealed Safety Data is written to storage that you own. EFS is in beta. For the steps, see [Attach a customer-managed key](https://platform.claude.com/docs/en/manage-claude/enterprise-frontier-safeguards/customer-managed-keys#attach-a-customer-managed-key) in the EFS guide.

## A key needs a workspace that retains data

CMEK encrypts stored data, and under Legacy ZDR on Claude Platform, Anthropic doesn’t store your prompts or responses. With [Enterprise Frontier Safeguards](https://platform.claude.com/docs/en/manage-claude/enterprise-frontier-safeguards/overview) (EFS), Anthropic encrypts your Sealed Safety Data under your key before writing it to your bucket. So you can attach a key only to a workspace with **Standard data retention** (30 days) or one that uses EFS.

After you attach a key, you can’t turn off data retention for that workspace. To go back to a workspace that doesn’t retain data, create a new one and move your traffic to it.

## In a Legacy ZDR organization

A Legacy ZDR organization on Claude Platform can use CMEK in a workspace that you switch to **Standard data retention**. Your other workspaces keep Legacy ZDR.

<Warning>
  If you attach a key to the default workspace, you can’t turn off retention there, even for [requests from people who didn’t choose a workspace](https://platform.claude.com/docs/en/manage-claude/api-and-data-retention#retention-in-the-default-workspace).
</Warning>

To start, [choose your setup page](https://platform.claude.com/docs/en/manage-claude/cmek#set-it-up). In its attach step, you switch the workspace, attach your key, and accept the data retention terms.

## Limited preservation outside your key

In three narrow cases, Anthropic may preserve specific records under Anthropic-managed encryption:

* Where Anthropic is required by law to retain records (for example, material reported to NCMEC under 18 U.S.C. § 2258A)
* Exigent risk of serious harm (for example, CBRNE weapons development, offensive cyberattacks, or imminent threats of violence)
* Violations of Section D.4 of Anthropic’s [Commercial Terms of Service](https://www.anthropic.com/legal/commercial-terms) or equivalent terms in a customer’s other applicable agreement with Anthropic

Outside of [CSAM screening](https://support.claude.com/en/articles/9020328-csam-detection-and-reporting), preservation requires a human reviewer’s explicit decision and follows Anthropic’s [retention policy for commercial data](https://privacy.claude.com/en/articles/10023548-how-long-do-you-store-my-data). For every instance of preservation, a corresponding [Compliance API Activity Feed](https://platform.claude.com/docs/en/manage-claude/compliance-activity-feed) event is generated with a reason code conveying the purpose of the preservation. See [CMEK content preservation](https://platform.claude.com/docs/en/manage-claude/access-transparency#cmek-content-preservation) for details. Safety screening metadata is retained under Anthropic-managed encryption and remains readable after key revocation. These are records derived from Anthropic’s automated safety scans, such as pattern identifiers and match indicators, not conversation content.