---
title: How CMEK works
url: https://platform.claude.com/docs/en/manage-claude/cmek-how-it-works
description: How your key protects stored data, what one key covers, when it takes effect, and what you can see.
---

## Your key wraps the keys that encrypt your data

Anthropic encrypts your stored data with data keys. With customer-managed encryption keys (CMEK), your key encrypts, or wraps, those data keys. This is envelope encryption. To write or read data, Anthropic asks your key management service (KMS) to wrap or unwrap a data key.

Data keys cross between Anthropic and your cloud. Your key never leaves your KMS. Your data never goes to it.

<Frame>
  ![Your key stays in your cloud's KMS and wraps Anthropic's data keys, which encrypt your data. Your cloud can log each call.](https://platform.claude.com/docs/images/cmek/key-wrapping.svg)

  * Where each part lives
    * Your cloud
      * In your cloud
        * Your key in your KMS
        * Audit log
    * Anthropic
      * At Anthropic
        * Data keys
        * Your stored data
  * What moves between them
    * wraps and unwraps
      * From your key to the data keys
    * encrypt and decrypt
      * From the data keys to your stored data
    * calls can be logged
      * From your key to the audit log
</Frame>

Anthropic keeps no copy of your key. See [What each action does](https://platform.claude.com/docs/en/manage-claude/cmek-key-lifecycle#what-each-action-does).

## What one key protects

What one key protects depends on your product:

* **Claude Platform, Claude Platform on AWS, and Claude Models on Google Cloud (Anthropic managed):** A key protects a workspace, and one key can serve several workspaces.
* **Claude Enterprise:** A key protects the whole organization, which can have only one key.

[Which data your key protects](https://platform.claude.com/docs/en/manage-claude/cmek#what-cmek-protects) also depends on your product.

An AWS KMS key policy can [name workspaces](https://platform.claude.com/docs/en/manage-claude/cmek-aws-kms-workspaces) by their compartment IDs. A compartment ID is the UUID Anthropic gives each workspace for encryption, not the workspace ID that starts with `wrkspc_`.

## How your key is tied to your organization

Your key carries your Anthropic organization ID, which ties the key to your organization. Depending on your KMS, the ID goes in a key policy condition, a label, or a tag. [Your setup page](https://platform.claude.com/docs/en/manage-claude/cmek#set-it-up) shows where. On Claude Platform and Claude Enterprise, a key shared between organizations carries each organization’s ID.

A key without the ID fails Anthropic’s check when you click **Verify** (**Add** on Claude Enterprise).

On Claude Platform on AWS, the [key policy](https://platform.claude.com/docs/en/manage-claude/cmek-claude-platform-on-aws#prepare-the-key-policy) names your AWS account instead of your organization ID.

## Where your key lives

Your key lives in AWS KMS, Google Cloud KMS, or Azure Key Vault. Your provider might charge for it.

On Claude Platform and Claude Enterprise, Anthropic processes all encryption operations in US regions. Your key can be outside the US, at some cost in latency. [Each setup page](https://platform.claude.com/docs/en/manage-claude/cmek#set-it-up) names the lowest-latency regions.

## When your key takes effect

Your key protects only data written after it takes effect. Existing data (prior chats, files, and sessions) stays under Anthropic’s key and isn’t re-encrypted.

On Claude Platform and Claude Platform on AWS, a key attached to a workspace before its first request takes effect with that request. In a workspace in use, your key can take up to a day to take effect, and data written meanwhile stays under Anthropic’s key. That’s why Anthropic recommends a new workspace.

## What you can see

Your cloud’s audit log can record every operation Anthropic performs with your key. Where you have to turn that logging on, your setup page lists it as a prerequisite. In AWS CloudTrail, some entries are [expected errors](https://platform.claude.com/docs/en/manage-claude/cmek-troubleshooting#cloudtrail).

Changes to your CMEK configuration appear in the [Compliance API Activity Feed](https://platform.claude.com/docs/en/manage-claude/compliance-activity-feed). Key operations don’t.

## Latency and standards

Each wrap or unwrap is a round trip to your KMS, which can add a little latency to reading and writing stored data. For cryptographic standards such as FIPS, see the CMEK whitepaper in the [Trust Center](https://trust.anthropic.com/resources).

Next, read [what each key action does](https://platform.claude.com/docs/en/manage-claude/cmek-key-lifecycle#what-each-action-does).