---
title: What CMEK covers on Claude Enterprise
url: https://platform.claude.com/docs/en/manage-claude/cmek-coverage-claude-enterprise
description: Look up which Claude Enterprise data your key encrypts, what turns off or changes, and what stays under Anthropic's key.
---

For Claude Platform, see [What CMEK covers on Claude Platform](https://platform.claude.com/docs/en/manage-claude/cmek-coverage-claude-platform).

## Encrypted with your key

* Chat content, including skills and plugins. Skills that your connectors provide have two exceptions: cached skill lists and saved skill approvals. See [Encrypted with Anthropic’s key](https://platform.claude.com/docs/en/manage-claude/cmek-coverage-claude-enterprise#encrypted-with-anthropics-key).

* Chat attachments and project attachments.

* Artifact content in conversations and the **Artifacts** tab. For the standalone Claude Design app, see [Encrypted with Anthropic’s key](https://platform.claude.com/docs/en/manage-claude/cmek-coverage-claude-enterprise#encrypted-with-anthropics-key). Artifact content includes these types:

  * Claude Design
  * Claude Slides
  * Claude Docs
  * Claude Data
  * Claude Motion
  * Claude Sheets
  * Claude Whiteboards
  * Design systems, which are in beta

* Claude Code on the CLI, including message content.

* Cowork in Claude Desktop.

* Chats in the unified Claude experience on the web, in Claude Desktop, and in the mobile apps. The unified Claude experience brings chat and Cowork together.

* Office agents, including Claude for Outlook.

* Scheduled tasks in the unified Claude experience: each task’s name and instructions, and the content of its runs.

* Claude in Chrome.

* Claude Science, which is in beta.

* Plugin versions in the [Plugins API](https://platform.claude.com/docs/en/manage-claude/plugins-api#customer-managed-encryption-keys): each version’s display name, description, version number, release notes, files, and list of components, such as its skills and commands.

* Compliance API [local session transcripts](https://platform.claude.com/docs/en/manage-claude/compliance-sessions#retrieve-local-sessions) from sessions on users’ machines. If your key can’t be used, the messages endpoint returns [503 Service Unavailable](https://platform.claude.com/docs/en/manage-claude/compliance-errors#local-sessions-temporarily-unavailable) instead of transcript content. Session metadata is still listed.

* [Comments on Security posture attestations](https://platform.claude.com/docs/en/manage-claude/compliance-security-posture/attestation-retention#data-handling-settings), but not the rest of each attestation.

* Backups and snapshots, which inherit the key.

## Turned off or changed

Beta and research preview features might not be covered by customer-managed encryption keys (CMEK) and can break in CMEK organizations.

This list is not exhaustive. Review it with your team before you set up CMEK.

| Feature | What people see |
| ----- | ----- |
| Claude Code on the web | Off. Members can’t start new sessions, even if an owner turns the product on. |
| Claude Code Desktop | Off by default. An owner can turn Claude Code Desktop on for local sessions on the [Claude Code](https://claude.ai/admin-settings/claude-code) page under **Organization settings** in claude.ai. |
| [Code Review](https://code.claude.com/docs/en/code-review) | Off. Code Review doesn’t run on pull requests. |
| Artifact publishing and sharing | Changed. Artifacts can be shared within your organization, but not publicly. |
| Analytics: skills and connectors | Changed. Admin analytics for skills and connectors don’t include usage in chat, including chat in the unified Claude experience. They also hide the names of custom connectors and replace the names of custom skills and custom plugins with a placeholder. These changes apply in the claude.ai analytics dashboard and through the [Claude Enterprise Analytics API](https://platform.claude.com/docs/en/manage-claude/analytics-api). |
| Response ratings: thumbs up and thumbs down | Off. Members can’t rate Claude’s responses. |
| [Skill and plugin security scanning](https://platform.claude.com/docs/en/agents-and-tools/agent-skills/enterprise#skill-content-scanning) | Off. You can’t turn the setting on, and skills and plugins are installed without a scan. |
| [OpenTelemetry export](https://support.claude.com/en/articles/14477985-monitor-claude-cowork-activity-with-opentelemetry) from Cowork sessions in the cloud | Off. In the unified Claude experience, this includes cloud runs of scheduled tasks and the part of a chat that runs in the cloud. |
| Computer access | Off. You can’t turn the setting on. It lets Claude use a member’s computer in cloud runs of scheduled tasks and in chats on the web or in the mobile apps. The setting doesn’t govern chats in Claude Desktop on that computer. Claude in Chrome lets Claude use a member’s browser. You reach its setting from the [Claude in Chrome](https://claude.ai/admin-settings/browser-extension) item under **Organization settings** in claude.ai. |
| Claude in Slack | Off. Claude declines requests, even if an admin turns the product on. |
| Analytics: smart reports and contribution metrics | Off, regardless of your organization’s settings: [Claude smart reports](https://claude.ai/analytics/insights) and [Claude Code contribution metrics](https://claude.ai/analytics/claude-code) from GitHub. Contribution metrics are in beta. |
| Claude Security (beta) | Off, regardless of your organization’s settings. |

## Encrypted with Anthropic’s key

This data isn’t encrypted with your key. The features that store it stay available, except the standalone Claude Design app, which is retired. You can turn off some of these features in **Settings**.

| Data | Details |
| ----- | ----- |
| Existing data before key setup | Written before [your key takes effect](https://platform.claude.com/docs/en/manage-claude/cmek-how-it-works#when-your-key-takes-effect). |
| Search indexes from before key setup | Content indexed before your key takes effect stays under Anthropic’s key until it’s updated or deleted. Revoking your key doesn’t lock it. See [Search and your key](https://platform.claude.com/docs/en/manage-claude/cmek-coverage-claude-enterprise#search-and-your-key). |
| Standalone Claude Design app (retired) | Data from the standalone Claude Design app at claude.ai/design might not be encrypted under your key. For what happens to that data, see [Move from standalone Claude Design to Claude](https://support.claude.com/en/articles/17440474-move-from-standalone-claude-design-to-claude). Claude Design content in conversations and the **Artifacts** tab is encrypted under your key, as listed under [Encrypted with your key](https://platform.claude.com/docs/en/manage-claude/cmek-coverage-claude-enterprise#encrypted-with-your-key). |
| Personal preferences and Cowork Global instructions | Cowork **Global instructions** and the **Instructions for Claude** section of [Personal preferences](https://claude.ai/new#settings/account). These are set at the account level and shared across all of a user’s organizations. |
| Account data for users in your organization | Includes names, email addresses, profile pictures, and device names. |
| Cached lists of skills from connectors | If an owner [turns on skills from connectors](https://code.claude.com/docs/en/mcp#turn-on-skills-for-an-organization), Anthropic caches each connector’s list of skills. The list holds each skill’s frontmatter, such as its name and description, and the paths, sizes, and hashes of its files. |
| Saved approvals for skills from connectors | If skills from connectors are on, a user can select **Always allow** to let Claude load one. Anthropic saves that choice for the user, with the connector’s ID and the skill’s name and version. |
| Preserved records | Anthropic can preserve specific records [in three narrow cases](https://platform.claude.com/docs/en/manage-claude/cmek-data-retention#limited-preservation-outside-your-key). |
| Search terms in request URLs | [Some searches](https://platform.claude.com/docs/en/manage-claude/cmek-coverage-claude-enterprise#search-and-your-key) send the typed terms in the request URL, so they might be recorded in logs outside your key. |
| Claude Code telemetry | When Claude Code connects through an LLM gateway or proxy (a custom `ANTHROPIC_BASE_URL`), CMEK does not apply to Claude Code’s operational telemetry. To turn this telemetry off, set the `DISABLE_TELEMETRY` environment variable to `1`, as described under [Telemetry services](https://code.claude.com/docs/en/data-usage#telemetry-services) in the Claude Code documentation. |

### Search and your key

Your key takes effect up to a day after you add it. Chats and project files added or updated after that are indexed under your key.

The following content might be missing from search until it’s next updated:

* Content added on the day you add your key.
* Content added between key setup and December 10, 2026, if you added your key before that date.

Cowork sessions in the cloud, including cloud runs of scheduled tasks, aren’t indexed, so search matches only their titles.

Searches that send the typed terms in the request URL include:

* Search boxes that look up items such as projects, artifacts, or members by name, on the web and in the apps. The search panel in the mobile apps’ side menu is one of them.
* Chat search in Claude for iOS earlier than 1.260916 and Claude for Android earlier than 1.261123. Update those apps to keep chat search terms out of the URL.