---
title: What CMEK covers on Claude Platform
url: https://platform.claude.com/docs/en/manage-claude/cmek-coverage-claude-platform
description: Look up which Claude Platform data your key encrypts, what turns off or changes, and what stays under Anthropic's key.
---

For Claude Enterprise, see [What CMEK covers on Claude Enterprise](https://platform.claude.com/docs/en/manage-claude/cmek-coverage-claude-enterprise).

## Encrypted with your key

* Message content.
* Files and attachments, whether sent inline with a request or uploaded with the Files API.
* MCP and tool configuration.
* [Claude Managed Agents](https://platform.claude.com/docs/en/managed-agents/overview) (beta) data, including agent configurations, environments, webhooks, sessions and their events, [memory stores](https://platform.claude.com/docs/en/managed-agents/memory) (beta) and their memories and memory versions, and [dreams](https://platform.claude.com/docs/en/managed-agents/dreams) (research preview).
* [Organization webhooks](https://platform.claude.com/docs/en/manage-claude/organization-webhooks#if-your-default-workspace-uses-an-encryption-key) (beta): endpoint names, descriptions, and signing secrets, if your [Default Workspace](https://platform.claude.com/docs/en/manage-claude/workspaces#how-workspaces-work) uses a key.
* Batch API and Skills API data stored at rest.
* Tool data stored at rest by web search, web fetch, code execution, bash, text editor, MCP connector (beta), structured outputs, advisor tool (beta), computer use, browser use, and context management (beta).
* Backups and snapshots, which inherit the key.

## Turned off or changed

Beta and research preview features that aren’t listed on this page might not be covered by customer-managed encryption keys (CMEK).

This list is not exhaustive. Review it with your team before you set up CMEK.

| Feature | What changes |
| ----- | ----- |
| Playground in the Claude Console | **History** and **Share** are turned off in a workspace that uses your key. New prompts and responses aren’t saved in the browser. |
| Structured outputs, including `strict: true` on tools, with Claude Fable or Claude Mythos models | Turned off in CMEK organizations. With other models, data that structured outputs store at rest is [encrypted with your key](https://platform.claude.com/docs/en/manage-claude/cmek-coverage-claude-platform#encrypted-with-your-key). |
| [Organization webhooks](https://platform.claude.com/docs/en/manage-claude/organization-webhooks#if-your-default-workspace-uses-an-encryption-key) (beta) | Stay available on the Claude API. While Anthropic can’t use your Default Workspace’s key, organization webhook endpoints that depend on the key lose their events. |
| Zero data retention (ZDR) | You can attach a key only to a workspace with **Standard data retention** (30 days) or one that uses [Enterprise Frontier Safeguards](https://platform.claude.com/docs/en/manage-claude/enterprise-frontier-safeguards/overview) (beta). See [CMEK, data retention, and ZDR](https://platform.claude.com/docs/en/manage-claude/cmek-data-retention). |

## Encrypted with Anthropic’s key

The features that store this data stay available, but the data isn’t encrypted with your key. You can turn off some of these features in **Settings**.

| Data | Details |
| ----- | ----- |
| Existing data before key setup | Written before [your key takes effect](https://platform.claude.com/docs/en/manage-claude/cmek-how-it-works#when-your-key-takes-effect). |
| Data that isn’t at rest, and data with a TTL shorter than 24 hours | For example, cache. |
| Activity Feed, audit logs, and telemetry network traffic such as OpenTelemetry | Kept under Anthropic’s key so that you can maintain compliance even if your key can’t be used. |
| Claude Managed Agents (beta) [vault credential](https://platform.claude.com/docs/en/managed-agents/vaults) values, such as OAuth tokens and client secrets | Write-only and never returned in API responses. |
| [User profiles](https://platform.claude.com/docs/en/manage-claude/user-profiles) | Profile fields such as `name` and `metadata`. Don’t store sensitive personal data in profile `metadata`. |
| [Organization webhooks](https://platform.claude.com/docs/en/manage-claude/organization-webhooks#if-your-default-workspace-uses-an-encryption-key) (beta): endpoint URLs and event types | Every field other than the name, description, and signing secret. |
| Claude Console feedback | Ratings and comments that members choose to send with the **Feedback** option. No setting turns it off. |
| [OpenTelemetry destination](https://platform.claude.com/docs/en/manage-claude/opentelemetry/api#add-a-destination) settings, including the name, endpoint URLs, and request headers | Request header values are write-only and never returned in API responses. |
| Account data for users in your organization | Includes names, email addresses, and profile pictures. |
| Preserved records | Anthropic can preserve specific records [in three narrow cases](https://platform.claude.com/docs/en/manage-claude/cmek-data-retention#limited-preservation-outside-your-key). |
| Claude Code telemetry | When Claude Code connects through an LLM gateway or proxy (a custom `ANTHROPIC_BASE_URL`), CMEK does not apply to Claude Code’s operational telemetry. To turn this telemetry off, set the `DISABLE_TELEMETRY` environment variable to `1`, as described under [Telemetry services](https://code.claude.com/docs/en/data-usage#telemetry-services) in the Claude Code documentation. |
