---
title: Add and attach an encryption key with the Admin API
url: https://platform.claude.com/docs/en/manage-claude/cmek-admin-api
description: Create, validate, and attach a customer-managed encryption key with three Admin API calls.
---

Use the Admin API to create, validate, and attach a customer-managed encryption key (CMEK) on Claude Platform. On Claude Enterprise, Claude Platform on AWS, or [Claude Models on Google Cloud (Anthropic managed)](https://platform.claude.com/docs/en/build-with-claude/claude-models-on-google-cloud/anthropic-managed), [choose your setup page](https://platform.claude.com/docs/en/manage-claude/cmek#set-it-up) and follow its steps.

Creating an external key is what **Add key** does in the Claude Console, and validating it is what **Verify** does.

## Before you start

* CMEK is [turned on for your organization](https://platform.claude.com/docs/en/manage-claude/cmek#availability).
* The Compliance API is on, and Anthropic has [approved your organization for Access Transparency](https://platform.claude.com/docs/en/manage-claude/access-transparency#access-transparency-with-customer-managed-keys).
* You have an [access token with the `org:admin` scope](https://platform.claude.com/docs/en/manage-claude/admin-api-keys#get-a-token-with-the-org-admin-scope).
* You’ve created your key in [AWS KMS](https://platform.claude.com/docs/en/manage-claude/cmek-aws-kms#encryption-key-setup), [Google Cloud KMS](https://platform.claude.com/docs/en/manage-claude/cmek-google-cloud-kms#encryption-key-setup), or [Azure Key Vault](https://platform.claude.com/docs/en/manage-claude/cmek-azure-key-vault#encryption-key-setup), and kept the values the setup steps tell you to copy.
* You have a workspace that [retains data](https://platform.claude.com/docs/en/manage-claude/cmek-data-retention#data-retention), ideally a new one, because [existing data stays under Anthropic’s key](https://platform.claude.com/docs/en/manage-claude/cmek-how-it-works#when-your-key-takes-effect).

## Create, validate, and attach the key

Set `ANTHROPIC_AUTH_TOKEN` to your access token, and unset `ANTHROPIC_API_KEY`. When both are set, the SDK and the `ant` CLI send the API key.

<Steps>
  <Step title="Create the external key">
    <Tabs>
      <Tab title="AWS">
        Replace `<friendly-name>` with a display name and `<key-arn-from-create-key-step>` with the key ARN.

        <CodeGroup>
          ```bash cURL
          curl -sS "https://api.anthropic.com/v1/organizations/external_keys" \
            -H "authorization: Bearer $ANTHROPIC_AUTH_TOKEN" \
            -H "anthropic-version: 2026-10-21" \
            -H "content-type: application/json" \
            -d '{
              "display_name": "<friendly-name>",
              "geo": "us",
              "provider_config": {
                "type": "aws",
                "kms_arn": "<key-arn-from-create-key-step>"
              }
            }'
          ```

          ```bash CLI
          ant organization:external-keys create <<'YAML'
          display_name: "<friendly-name>"
          geo: us
          provider_config:
            type: aws
            kms_arn: "<key-arn-from-create-key-step>"
          YAML
          ```

          ```python Python
          client = anthropic.Anthropic()

          external_key = client.organization.external_keys.create(
              display_name="<friendly-name>",
              geo="us",
              provider_config={"type": "aws", "kms_arn": "<key-arn-from-create-key-step>"},
          )

          print(f"id: {external_key.id}")
          print(f"display_name: {external_key.display_name}")
          ```

          ```typescript TypeScript
          const client = new Anthropic();

          const externalKey = await client.organization.externalKeys.create({
            display_name: "<friendly-name>",
            geo: "us",
            provider_config: {
              type: "aws",
              kms_arn: "<key-arn-from-create-key-step>"
            }
          });

          console.log(`id: ${externalKey.id}`);
          console.log(`display_name: ${externalKey.display_name}`);
          ```

          ```csharp C#
          using Anthropic.Models.Organization.ExternalKeys;

          AnthropicClient client = new();

          var externalKey = await client.Organization.ExternalKeys.Create(new()
          {
              DisplayName = "<friendly-name>",
              Geo = Geo.Us,
              ProviderConfig = new AwsExternalKeyConfig
              {
                  KmsArn = "<key-arn-from-create-key-step>"
              }
          });

          Console.WriteLine($"id: {externalKey.ID}");
          Console.WriteLine($"display_name: {externalKey.DisplayName}");
          ```

          ```go Go
          client := anthropic.NewClient()

          externalKey, err := client.Organization.ExternalKeys.New(context.Background(), anthropic.OrganizationExternalKeyNewParams{
          	DisplayName: anthropic.String("<friendly-name>"),
          	Geo:         anthropic.OrganizationExternalKeyNewParamsGeoUs,
          	ProviderConfig: anthropic.OrganizationExternalKeyNewParamsProviderConfigUnion{
          		OfAWS: &anthropic.AWSExternalKeyConfigParam{
          			KMSARN: "<key-arn-from-create-key-step>",
          		},
          	},
          })
          if err != nil {
          	log.Fatal(err)
          }

          fmt.Printf("id: %s\n", externalKey.ID)
          fmt.Printf("display_name: %s\n", externalKey.DisplayName)
          ```

          ```java Java
          import com.anthropic.models.organization.externalkeys.AwsExternalKeyConfig;
          import com.anthropic.models.organization.externalkeys.ExternalKeyCreateParams;

          void main() {
              AnthropicClient client = AnthropicOkHttpClient.fromEnv();

              var params = ExternalKeyCreateParams.builder()
                  .displayName("<friendly-name>")
                  .geo(ExternalKeyCreateParams.Geo.US)
                  .providerConfig(AwsExternalKeyConfig.builder()
                      .kmsArn("<key-arn-from-create-key-step>")
                      .build())
                  .build();
              var externalKey = client.organization().externalKeys().create(params);

              IO.println("id: " + externalKey.id());
              IO.println("display_name: " + externalKey.displayName().orElseThrow());
          }
          ```

          ```php PHP
          use Anthropic\Organization\ExternalKeys\ExternalKeyCreateParams\Geo;
          // ...

          $client = new Client();

          $externalKey = $client->organization->externalKeys->create(
              displayName: '<friendly-name>',
              geo: Geo::US,
              providerConfig: [
                  'type' => 'aws',
                  'kmsARN' => '<key-arn-from-create-key-step>',
              ],
          );

          echo "id: {$externalKey->id}\n";
          echo "display_name: {$externalKey->displayName}\n";
          ```

          ```ruby Ruby
          client = Anthropic::Client.new

          external_key = client.organization.external_keys.create(
            display_name: "<friendly-name>",
            geo: :us,
            provider_config: {
              type: :aws,
              kms_arn: "<key-arn-from-create-key-step>"
            }
          )

          puts "id: #{external_key.id}"
          puts "display_name: #{external_key.display_name}"
          ```

          ```rust Rust
          // cargo add anthropic --features admin
          use anthropic::{
              Client,
              types::organization::external_keys::{AwsExternalKeyConfig, ExternalKeyCreateParams},
          };

          #[tokio::main]
          async fn main() -> anthropic::Result<()> {
              let client = Client::from_env()?;

              let config = AwsExternalKeyConfig::new("<key-arn-from-create-key-step>");
              let params = ExternalKeyCreateParams::new(config)
                  .display_name("<friendly-name>")
                  .geo("us");
              let external_key = client.organization().external_keys().create(params).await?;

              println!("id: {}", external_key.id);
              println!(
                  "display_name: {}",
                  external_key.display_name.as_deref().unwrap_or("none")
              );
              Ok(())
          }
          ```
        </CodeGroup>
      </Tab>

      <Tab title="Google Cloud">
        Replace `<friendly-name>` with a display name. Replace the value that starts with `projects/` with the full key resource name.

        <CodeGroup>
          ```bash cURL
          curl -sS "https://api.anthropic.com/v1/organizations/external_keys" \
            -H "authorization: Bearer $ANTHROPIC_AUTH_TOKEN" \
            -H "anthropic-version: 2026-10-21" \
            -H "content-type: application/json" \
            -d '{
              "display_name": "<friendly-name>",
              "geo": "us",
              "provider_config": {
                "type": "gcp",
                "key_name": "projects/<your-project-id>/locations/<region>/keyRings/<your-keyring-name>/cryptoKeys/<your-key-name>"
              }
            }'
          ```

          ```bash CLI
          ant organization:external-keys create <<'YAML'
          display_name: "<friendly-name>"
          geo: us
          provider_config:
            type: gcp
            key_name: "projects/<your-project-id>/locations/<region>/keyRings/<your-keyring-name>/cryptoKeys/<your-key-name>"
          YAML
          ```

          ```python Python
          client = anthropic.Anthropic()

          external_key = client.organization.external_keys.create(
              display_name="<friendly-name>",
              geo="us",
              provider_config={
                  "type": "gcp",
                  "key_name": "projects/<your-project-id>/locations/<region>/keyRings/<your-keyring-name>/cryptoKeys/<your-key-name>",
              },
          )

          print(f"id: {external_key.id}")
          print(f"display_name: {external_key.display_name}")
          ```

          ```typescript TypeScript
          const client = new Anthropic();

          const externalKey = await client.organization.externalKeys.create({
            display_name: "<friendly-name>",
            geo: "us",
            provider_config: {
              type: "gcp",
              key_name:
                "projects/<your-project-id>/locations/<region>/keyRings/<your-keyring-name>/cryptoKeys/<your-key-name>"
            }
          });

          console.log(`id: ${externalKey.id}`);
          console.log(`display_name: ${externalKey.display_name}`);
          ```

          ```csharp C#
          using Anthropic.Models.Organization.ExternalKeys;

          AnthropicClient client = new();

          var externalKey = await client.Organization.ExternalKeys.Create(new()
          {
              DisplayName = "<friendly-name>",
              Geo = Geo.Us,
              ProviderConfig = new GcpExternalKeyConfig
              {
                  KeyName = "projects/<your-project-id>/locations/<region>/keyRings/<your-keyring-name>/cryptoKeys/<your-key-name>"
              }
          });

          Console.WriteLine($"id: {externalKey.ID}");
          Console.WriteLine($"display_name: {externalKey.DisplayName}");
          ```

          ```go Go
          client := anthropic.NewClient()

          externalKey, err := client.Organization.ExternalKeys.New(context.Background(), anthropic.OrganizationExternalKeyNewParams{
          	DisplayName: anthropic.String("<friendly-name>"),
          	Geo:         anthropic.OrganizationExternalKeyNewParamsGeoUs,
          	ProviderConfig: anthropic.OrganizationExternalKeyNewParamsProviderConfigUnion{
          		OfGCP: &anthropic.GCPExternalKeyConfigParam{
          			KeyName: "projects/<your-project-id>/locations/<region>/keyRings/<your-keyring-name>/cryptoKeys/<your-key-name>",
          		},
          	},
          })
          if err != nil {
          	log.Fatal(err)
          }

          fmt.Printf("id: %s\n", externalKey.ID)
          fmt.Printf("display_name: %s\n", externalKey.DisplayName)
          ```

          ```java Java
          import com.anthropic.models.organization.externalkeys.ExternalKeyCreateParams;

          void main() {
              AnthropicClient client = AnthropicOkHttpClient.fromEnv();

              var params = ExternalKeyCreateParams.builder()
                  .displayName("<friendly-name>")
                  .geo(ExternalKeyCreateParams.Geo.US)
                  .gcpProviderConfig("projects/<your-project-id>/locations/<region>/keyRings/<your-keyring-name>/cryptoKeys/<your-key-name>")
                  .build();
              var externalKey = client.organization().externalKeys().create(params);

              IO.println("id: " + externalKey.id());
              IO.println("display_name: " + externalKey.displayName().orElseThrow());
          }
          ```

          ```php PHP
          use Anthropic\Organization\ExternalKeys\ExternalKeyCreateParams\Geo;
          // ...

          $client = new Client();

          $externalKey = $client->organization->externalKeys->create(
              displayName: '<friendly-name>',
              geo: Geo::US,
              providerConfig: [
                  'type' => 'gcp',
                  'keyName' => 'projects/<your-project-id>/locations/<region>/keyRings/<your-keyring-name>/cryptoKeys/<your-key-name>',
              ],
          );

          echo "id: {$externalKey->id}\n";
          echo "display_name: {$externalKey->displayName}\n";
          ```

          ```ruby Ruby
          client = Anthropic::Client.new

          external_key = client.organization.external_keys.create(
            display_name: "<friendly-name>",
            geo: :us,
            provider_config: {
              type: :gcp,
              key_name: "projects/<your-project-id>/locations/<region>/keyRings/<your-keyring-name>/cryptoKeys/<your-key-name>"
            }
          )

          puts "id: #{external_key.id}"
          puts "display_name: #{external_key.display_name}"
          ```

          ```rust Rust
          // cargo add anthropic --features admin
          use anthropic::{
              Client,
              types::organization::external_keys::{ExternalKeyCreateParams, GcpExternalKeyConfig},
          };

          #[tokio::main]
          async fn main() -> anthropic::Result<()> {
              let client = Client::from_env()?;

              let config = GcpExternalKeyConfig::new(
                  "projects/<your-project-id>/locations/<region>\
                   /keyRings/<your-keyring-name>/cryptoKeys/<your-key-name>",
              );
              let params = ExternalKeyCreateParams::new(config)
                  .display_name("<friendly-name>")
                  .geo("us");
              let external_key = client.organization().external_keys().create(params).await?;

              println!("id: {}", external_key.id);
              println!(
                  "display_name: {}",
                  external_key.display_name.as_deref().unwrap_or("none")
              );
              Ok(())
          }
          ```
        </CodeGroup>
      </Tab>

      <Tab title="Azure">
        Replace the placeholders:

        * `<friendly-name>`: a display name
        * `https://<your-vault-name>.vault.azure.net/`: the vault URI
        * `<your-key-name>`: the key name
        * `<your-tenant-id>`: the vault’s tenant ID

        <CodeGroup>
          ```bash cURL
          curl -sS "https://api.anthropic.com/v1/organizations/external_keys" \
            -H "authorization: Bearer $ANTHROPIC_AUTH_TOKEN" \
            -H "anthropic-version: 2026-10-21" \
            -H "content-type: application/json" \
            -d '{
              "display_name": "<friendly-name>",
              "geo": "us",
              "provider_config": {
                "type": "azure",
                "vault_uri": "https://<your-vault-name>.vault.azure.net/",
                "key_name": "<your-key-name>",
                "tenant_id": "<your-tenant-id>"
              }
            }'
          ```

          ```bash CLI
          ant organization:external-keys create <<'YAML'
          display_name: "<friendly-name>"
          geo: us
          provider_config:
            type: azure
            vault_uri: "https://<your-vault-name>.vault.azure.net/"
            key_name: "<your-key-name>"
            tenant_id: "<your-tenant-id>"
          YAML
          ```

          ```python Python
          client = anthropic.Anthropic()

          external_key = client.organization.external_keys.create(
              display_name="<friendly-name>",
              geo="us",
              provider_config={
                  "type": "azure",
                  "vault_uri": "https://<your-vault-name>.vault.azure.net/",
                  "key_name": "<your-key-name>",
                  "tenant_id": "<your-tenant-id>",
              },
          )

          print(f"id: {external_key.id}")
          print(f"display_name: {external_key.display_name}")
          ```

          ```typescript TypeScript
          const client = new Anthropic();

          const externalKey = await client.organization.externalKeys.create({
            display_name: "<friendly-name>",
            geo: "us",
            provider_config: {
              type: "azure",
              vault_uri: "https://<your-vault-name>.vault.azure.net/",
              key_name: "<your-key-name>",
              tenant_id: "<your-tenant-id>"
            }
          });

          console.log(`id: ${externalKey.id}`);
          console.log(`display_name: ${externalKey.display_name}`);
          ```

          ```csharp C#
          using Anthropic.Models.Organization.ExternalKeys;

          AnthropicClient client = new();

          var externalKey = await client.Organization.ExternalKeys.Create(new()
          {
              DisplayName = "<friendly-name>",
              Geo = Geo.Us,
              ProviderConfig = new AzureExternalKeyConfigParam
              {
                  VaultUri = "https://<your-vault-name>.vault.azure.net/",
                  KeyName = "<your-key-name>",
                  TenantID = "<your-tenant-id>"
              }
          });

          Console.WriteLine($"id: {externalKey.ID}");
          Console.WriteLine($"display_name: {externalKey.DisplayName}");
          ```

          ```go Go
          client := anthropic.NewClient()

          externalKey, err := client.Organization.ExternalKeys.New(context.Background(), anthropic.OrganizationExternalKeyNewParams{
          	DisplayName: anthropic.String("<friendly-name>"),
          	Geo:         anthropic.OrganizationExternalKeyNewParamsGeoUs,
          	ProviderConfig: anthropic.OrganizationExternalKeyNewParamsProviderConfigUnion{
          		OfAzure: &anthropic.AzureExternalKeyConfigParam{
          			VaultURI: "https://<your-vault-name>.vault.azure.net/",
          			KeyName:  "<your-key-name>",
          			TenantID: "<your-tenant-id>",
          		},
          	},
          })
          if err != nil {
          	log.Fatal(err)
          }

          fmt.Printf("id: %s\n", externalKey.ID)
          fmt.Printf("display_name: %s\n", externalKey.DisplayName)
          ```

          ```java Java
          import com.anthropic.models.organization.externalkeys.AzureExternalKeyConfigParam;
          import com.anthropic.models.organization.externalkeys.ExternalKeyCreateParams;

          void main() {
              AnthropicClient client = AnthropicOkHttpClient.fromEnv();

              var params = ExternalKeyCreateParams.builder()
                  .displayName("<friendly-name>")
                  .geo(ExternalKeyCreateParams.Geo.US)
                  .providerConfig(AzureExternalKeyConfigParam.builder()
                      .vaultUri("https://<your-vault-name>.vault.azure.net/")
                      .keyName("<your-key-name>")
                      .tenantId("<your-tenant-id>")
                      .build())
                  .build();
              var externalKey = client.organization().externalKeys().create(params);

              IO.println("id: " + externalKey.id());
              IO.println("display_name: " + externalKey.displayName().orElseThrow());
          }
          ```

          ```php PHP
          use Anthropic\Organization\ExternalKeys\ExternalKeyCreateParams\Geo;
          // ...

          $client = new Client();

          $externalKey = $client->organization->externalKeys->create(
              displayName: '<friendly-name>',
              geo: Geo::US,
              providerConfig: [
                  'type' => 'azure',
                  'vaultURI' => 'https://<your-vault-name>.vault.azure.net/',
                  'keyName' => '<your-key-name>',
                  'tenantID' => '<your-tenant-id>',
              ],
          );

          echo "id: {$externalKey->id}\n";
          echo "display_name: {$externalKey->displayName}\n";
          ```

          ```ruby Ruby
          client = Anthropic::Client.new

          external_key = client.organization.external_keys.create(
            display_name: "<friendly-name>",
            geo: :us,
            provider_config: {
              type: :azure,
              vault_uri: "https://<your-vault-name>.vault.azure.net/",
              key_name: "<your-key-name>",
              tenant_id: "<your-tenant-id>"
            }
          )

          puts "id: #{external_key.id}"
          puts "display_name: #{external_key.display_name}"
          ```

          ```rust Rust
          // cargo add anthropic --features admin
          use anthropic::{
              Client,
              types::organization::external_keys::{AzureExternalKeyConfigParam, ExternalKeyCreateParams},
          };

          #[tokio::main]
          async fn main() -> anthropic::Result<()> {
              let client = Client::from_env()?;

              let config = AzureExternalKeyConfigParam::builder()
                  .vault_uri("https://<your-vault-name>.vault.azure.net/")
                  .key_name("<your-key-name>")
                  .tenant_id("<your-tenant-id>")
                  .build();
              let params = ExternalKeyCreateParams::new(config)
                  .display_name("<friendly-name>")
                  .geo("us");
              let external_key = client.organization().external_keys().create(params).await?;

              println!("id: {}", external_key.id);
              println!(
                  "display_name: {}",
                  external_key.display_name.as_deref().unwrap_or("none")
              );
              Ok(())
          }
          ```
        </CodeGroup>
      </Tab>
    </Tabs>

    The `id` in the response is the external key ID. Copy it for the next two steps.

    ```json
    {
      "type": "external_key",
      "id": "ekey_<id>",
      "display_name": "<friendly-name>"
    }
    ```
  </Step>

  <Step title="Validate the key">
    Replace `ekey_<id>` with the external key ID.

    <CodeGroup>
      ```bash cURL
      curl -sS -X POST "https://api.anthropic.com/v1/organizations/external_keys/ekey_<id>/validate" \
        -H "authorization: Bearer $ANTHROPIC_AUTH_TOKEN" \
        -H "anthropic-version: 2026-10-21"
      ```

      ```bash CLI
      ant organization:external-keys validate --external-key-id "ekey_<id>"
      ```

      ```python Python
      client = anthropic.Anthropic()

      validation = client.organization.external_keys.validate("ekey_<id>")

      print(f"status: {validation.status}")
      print(f"error: {validation.error}")
      ```

      ```typescript TypeScript
      const client = new Anthropic();

      const validation = await client.organization.externalKeys.validate("ekey_<id>");

      console.log(`status: ${validation.status}`);
      console.log(`error: ${validation.error}`);
      ```

      ```csharp C#
      AnthropicClient client = new();

      var validation = await client.Organization.ExternalKeys.Validate("ekey_<id>");

      Console.WriteLine($"status: {validation.Status.Raw()}");
      Console.WriteLine($"error: {validation.Error}");
      ```

      ```go Go
      client := anthropic.NewClient()

      validation, err := client.Organization.ExternalKeys.Validate(context.Background(), "ekey_<id>")
      if err != nil {
      	log.Fatal(err)
      }

      fmt.Printf("status: %s\n", validation.Status)
      fmt.Printf("error: %s\n", validation.Error)
      ```

      ```java Java
      AnthropicClient client = AnthropicOkHttpClient.fromEnv();

      var validation = client.organization().externalKeys().validate("ekey_<id>");

      IO.println("status: " + validation.status().asString());
      IO.println("error: " + validation.error().orElse(""));
      ```

      ```php PHP
      $client = new Client();

      $validation = $client->organization->externalKeys->validate(
          externalKeyID: 'ekey_<id>',
      );

      echo "status: {$validation->status}\n";
      echo "error: {$validation->error}\n";
      ```

      ```ruby Ruby
      client = Anthropic::Client.new

      external_key_id = "ekey_<id>"
      validation = client.organization.external_keys.validate(external_key_id)

      puts "status: #{validation.status}"
      puts "error: #{validation.error}"
      ```

      ```rust Rust
      let client = Client::from_env()?;

      let external_keys = client.organization().external_keys();
      let validation = external_keys.validate("ekey_<id>").await?;

      println!("status: {}", validation.status);
      println!("error: {}", validation.error.as_deref().unwrap_or("none"));
      ```
    </CodeGroup>

    A successful response looks like this:

    ```json
    { "type": "external_key_validation", "status": "success", "error": null }
    ```

    If `status` is `failure`, the `error` field says why. See [Troubleshoot CMEK](https://platform.claude.com/docs/en/manage-claude/cmek-troubleshooting).
  </Step>

  <Step title="Attach the key to a workspace">
    <Warning>
      Attaching a key [can’t be undone](https://platform.claude.com/docs/en/manage-claude/cmek-key-lifecycle#what-each-action-does). If the key is deleted, Anthropic can’t recover the data it protects.
    </Warning>

    Replace `<workspace-id>` with the workspace ID, which starts with `wrkspc_`, and `ekey_<id>` with the external key ID.

    <CodeGroup>
      ```bash cURL
      curl -sS -X POST "https://api.anthropic.com/v1/organizations/workspaces/<workspace-id>" \
        -H "authorization: Bearer $ANTHROPIC_AUTH_TOKEN" \
        -H "anthropic-version: 2026-10-21" \
        -H "content-type: application/json" \
        -d '{
          "external_key_id": "ekey_<id>"
        }'
      ```

      ```bash CLI
      ant organization:workspaces update \
        --workspace-id "<workspace-id>" \
        --external-key-id "ekey_<id>"
      ```

      ```python Python
      client = anthropic.Anthropic()

      workspace = client.organization.workspaces.update(
          "<workspace-id>", external_key_id="ekey_<id>"
      )

      print(f"id: {workspace.id}")
      print(f"external_key_id: {workspace.external_key_id}")
      ```

      ```typescript TypeScript
      const client = new Anthropic();

      const workspace = await client.organization.workspaces.update("<workspace-id>", {
        external_key_id: "ekey_<id>"
      });

      console.log(`id: ${workspace.id}`);
      console.log(`external_key_id: ${workspace.external_key_id}`);
      ```

      ```csharp C#
      AnthropicClient client = new();

      var workspace = await client.Organization.Workspaces.Update("<workspace-id>", new()
      {
          ExternalKeyID = "ekey_<id>"
      });

      Console.WriteLine($"id: {workspace.ID}");
      Console.WriteLine($"external_key_id: {workspace.ExternalKeyID}");
      ```

      ```go Go
      client := anthropic.NewClient()

      workspace, err := client.Organization.Workspaces.Update(
      	context.Background(),
      	"<workspace-id>",
      	anthropic.OrganizationWorkspaceUpdateParams{
      		ExternalKeyID: anthropic.String("ekey_<id>"),
      	},
      )
      if err != nil {
      	log.Fatal(err)
      }

      fmt.Printf("id: %s\n", workspace.ID)
      fmt.Printf("external_key_id: %s\n", workspace.ExternalKeyID)
      ```

      ```java Java
      import com.anthropic.models.organization.workspaces.WorkspaceUpdateParams;

      void main() {
          AnthropicClient client = AnthropicOkHttpClient.fromEnv();

          var params = WorkspaceUpdateParams.builder()
              .externalKeyId("ekey_<id>")
              .build();
          var workspace = client.organization().workspaces().update("<workspace-id>", params);

          IO.println("id: " + workspace.id());
          IO.println("external_key_id: " + workspace.externalKeyId().orElseThrow());
      }
      ```

      ```php PHP
      $client = new Client();

      $workspace = $client->organization->workspaces->update(
          workspaceID: '<workspace-id>',
          externalKeyID: 'ekey_<id>',
      );

      echo "id: {$workspace->id}\n";
      echo "external_key_id: {$workspace->externalKeyID}\n";
      ```

      ```ruby Ruby
      client = Anthropic::Client.new

      workspace_id = "<workspace-id>"
      workspace = client.organization.workspaces.update(
        workspace_id,
        external_key_id: "ekey_<id>"
      )

      puts "id: #{workspace.id}"
      puts "external_key_id: #{workspace.external_key_id}"
      ```

      ```rust Rust
      let client = Client::from_env()?;

      let params = WorkspaceUpdateParams::new("<workspace-id>").external_key_id("ekey_<id>");
      let workspace = client.organization().workspaces().update(params).await?;

      println!("id: {}", workspace.id);
      println!(
          "external_key_id: {}",
          workspace.external_key_id.as_deref().unwrap_or("none")
      );
      ```
    </CodeGroup>

    The response shows the attached key’s ID in `external_key_id`. If the request is refused, see [Attaching or adding a key is refused](https://platform.claude.com/docs/en/manage-claude/cmek-troubleshooting#refused).
  </Step>
</Steps>