---
title: Limit an AWS KMS key to specific workspaces
url: https://platform.claude.com/docs/en/manage-claude/cmek-aws-kms-workspaces
description: Add a key policy condition that names the workspaces allowed to use your AWS KMS key.
---

The [key policy from setup](https://platform.claude.com/docs/en/manage-claude/cmek-aws-kms#key-policy) lets every workspace in your organization use the key. With this optional condition, a workspace that isn’t listed can’t use it.

Add a workspace’s [compartment ID](https://platform.claude.com/docs/en/manage-claude/cmek-how-it-works#what-one-key-protects) to the policy before you [attach the key](https://platform.claude.com/docs/en/manage-claude/cmek-aws-kms#register-the-key-with-anthropic) to that workspace. For a new workspace, that means creating it without the key.

## Copy the workspace’s compartment ID

In the Claude Console, open the [Data retention](https://platform.claude.com/data-controls/retention) page and select the workspace from the dropdown menu at the top. Copy the **Compartment ID** under **Encryption key**. The [Get Workspace](https://platform.claude.com/docs/en/api/organization/workspaces/retrieve) endpoint returns it as `compartment_id`.

A Claude Enterprise organization has one compartment ID. Copy it from your key in the **Encryption keys** section of the [Data and privacy](https://claude.ai/admin-settings/data-privacy-controls) page under **Organization settings** in claude.ai.

## Add the condition to the key policy

Replace the `AllowAnthropicCMEKCrypto` statement with this one. Fill in your Anthropic organization ID and the compartment ID of every workspace that uses the key. A key that already protects data [needs one more statement](https://platform.claude.com/docs/en/manage-claude/cmek-troubleshooting#existing-data).

```json
{
  "Sid": "AllowAnthropicCMEKCrypto",
  "Effect": "Allow",
  "Principal": {
    "AWS": "arn:aws:iam::915198916910:role/anthropic-cmek-client-us"
  },
  "Action": ["kms:Encrypt", "kms:Decrypt"],
  "Resource": "*",
  "Condition": {
    "StringEquals": {
      "kms:EncryptionContext:anthropic:org_uuid": ["<ORGANIZATION_UUID>"]
    },
    "StringEqualsIfExists": {
      "kms:EncryptionContext:anthropic:compartment_uuid": ["<COMPARTMENT_UUID>"]
    }
  }
}
```

## Replace the key policy on an existing key

1. In the [AWS KMS console](https://console.aws.amazon.com/kms), open the key and click the **Key policy** tab.
2. If you see **Switch to policy view**, click it.
3. Click **Edit**.
4. Replace the JSON with your key policy.
5. Click **Save changes**.