---
title: Set up CMEK on Claude Platform on AWS
url: https://platform.claude.com/docs/en/manage-claude/cmek-claude-platform-on-aws
description: Create an AWS KMS key in your AWS account and attach it to a workspace on Claude Platform on AWS.
---

If your Claude Console sidebar doesn’t show **Account managed by AWS**, follow [Set up CMEK with AWS KMS](https://platform.claude.com/docs/en/manage-claude/cmek-aws-kms) instead.

## Before you start

* Customer-managed encryption keys (CMEK) are [turned on for your organization](https://platform.claude.com/docs/en/manage-claude/cmek#availability).

* In the AWS account that hosts your organization, you can create AWS KMS keys and set key policies (`kms:CreateKey` and `kms:PutKeyPolicy`).

* You have the **Admin** role in the [Claude Console](https://platform.claude.com/docs/en/build-with-claude/claude-platform-on-aws#using-the-claude-console).

* The IAM principal you sign in with has these permissions:

  * Sign in: `aws-external-anthropic:AssumeConsole`
  * Add a key: `aws-external-anthropic:RegisterKey`
  * View keys: `aws-external-anthropic:ListKeys` and `aws-external-anthropic:GetKey`
  * Attach a key: `aws-external-anthropic:UpdateWorkspace` or `aws-external-anthropic:CreateWorkspace`, plus `kms:DescribeKey`, `kms:Encrypt`, and `kms:Decrypt` on the key
  * Pick the key from a list (optional): `kms:ListKeys` and `kms:DescribeKey`

  To scope them, see [IAM actions](https://platform.claude.com/docs/en/api/claude-platform-on-aws-iam-actions#encryption-keys).

* The [Compliance API](https://platform.claude.com/docs/en/manage-claude/compliance-api-access#set-up-the-compliance-api) is on, and Anthropic has [approved your organization for Access Transparency](https://platform.claude.com/docs/en/manage-claude/access-transparency#access-transparency-with-customer-managed-keys). Otherwise, Anthropic can refuse to attach the key.

* You have a workspace with no key attached, ideally a new one, because [existing data stays under Anthropic’s key](https://platform.claude.com/docs/en/manage-claude/cmek-how-it-works#when-your-key-takes-effect). The workspace can’t be the Default Workspace. You need your workspace’s compartment ID for the sample key policy.

In the Claude Console, open the [Data retention](https://platform.claude.com/data-controls/retention) page and select the workspace from the dropdown menu at the top. Copy the **Compartment ID** under **Encryption key**. The [Get Workspace](https://platform.claude.com/docs/en/api/organization/workspaces/retrieve) endpoint returns it as `compartment_id`.

## In AWS: create the key

### Write the key policy

This policy gives the AWS service principal `aws-external-anthropic.amazonaws.com` access to your key. Use only the name published on this page, never one sent by email or chat. Copy the policy into a text editor:

```json key-policy.json
{
  "Version": "2012-10-17",
  "Statement": [
    {
      "Sid": "AccountRootAdmin",
      "Effect": "Allow",
      "Principal": {
        "AWS": "arn:aws:iam::<AWS_ACCOUNT_ID>:root"
      },
      "Action": "kms:*",
      "Resource": "*"
    },
    {
      "Sid": "AllowClaudePlatformOnAWSCrypto",
      "Effect": "Allow",
      "Principal": {
        "Service": "aws-external-anthropic.amazonaws.com"
      },
      "Action": ["kms:Encrypt", "kms:Decrypt", "kms:GenerateDataKey"],
      "Resource": "*",
      "Condition": {
        "StringEquals": {
          "kms:EncryptionContext:anthropic:compartment_uuid": ["<COMPARTMENT_UUID>"]
        },
        "ArnLike": {
          "aws:SourceArn": "arn:aws:aws-external-anthropic:*:<AWS_ACCOUNT_ID>:workspace/*"
        }
      }
    },
    {
      "Sid": "AllowClaudePlatformOnAWSDescribe",
      "Effect": "Allow",
      "Principal": {
        "Service": "aws-external-anthropic.amazonaws.com"
      },
      "Action": "kms:DescribeKey",
      "Resource": "*",
      "Condition": {
        "ArnLike": {
          "aws:SourceArn": "arn:aws:aws-external-anthropic:*:<AWS_ACCOUNT_ID>:workspace/*"
        }
      }
    }
  ]
}
```

Keep `aws:SourceArn` on both service principal statements. Every organization on Claude Platform on AWS shares this service principal, and the condition limits its access to workspaces in your organization’s AWS account. Don’t add `aws:SourceAccount`, because Anthropic’s calls to your key send only the source ARN.

The conditions determine which workspaces can use the key. The sample follows the second row:

| Workspaces that can use the key | What to do |
| ----- | ----- |
| Every workspace in the account | Delete the `StringEquals` entry and keep the `ArnLike` entry. |
| Only the workspaces you list, for encryption and decryption | List each workspace’s compartment ID in the `StringEquals` entry. |
| Only the workspaces you list, for every call, `kms:DescribeKey` included | In both statements, replace the `aws:SourceArn` value with a JSON array of full [workspace ARNs](https://platform.claude.com/docs/en/api/claude-platform-on-aws-iam-actions#service-details). The `StringEquals` entry is then optional. |

A full workspace ARN has this form:

```text wrap
arn:aws:aws-external-anthropic:<REGION>:<AWS_ACCOUNT_ID>:workspace/<WORKSPACE_ID>
```

`<WORKSPACE_ID>` is the [workspace ID](https://platform.claude.com/docs/en/build-with-claude/claude-platform-on-aws#obtain-your-workspace-id), which starts with `wrkspc_`, not the compartment ID.

Replace each `<AWS_ACCOUNT_ID>` with the [ID of the AWS account](https://docs.aws.amazon.com/IAM/latest/UserGuide/console-account-id.html) that hosts your organization, and `<COMPARTMENT_UUID>` with the [compartment ID](https://platform.claude.com/docs/en/manage-claude/cmek-claude-platform-on-aws#prerequisites).

In each list, include every workspace the key is already attached to. Don’t use IP-based restrictions.

### Create the key

Create the key in the AWS account that hosts your organization, in the same region as the workspace.

<Tabs>
  <Tab title="AWS Console">
    <Steps>
      <Step title="Open the Create key wizard">
        Open the [AWS KMS console](https://console.aws.amazon.com/kms) and switch to the region for the key. Go to **Customer managed keys** and click **Create key**.
      </Step>

      <Step title="Configure key">
        Make sure that these options are selected:

        * **Key type:** Symmetric
        * **Key usage:** Encrypt and decrypt
        * **Advanced options > Key material origin:** KMS
        * **Advanced options > Regionality:** Single-Region key

        Click **Next**.

        <Frame caption="Symmetric, encrypt and decrypt, single-Region key.">
          ![AWS KMS Configure key step with Symmetric key type, Encrypt and decrypt key usage, and Single-Region key selected.](https://platform.claude.com/docs/images/cmek/aws-configure-key.png)
        </Frame>
      </Step>

      <Step title="Add labels">
        Enter an **Alias** for the key, such as `anthropic-cmek`. Click **Next**.

        <Frame caption="An alias for the key.">
          ![AWS KMS Add labels step with an alias of anthropic-cmek and a description of Anthropic CMEK.](https://platform.claude.com/docs/images/cmek/aws-add-labels.png)
        </Frame>
      </Step>

      <Step title="Define key administrative permissions">
        Don’t select any key administrators. Your key policy already gives your AWS account full admin control. Click **Next**.

        <Frame caption="Leave key administrators empty.">
          ![AWS KMS Define key administrative permissions step listing IAM roles that can administer the key.](https://platform.claude.com/docs/images/cmek/aws-admin-permissions.png)
        </Frame>
      </Step>

      <Step title="Define key usage permissions">
        Don’t select any key users, and don’t add anything under **Other AWS accounts**. Your key policy already grants the access that’s needed. Click **Next**.
      </Step>

      <Step title="Edit key policy">
        Click **Edit**. Replace the whole policy with your key policy, then click **Next**.
      </Step>

      <Step title="Review">
        Click **Finish**.
      </Step>

      <Step title="Copy the key ARN">
        In **Customer managed keys**, open the new key and copy its ARN. Whoever adds the key in Claude needs it.
      </Step>
    </Steps>
  </Tab>

  <Tab title="AWS CLI">
    Save your key policy as `key-policy.json`, then create the key. Replace `<REGION>` with the key’s region.

    ```bash
    aws kms create-key \
      --region <REGION> \
      --description "Anthropic CMEK" \
      --key-usage ENCRYPT_DECRYPT \
      --policy file://key-policy.json
    ```

    Copy `KeyMetadata.Arn` from the output. Whoever adds the key in Claude needs the ARN.
  </Tab>
</Tabs>

## In Claude: add and attach the key

Sign in to the Claude Console through AWS. To script this part instead, use the endpoints listed in [IAM actions](https://platform.claude.com/docs/en/api/claude-platform-on-aws-iam-actions#encryption-keys).

<Steps>
  <Step title="Open the encryption key settings">
    In the Claude Console, open [Encryption keys](https://platform.claude.com/data-controls/retention#encryption-keys) on the Data retention page. If the section isn’t there, select **Organization** from the dropdown menu at the top.
  </Step>

  <Step title="Add the key">
    Under **Encryption keys**, click **Add key** and enter a **Display name**.
  </Step>

  <Step title="Enter the key ARN">
    In **KMS key ARN**, select your key. If it isn’t listed, click **Enter ARN manually** and paste the ARN. Anthropic rejects alias ARNs and multi-Region keys. Click **Add**.
  </Step>

  <Step title="Attach the key to a workspace">
    <Warning>
      Attaching a key [can’t be undone](https://platform.claude.com/docs/en/manage-claude/cmek-key-lifecycle#what-each-action-does). You can’t remove it from the workspace or replace it. If the key is deleted, Anthropic can’t recover the data it protects.
    </Warning>

    Attaching a key also turns on [Access Transparency](https://platform.claude.com/docs/en/manage-claude/enterprise-frontier-safeguards/human-review-and-access-transparency#check-access-transparency) for the workspace unless it’s already on. You can’t turn Access Transparency off.

    1. At the top of the Data retention page, select the workspace from the dropdown menu.
    2. Under **Encryption key**, select the key and click **Save**.
    3. Select the checkbox to confirm that you have read the CMEK documentation, then click **Confirm**.

    You see **Workspace settings updated.** Once the key [takes effect](https://platform.claude.com/docs/en/manage-claude/cmek-how-it-works#when-your-key-takes-effect), CloudTrail records the calls to your key.

    Attaching checks the key with one encrypt call and one decrypt call, so a key policy problem shows up here. If you get a KMS access error, see the [causes and fixes](https://platform.claude.com/docs/en/manage-claude/cmek-troubleshooting#claude-platform-on-aws).
  </Step>
</Steps>

## Add another workspace later

If your key policy lists workspaces:

1. If the workspace doesn’t exist yet, create it without the key. A workspace gets its compartment ID and ARN at creation.
2. [Edit the key policy](https://platform.claude.com/docs/en/manage-claude/cmek-aws-kms-workspaces#replace-the-key-policy). Add the workspace to each list your key policy has: its compartment ID in the `StringEquals` entry and its ARN in each `aws:SourceArn` array.
3. Attach the key in the last step of [In Claude: add and attach the key](https://platform.claude.com/docs/en/manage-claude/cmek-claude-platform-on-aws#register-the-key-with-anthropic).