---
title: Set up CMEK with AWS KMS
url: https://platform.claude.com/docs/en/manage-claude/cmek-aws-kms
description: Create an AWS KMS key, give Anthropic access to it, and put it to use in Claude Platform or Claude Enterprise.
---

Let Claude Code set up this feature for you

```text
/claude-api help me configure a customer-managed encryption key with AWS KMS
```

If your Claude Console sidebar shows **Account managed by AWS**, follow [Set up CMEK on Claude Platform on AWS](https://platform.claude.com/docs/en/manage-claude/cmek-claude-platform-on-aws) instead.

## Before you start

In Claude:

* Customer-managed encryption keys (CMEK) are [turned on for your organization](https://platform.claude.com/docs/en/manage-claude/cmek#availability).
* The Compliance API is on, and Anthropic has [approved your organization for Access Transparency](https://platform.claude.com/docs/en/manage-claude/access-transparency#access-transparency-with-customer-managed-keys).
* You have your Anthropic organization ID, the UUID without the `org_` prefix. Copy it from [Organization](https://platform.claude.com/settings/organization) in the Claude Console or from the **Organization and access** page under **Organization settings** in claude.ai. Whoever creates the key needs it.
* You’re an Organization Admin on Claude Platform, or an Owner or Primary Owner on Claude Enterprise.
* On Claude Platform, you have a workspace that [retains data](https://platform.claude.com/docs/en/manage-claude/cmek-data-retention#data-retention), ideally a new one, because [existing data stays under Anthropic’s key](https://platform.claude.com/docs/en/manage-claude/cmek-how-it-works#when-your-key-takes-effect).
* On Claude Enterprise, you know [which features turn off or change](https://platform.claude.com/docs/en/manage-claude/cmek-coverage-claude-enterprise#turned-off-or-changed).

In AWS:

* You can create AWS KMS keys and set their key policies (`kms:CreateKey` and `kms:PutKeyPolicy`).
* Any IP restriction on AWS KMS access allows [Anthropic’s outbound IP addresses](https://platform.claude.com/docs/en/api/ip-addresses#outbound-ip-addresses).

## In AWS: create the key

After a failed **Verify** or **Add**, see the [fixes for AWS KMS](https://platform.claude.com/docs/en/manage-claude/cmek-troubleshooting#aws-kms).

### Write the key policy

This policy gives Anthropic’s IAM role access to your key. Use only the role ARN published on this page, never one sent by email or chat. Copy the policy into a text editor:

```json key-policy.json
{
  "Version": "2012-10-17",
  "Statement": [
    {
      "Sid": "AccountRootAdmin",
      "Effect": "Allow",
      "Principal": {
        "AWS": "arn:aws:iam::<AWS_ACCOUNT_ID>:root"
      },
      "Action": "kms:*",
      "Resource": "*"
    },
    {
      "Sid": "AllowAnthropicCMEKCrypto",
      "Effect": "Allow",
      "Principal": {
        "AWS": "arn:aws:iam::915198916910:role/anthropic-cmek-client-us"
      },
      "Action": ["kms:Encrypt", "kms:Decrypt"],
      "Resource": "*",
      "Condition": {
        "StringEquals": {
          "kms:EncryptionContext:anthropic:org_uuid": ["<ORGANIZATION_UUID>"]
        }
      }
    },
    {
      "Sid": "AllowAnthropicCMEKDescribe",
      "Effect": "Allow",
      "Principal": {
        "AWS": "arn:aws:iam::915198916910:role/anthropic-cmek-client-us"
      },
      "Action": "kms:DescribeKey",
      "Resource": "*"
    }
  ]
}
```

Replace `<AWS_ACCOUNT_ID>` with your [AWS account ID](https://docs.aws.amazon.com/IAM/latest/UserGuide/console-account-id.html) and `<ORGANIZATION_UUID>` with your [Anthropic organization ID](https://platform.claude.com/docs/en/manage-claude/cmek-aws-kms#prerequisites). Keep the `kms:EncryptionContext:anthropic:org_uuid` condition, or verification fails.

You can also [limit the key to specific workspaces](https://platform.claude.com/docs/en/manage-claude/cmek-aws-kms-workspaces) by listing their compartment IDs. If you’re replacing the policy on a key that already protects Claude data, [add one more statement](https://platform.claude.com/docs/en/manage-claude/cmek-troubleshooting#existing-data).

### Create the key

You can create the key in any AWS commercial region. For the lowest latency, use `us-east-2`.

To use a key you already have in AWS KMS, [replace its key policy](https://platform.claude.com/docs/en/manage-claude/cmek-aws-kms-workspaces#replace-the-key-policy).

<Tabs>
  <Tab title="AWS Console">
    <Steps>
      <Step title="Open the Create key wizard">
        Open the [AWS KMS console](https://console.aws.amazon.com/kms) and switch to the region for the key. Go to **Customer managed keys** and click **Create key**.
      </Step>

      <Step title="Configure key">
        Make sure that these options are selected:

        * **Key type:** Symmetric
        * **Key usage:** Encrypt and decrypt
        * **Advanced options > Key material origin:** KMS
        * **Advanced options > Regionality:** Single-Region key

        Click **Next**.

        <Frame caption="Symmetric, encrypt and decrypt, single-Region key.">
          ![AWS KMS Configure key step with Symmetric key type, Encrypt and decrypt key usage, and Single-Region key selected.](https://platform.claude.com/docs/images/cmek/aws-configure-key.png)
        </Frame>
      </Step>

      <Step title="Add labels">
        Enter an **Alias** for the key, such as `anthropic-cmek`. Click **Next**.

        <Frame caption="An alias for the key.">
          ![AWS KMS Add labels step with an alias of anthropic-cmek and a description of Anthropic CMEK.](https://platform.claude.com/docs/images/cmek/aws-add-labels.png)
        </Frame>
      </Step>

      <Step title="Define key administrative permissions">
        Don’t select any key administrators. Your key policy already gives your AWS account full admin control. Click **Next**.

        <Frame caption="Leave key administrators empty.">
          ![AWS KMS Define key administrative permissions step listing IAM roles that can administer the key.](https://platform.claude.com/docs/images/cmek/aws-admin-permissions.png)
        </Frame>
      </Step>

      <Step title="Define key usage permissions">
        Don’t select any key users, and don’t add anything under **Other AWS accounts**. Your key policy already grants the access that’s needed. Click **Next**.
      </Step>

      <Step title="Edit key policy">
        Click **Edit**. Replace the whole policy with your key policy, then click **Next**.
      </Step>

      <Step title="Review">
        Click **Finish**.
      </Step>

      <Step title="Copy the key ARN">
        In **Customer managed keys**, open the new key and copy its ARN. Whoever adds the key in Claude needs it.
      </Step>
    </Steps>
  </Tab>

  <Tab title="AWS CLI">
    Save your key policy as `key-policy.json`, then create the key. Replace `<REGION>` with the key’s region.

    ```bash
    aws kms create-key \
      --region <REGION> \
      --description "Anthropic CMEK" \
      --key-usage ENCRYPT_DECRYPT \
      --policy file://key-policy.json
    ```

    Copy `KeyMetadata.Arn` from the output. Whoever adds the key in Claude needs the ARN.
  </Tab>
</Tabs>

Each check of the key in Claude adds four expected access-denied errors to CloudTrail. You can [filter them out](https://platform.claude.com/docs/en/manage-claude/cmek-troubleshooting#cloudtrail).

## In Claude: add and attach the key

To script this part on Claude Platform, [use the Admin API](https://platform.claude.com/docs/en/manage-claude/cmek-admin-api) instead.

<Tabs>
  <Tab title="Claude Platform">
    <Steps>
      <Step title="Open the encryption key settings">
        In the Claude Console, open [Encryption keys](https://platform.claude.com/data-controls/retention#encryption-keys) on the Data retention page. If the section isn’t there, select **Organization** from the dropdown menu at the top.
      </Step>

      <Step title="Add the key">
        Under **Encryption keys**, click **Add key**. Enter a **Display name**, select **AWS KMS**, and click **Continue**.
      </Step>

      <Step title="Enter the key ARN">
        Check that your [key policy](https://platform.claude.com/docs/en/manage-claude/cmek-aws-kms#key-policy) contains the **Organization ID for the key policy** shown in the dialog box. Paste the key ARN into **KMS key ARN** and click **Add**.
      </Step>

      <Step title="Verify the key">
        In the **Encryption keys** list, click **Verify** next to the key. **Connected** appears when the check passes. If **Connection failed** appears instead, see [Troubleshoot CMEK](https://platform.claude.com/docs/en/manage-claude/cmek-troubleshooting).
      </Step>

      <Step title="Attach the key to a workspace">
        <Warning>
          Attaching a key [can’t be undone](https://platform.claude.com/docs/en/manage-claude/cmek-key-lifecycle#what-each-action-does). You can’t remove it from the workspace or replace it. If the key is deleted, Anthropic can’t recover the data it protects.
        </Warning>

        1. At the top of the Data retention page, select the workspace from the dropdown menu.
        2. Under **Encryption key**, select the key and click **Save**.
        3. Select the checkbox to confirm that you have read the CMEK documentation, then click **Confirm**.

        You see **Workspace settings updated.** Once the key [takes effect](https://platform.claude.com/docs/en/manage-claude/cmek-how-it-works#when-your-key-takes-effect), your cloud provider’s audit log shows Anthropic’s calls to the key.

        In an organization with [legacy zero data retention (Legacy ZDR)](https://platform.claude.com/docs/en/manage-claude/cmek-data-retention#zdr-organizations), after you select the workspace, select **Standard data retention** so that **Encryption key** appears. After you click **Save**, click **Accept** on the data retention terms.
      </Step>
    </Steps>
  </Tab>

  <Tab title="Claude Enterprise">
    On Claude Enterprise, CMEK applies to the whole organization, and you can add only one key.

    <Warning>
      Adding a key [can’t be undone](https://platform.claude.com/docs/en/manage-claude/cmek-key-lifecycle#what-each-action-does). You can’t remove it from the organization or replace it. If the key is deleted, Anthropic can’t recover the data it protects.
    </Warning>

    Adding the key [turns off or changes some features](https://platform.claude.com/docs/en/manage-claude/cmek-coverage-claude-enterprise#turned-off-or-changed) for every user. To try CMEK first, use a separate organization.

    <Steps>
      <Step title="Open the encryption key settings">
        Open the [Data and privacy](https://claude.ai/admin-settings/data-privacy-controls) page under **Organization settings** in claude.ai and find **Encryption keys**.
      </Step>

      <Step title="Add the key">
        Click **Add key**. Enter a **Display name** and select **AWS KMS**. Select the checkbox to confirm that you have read the CMEK documentation, then click **Continue**.
      </Step>

      <Step title="Enter the key ARN">
        Check that your [key policy](https://platform.claude.com/docs/en/manage-claude/cmek-aws-kms#key-policy) contains the **Organization ID for the key policy** shown in the dialog box. Paste the key ARN into **KMS key ARN** and click **Add**.
      </Step>

      <Step title="Confirm that the key was added">
        The check can take up to 30 seconds. When **Encryption key configured.** appears, click **Done**. If **The encryption key couldn’t be added.** appears instead, [find the cause and retry](https://platform.claude.com/docs/en/manage-claude/cmek-troubleshooting#claude-ai-add-fails).

        Your key protects data written from then on. Tell your users [which features changed](https://platform.claude.com/docs/en/manage-claude/cmek-coverage-claude-enterprise#turned-off-or-changed).
      </Step>
    </Steps>
  </Tab>
</Tabs>