---
title: Set up CMEK with Azure Key Vault
url: https://platform.claude.com/docs/en/manage-claude/cmek-azure-key-vault
description: Create an Azure Key Vault key, give Anthropic access to it, and put it to use in Claude Platform or Claude Enterprise.
---

Let Claude Code set up this feature for you

```text
/claude-api help me configure a customer-managed encryption key with Azure Key Vault
```

## Before you start

In Claude:

* Customer-managed encryption keys (CMEK) are [turned on for your organization](https://platform.claude.com/docs/en/manage-claude/cmek#availability).
* The Compliance API is on, and Anthropic has [approved your organization for Access Transparency](https://platform.claude.com/docs/en/manage-claude/access-transparency#access-transparency-with-customer-managed-keys).
* You have your Anthropic organization ID, the UUID without the `org_` prefix. Copy it from [Organization](https://platform.claude.com/settings/organization) in the Claude Console or from the **Organization and access** page under **Organization settings** in claude.ai. Whoever creates the key needs it.
* You’re an Organization Admin on Claude Platform, or an Owner or Primary Owner on Claude Enterprise.
* On Claude Platform, you have a workspace that [retains data](https://platform.claude.com/docs/en/manage-claude/cmek-data-retention#data-retention), ideally a new one, because [existing data stays under Anthropic’s key](https://platform.claude.com/docs/en/manage-claude/cmek-how-it-works#when-your-key-takes-effect).
* On Claude Enterprise, you know [which features turn off or change](https://platform.claude.com/docs/en/manage-claude/cmek-coverage-claude-enterprise#turned-off-or-changed).

In Azure:

* You can create keys in your key vault and assign RBAC roles on it.
* You can create service principals in your Entra tenant (Application Administrator, Cloud Application Administrator, or an equivalent custom role).
* The vault has a diagnostic setting for the `AuditEvent` log category. Without one, Anthropic’s key operations leave no audit trail.

## In Azure: create the key

After a failed **Verify** or **Add**, see the [fixes for Azure Key Vault](https://platform.claude.com/docs/en/manage-claude/cmek-troubleshooting#azure-key-vault).

These steps give Anthropic’s multitenant application access to your key:

* **Name:** `anthropic-cmek-client-us`
* **Client ID:** `8635ae1a-3e5d-44e8-a4ed-e0f614466f87`

Use only this client ID and name, never ones sent by email or chat. The application requests no Microsoft Graph permissions. The role you assign lets it read your key’s metadata and use the key to wrap and unwrap other keys.

### Check the vault

For the lowest latency, use a vault in `northcentralus` or `eastus2`. Run this first, in the Azure CLI or Cloud Shell:

```bash
az keyvault show --name <your-vault-name> \
  --query "{sku:properties.sku.name, rbac:properties.enableRbacAuthorization, purge:properties.enablePurgeProtection, pub:properties.publicNetworkAccess, net:properties.networkAcls.defaultAction, ipRules:properties.networkAcls.ipRules, uri:properties.vaultUri, tenantId:properties.tenantId}"
```

| Field | Must be |
| ----- | ----- |
| `sku` | `"premium"` for an [AES key](https://platform.claude.com/docs/en/manage-claude/cmek-azure-key-vault#choose-a-key-type). `"standard"` supports only software-protected RSA keys. |
| `rbac` | `true` |
| `purge` | `true`. If it’s `false` or `null`, turn on purge protection first. You can’t turn it off again. |
| `pub` | `"Enabled"`. Private endpoints aren’t supported. |
| `net` | `"Allow"`, or `"Deny"` with [Anthropic’s outbound IP addresses](https://platform.claude.com/docs/en/api/ip-addresses#outbound-ip-addresses) in `ipRules` |

Copy `uri` (the vault URI) and `tenantId`.

### Choose a key type

For every new key, Anthropic strongly recommends 256-bit AES. An AES key requires a Premium vault. RSA keys are also supported.

| Key type | `--kty` value | Size | Vault `sku` |
| ----- | ----- | ----- | ----- |
| AES, hardware-protected (strongly recommended) | `oct-HSM` | 256-bit | Premium |
| RSA, hardware-protected | `RSA-HSM` | 3072-bit or larger | Premium |
| RSA, software-protected | `RSA` | 3072-bit or larger | Standard or Premium |

If you already use an RSA key for CMEK, don’t add an AES version to it. Moving an existing key to AES isn’t currently supported.

### Create the key and grant access

On this page, `<ORGANIZATION_UUID>` is your [Anthropic organization ID](https://platform.claude.com/docs/en/manage-claude/cmek-azure-key-vault#prerequisites) in lowercase. To use a key you already have, [add the organization tag](https://platform.claude.com/docs/en/manage-claude/cmek-azure-key-vault#organization-tag) first. If the vault’s `net` is `"Deny"`, run this page’s `az keyvault key` commands from an address the vault allows.

<Tabs>
  <Tab title="Azure portal">
    <Steps>
      <Step title="Create Anthropic’s service principal">
        Open Cloud Shell from the portal’s top navigation bar. Run this command:

        ```bash
        az ad sp create --id 8635ae1a-3e5d-44e8-a4ed-e0f614466f87
        ```

        If the service principal already exists, continue to the next step.
      </Step>

      <Step title="Confirm the service principal exists">
        Go to **Microsoft Entra ID > Enterprise applications** and clear the default application-type filter. Search for `anthropic-cmek-client-us`.

        <Frame caption="The anthropic-cmek-client-us service principal in Entra enterprise applications.">
          ![Microsoft Entra enterprise application overview for anthropic-cmek-client-us, showing its Application ID and Object ID.](https://platform.claude.com/docs/images/cmek/azure-service-principal.png)
        </Frame>
      </Step>

      <Step title="Create the key in your vault">
        In Cloud Shell, switch to Bash and run this command. It creates an AES key, limits it to wrapping and unwrapping, and adds the organization tag.

        ```bash
        az keyvault key create \
          --vault-name <your-vault-name> \
          --name <your-key-name> \
          --kty oct-HSM --size 256 \
          --ops wrapKey unwrapKey \
          --tags anthropic-org-<ORGANIZATION_UUID>=true
        ```

        Replace the placeholders:

        * **`<your-vault-name>`:** the name of your key vault
        * **`<your-key-name>`:** a name that no other key in the vault uses (reusing a name adds a new version to the existing key)
        * **`<ORGANIZATION_UUID>`:** your Anthropic organization ID in lowercase

        To create an RSA key instead, replace `--kty oct-HSM --size 256` with `--kty RSA-HSM --size 3072` in a Premium vault or `--kty RSA --size 3072` in any vault.
      </Step>

      <Step title="Open the key’s access control">
        Open your key vault and select **Keys**. Open the key itself, not the vault. Select its **Access control (IAM)** tab and click **Add > Add role assignment**.
      </Step>

      <Step title="Select the role">
        On the **Role** tab, select **Key Vault Crypto Service Encryption User**. Click **Next**.
      </Step>

      <Step title="Add Anthropic’s service principal">
        On the **Members** tab, click **Select members**. Search for `anthropic-cmek-client-us` and select it. Click **Select**, then click **Next**.
      </Step>

      <Step title="Review and assign">
        On the **Review + assign** tab, click **Review + assign**.
      </Step>
    </Steps>
  </Tab>

  <Tab title="Azure CLI">
    <Steps>
      <Step title="Create Anthropic’s service principal">
        ```bash
        az ad sp create --id 8635ae1a-3e5d-44e8-a4ed-e0f614466f87
        ```

        Copy the `id` field from the output.

        If the command exits with an “already exists” error, get the `id` with this command instead:

        ```bash
        az ad sp show --id 8635ae1a-3e5d-44e8-a4ed-e0f614466f87 --query id -o tsv
        ```
      </Step>

      <Step title="Create the key in your vault">
        This command creates an AES key, limits it to wrapping and unwrapping, and adds the organization tag.

        ```bash
        az keyvault key create \
          --vault-name <your-vault-name> \
          --name <your-key-name> \
          --kty oct-HSM --size 256 \
          --ops wrapKey unwrapKey \
          --tags anthropic-org-<ORGANIZATION_UUID>=true
        ```

        Replace the placeholders:

        * **`<your-vault-name>`:** the name of your key vault
        * **`<your-key-name>`:** a name that no other key in the vault uses (reusing a name adds a new version to the existing key)
        * **`<ORGANIZATION_UUID>`:** your Anthropic organization ID in lowercase

        To create an RSA key instead, replace `--kty oct-HSM --size 256` with `--kty RSA-HSM --size 3072` in a Premium vault or `--kty RSA --size 3072` in any vault.
      </Step>

      <Step title="Grant the Anthropic service principal access to your key">
        ```bash
        VAULT_ID=$(az keyvault show --name <your-vault-name> --query id -o tsv)

        az role assignment create \
          --role "Key Vault Crypto Service Encryption User" \
          --assignee-object-id <sp-object-id> \
          --assignee-principal-type ServicePrincipal \
          --scope "${VAULT_ID}/keys/<your-key-name>"
        ```

        Replace the placeholders:

        * **`<your-vault-name>`:** the name of your key vault
        * **`<sp-object-id>`:** the `id` value from the first step
        * **`<your-key-name>`:** the name of the key
      </Step>
    </Steps>
  </Tab>
</Tabs>

Whoever adds the key in Claude needs the vault URI, the key name, and the tenant ID.

### Add the organization tag to a key you already have

Verification fails without the organization tag. The key must be one of the [supported types](https://platform.claude.com/docs/en/manage-claude/cmek-azure-key-vault#choose-a-key-type).

Instead of creating a key, run this command in the Azure CLI or Cloud Shell. It limits the key to `wrapKey` and `unwrapKey`. It also replaces the current version’s tags, so list any you want to keep in `--tags` as `name=value`.

```bash
az keyvault key set-attributes \
  --vault-name <your-vault-name> \
  --name <your-key-name> \
  --ops wrapKey unwrapKey \
  --tags anthropic-org-<ORGANIZATION_UUID>=true
```

You still need the service principal and role assignment steps.

## In Claude: add and attach the key

To script this part on Claude Platform, [use the Admin API](https://platform.claude.com/docs/en/manage-claude/cmek-admin-api) instead.

<Tabs>
  <Tab title="Claude Platform">
    <Steps>
      <Step title="Open the encryption key settings">
        In the Claude Console, open [Encryption keys](https://platform.claude.com/data-controls/retention#encryption-keys) on the Data retention page. If the section isn’t there, select **Organization** from the dropdown menu at the top.
      </Step>

      <Step title="Add the key">
        Under **Encryption keys**, click **Add key**. Enter a **Display name**, select **Azure Key Vault**, and click **Continue**.
      </Step>

      <Step title="Enter the key details">
        Check that your key has the **Organization tag** shown in the dialog box. Enter the **Vault URI**, **Key name**, and **Tenant ID**, leave **Client ID** empty, and click **Add**.
      </Step>

      <Step title="Verify the key">
        In the **Encryption keys** list, click **Verify** next to the key. **Connected** appears when the check passes. If **Connection failed** appears instead, see [Troubleshoot CMEK](https://platform.claude.com/docs/en/manage-claude/cmek-troubleshooting).
      </Step>

      <Step title="Attach the key to a workspace">
        <Warning>
          Attaching a key [can’t be undone](https://platform.claude.com/docs/en/manage-claude/cmek-key-lifecycle#what-each-action-does). You can’t remove it from the workspace or replace it. If the key is deleted, Anthropic can’t recover the data it protects.
        </Warning>

        1. At the top of the Data retention page, select the workspace from the dropdown menu.
        2. Under **Encryption key**, select the key and click **Save**.
        3. Select the checkbox to confirm that you have read the CMEK documentation, then click **Confirm**.

        You see **Workspace settings updated.** Once the key [takes effect](https://platform.claude.com/docs/en/manage-claude/cmek-how-it-works#when-your-key-takes-effect), your cloud provider’s audit log shows Anthropic’s calls to the key.

        In an organization with [legacy zero data retention (Legacy ZDR)](https://platform.claude.com/docs/en/manage-claude/cmek-data-retention#zdr-organizations), after you select the workspace, select **Standard data retention** so that **Encryption key** appears. After you click **Save**, click **Accept** on the data retention terms.
      </Step>
    </Steps>
  </Tab>

  <Tab title="Claude Enterprise">
    On Claude Enterprise, CMEK applies to the whole organization, and you can add only one key.

    <Warning>
      Adding a key [can’t be undone](https://platform.claude.com/docs/en/manage-claude/cmek-key-lifecycle#what-each-action-does). You can’t remove it from the organization or replace it. If the key is deleted, Anthropic can’t recover the data it protects.
    </Warning>

    Adding the key [turns off or changes some features](https://platform.claude.com/docs/en/manage-claude/cmek-coverage-claude-enterprise#turned-off-or-changed) for every user. To try CMEK first, use a separate organization.

    <Steps>
      <Step title="Open the encryption key settings">
        Open the [Data and privacy](https://claude.ai/admin-settings/data-privacy-controls) page under **Organization settings** in claude.ai and find **Encryption keys**.
      </Step>

      <Step title="Add the key">
        Click **Add key**. Enter a **Display name** and select **Azure Key Vault**. Select the checkbox to confirm that you have read the CMEK documentation, then click **Continue**.
      </Step>

      <Step title="Enter the key details">
        Check that your key has the **Organization tag** shown in the dialog box. Enter the **Vault URI**, **Key name**, and **Tenant ID**, leave **Client ID** empty, and click **Add**.
      </Step>

      <Step title="Confirm that the key was added">
        The check can take up to 30 seconds. When **Encryption key configured.** appears, click **Done**. If **The encryption key couldn’t be added.** appears instead, [find the cause and retry](https://platform.claude.com/docs/en/manage-claude/cmek-troubleshooting#claude-ai-add-fails).

        Your key protects data written from then on. Tell your users [which features changed](https://platform.claude.com/docs/en/manage-claude/cmek-coverage-claude-enterprise#turned-off-or-changed).
      </Step>
    </Steps>
  </Tab>
</Tabs>