---
title: Set up CMEK with Google Cloud KMS
url: https://platform.claude.com/docs/en/manage-claude/cmek-google-cloud-kms
description: Create a Google Cloud KMS key, give Anthropic access to it, and put it to use in Claude Platform, Claude Enterprise, or Claude Models on Google Cloud (Anthropic managed).
---

Let Claude Code set up this feature for you

```text
/claude-api help me configure a customer-managed encryption key with Google Cloud KMS
```

## Before you start

In Claude:

* Customer-managed encryption keys (CMEK) are [turned on for your organization](https://platform.claude.com/docs/en/manage-claude/cmek#availability).
* The Compliance API is on, and Anthropic has [approved your organization for Access Transparency](https://platform.claude.com/docs/en/manage-claude/access-transparency#access-transparency-with-customer-managed-keys).
* You have your Anthropic organization ID, the UUID without the `org_` prefix. Copy it from [Organization](https://platform.claude.com/settings/organization) in the Claude Console or from the **Organization and access** page under **Organization settings** in claude.ai. Whoever creates the key needs it.
* You’re an Organization Admin on Claude Platform, or an Owner or Primary Owner on Claude Enterprise.
* On Claude Platform, you have a workspace that [retains data](https://platform.claude.com/docs/en/manage-claude/cmek-data-retention#data-retention), ideally a new one, because [existing data stays under Anthropic’s key](https://platform.claude.com/docs/en/manage-claude/cmek-how-it-works#when-your-key-takes-effect).
* On Claude Enterprise, you know [which features turn off or change](https://platform.claude.com/docs/en/manage-claude/cmek-coverage-claude-enterprise#turned-off-or-changed).

In Google Cloud:

* The Cloud KMS API is turned on.
* You can create key rings and keys, and set IAM policy on them (`roles/cloudkms.admin` or equivalent).
* Cloud KMS [Data Access audit logs](https://docs.cloud.google.com/logging/docs/audit/configure-data-access) (Data Read and Data Write) are on, so Cloud Logging records Anthropic’s use of your key. They’re off by default.
* If your Google Cloud organization enforces domain restricted sharing (`constraints/iam.allowedPolicyMemberDomains`), it blocks the grant to Anthropic’s service account. Add a project-level exception, or allow Anthropic’s Cloud Identity customer ID. Contact Anthropic for the ID.

On [Claude Models on Google Cloud (Anthropic managed)](https://platform.claude.com/docs/en/build-with-claude/claude-models-on-google-cloud/anthropic-managed), the items for Claude Platform apply, and so do the items that name no product. You need the `roles/claude.admin` IAM role instead of Organization Admin. You [open the Claude Console from Google Cloud](https://platform.claude.com/docs/en/build-with-claude/claude-models-on-google-cloud/anthropic-managed#using-the-claude-console).

## In Google Cloud: create the key

After a failed **Verify** or **Add**, see the [fixes for Google Cloud KMS](https://platform.claude.com/docs/en/manage-claude/cmek-troubleshooting#google-cloud-kms).

These steps label the key with your Anthropic organization ID in lowercase (`<ORGANIZATION_UUID>`) and grant access to Anthropic’s service account:

```text wrap
anthropic-cmek-client-us@gcp-anthropic-cmek-clients.iam.gserviceaccount.com
```

Use only this address, never one sent by email or chat.

You can use any Cloud KMS location. For the lowest latency, use `us-east5` or `us-central1`. Anthropic strongly recommends HSM protection.

To use a key you already have, [add the organization label](https://platform.claude.com/docs/en/manage-claude/cmek-google-cloud-kms#organization-label) first.

<Tabs>
  <Tab title="Google Cloud Console">
    <Steps>
      <Step title="Create or choose a key ring">
        In the Google Cloud console, go to the [Key management](https://console.cloud.google.com/security/kms) page. Open a key ring, or create one in a location such as `us-east5`.
      </Step>

      <Step title="Configure the key">
        Click **Create key** and enter a name. Select these options:

        * **Protection level:** HSM
        * **Key material:** Generated key
        * **Purpose:** Symmetric encrypt/decrypt
        * **Algorithm:** Google symmetric key
      </Step>

      <Step title="Add the organization label">
        Click **Additional settings**, then **Add label**. Enter the organization label:

        * **Key 1:** `anthropic-org-<ORGANIZATION_UUID>`
        * **Value 1:** `true`

        Click **Create**.

        <Frame caption="An HSM-protected symmetric encrypt/decrypt key with the organization label.">
          ![Google Cloud KMS Create key page with HSM protection, symmetric encrypt/decrypt, and the anthropic-org label set to true.](https://platform.claude.com/docs/images/cmek/gcp-create-key-label.png)
        </Frame>
      </Step>

      <Step title="Open the key’s permissions">
        On the key ring details page, select the checkbox next to the key. Open the **Permissions** panel and click **Grant access**.
      </Step>

      <Step title="Grant Anthropic’s service account access to the key">
        Check that **Resource** shows the key, not the key ring or project. Enter these values:

        * **New principals:** `anthropic-cmek-client-us@gcp-anthropic-cmek-clients.iam.gserviceaccount.com`
        * **Role:** Cloud KMS CryptoKey Encrypter/Decrypter

        Click **Add another role** and select **Cloud KMS Viewer**. Click **Save**.

        <Frame caption="Grant the Anthropic service account both roles, scoped to the key.">
          ![Grant access dialog with the Anthropic service account assigned Cloud KMS CryptoKey Encrypter/Decrypter and Viewer roles.](https://platform.claude.com/docs/images/cmek/gcp-grant-access.png)
        </Frame>
      </Step>

      <Step title="Copy the full key resource name">
        On the key ring details page, open the key’s **Actions** menu and click **Copy resource name**.

        <Frame caption="Copy the key's full resource name from the actions menu.">
          ![Google Cloud key ring details with the Copy resource name action highlighted in the key's actions menu.](https://platform.claude.com/docs/images/cmek/gcp-copy-resource-name.png)
        </Frame>
      </Step>
    </Steps>
  </Tab>

  <Tab title="gcloud CLI">
    In each command, replace these placeholders:

    * **`<your-project-id>`:** your Google Cloud project ID
    * **`<region>`:** the key’s location, such as `us-east5`
    * **`<your-keyring-name>`:** the key ring’s name
    * **`<your-key-name>`:** the key’s name
    * **`<ORGANIZATION_UUID>`:** your Anthropic organization ID in lowercase

    <Steps>
      <Step title="Create or choose a key ring">
        Skip this step if you already have a key ring to reuse.

        ```bash
        gcloud kms keyrings create <your-keyring-name> \
          --project=<your-project-id> \
          --location=<region>
        ```
      </Step>

      <Step title="Create the key">
        ```bash
        gcloud kms keys create <your-key-name> \
          --project=<your-project-id> \
          --location=<region> \
          --keyring=<your-keyring-name> \
          --purpose=encryption \
          --protection-level=hsm \
          --labels=anthropic-org-<ORGANIZATION_UUID>=true
        ```

        For software protection, omit `--protection-level=hsm`.
      </Step>

      <Step title="Grant Anthropic’s service account access to the key">
        Run both commands:

        ```bash
        gcloud kms keys add-iam-policy-binding <your-key-name> \
          --project=<your-project-id> \
          --location=<region> \
          --keyring=<your-keyring-name> \
          --member="serviceAccount:anthropic-cmek-client-us@gcp-anthropic-cmek-clients.iam.gserviceaccount.com" \
          --role=roles/cloudkms.cryptoKeyEncrypterDecrypter
        ```

        ```bash
        gcloud kms keys add-iam-policy-binding <your-key-name> \
          --project=<your-project-id> \
          --location=<region> \
          --keyring=<your-keyring-name> \
          --member="serviceAccount:anthropic-cmek-client-us@gcp-anthropic-cmek-clients.iam.gserviceaccount.com" \
          --role=roles/cloudkms.viewer
        ```
      </Step>

      <Step title="Get the full key resource name">
        ```bash
        gcloud kms keys describe <your-key-name> \
          --project=<your-project-id> \
          --location=<region> \
          --keyring=<your-keyring-name> \
          --format="value(name)"
        ```
      </Step>
    </Steps>
  </Tab>
</Tabs>

Whoever adds the key in Claude needs its full resource name, in this format:

```text wrap
projects/<your-project-id>/locations/<region>/keyRings/<your-keyring-name>/cryptoKeys/<your-key-name>
```

### Add the organization label to a key you already have

Verification fails unless the key has the label `anthropic-org-<ORGANIZATION_UUID>` set to `true`, with your Anthropic organization ID in lowercase. To add the label, run:

```bash
gcloud kms keys update <your-key-name> \
  --project=<your-project-id> \
  --location=<region> \
  --keyring=<your-keyring-name> \
  --update-labels=anthropic-org-<ORGANIZATION_UUID>=true
```

The other values are in the key’s full resource name, and the command keeps existing labels. Then skip to [the steps that grant access](https://platform.claude.com/docs/en/manage-claude/cmek-google-cloud-kms#encryption-key-setup).

## In Claude: add and attach the key

To script this part on Claude Platform, [use the Admin API](https://platform.claude.com/docs/en/manage-claude/cmek-admin-api) instead.

On Claude Models on Google Cloud (Anthropic managed), follow the steps in the **Claude Platform** tab.

<Tabs>
  <Tab title="Claude Platform">
    <Steps>
      <Step title="Open the encryption key settings">
        In the Claude Console, open [Encryption keys](https://platform.claude.com/data-controls/retention#encryption-keys) on the Data retention page. If the section isn’t there, select **Organization** from the dropdown menu at the top.
      </Step>

      <Step title="Add the key">
        Under **Encryption keys**, click **Add key** and enter a **Display name**. If the dialog box asks for a provider, select **Google Cloud KMS** and click **Continue**.
      </Step>

      <Step title="Enter the key resource name">
        Check that your key has the **Organization label** shown in the dialog box. Paste the key’s full resource name into **Key resource name** and click **Add**.
      </Step>

      <Step title="Verify the key">
        In the **Encryption keys** list, click **Verify** next to the key. **Connected** appears when the check passes. If **Connection failed** appears instead, see [Troubleshoot CMEK](https://platform.claude.com/docs/en/manage-claude/cmek-troubleshooting).
      </Step>

      <Step title="Attach the key to a workspace">
        <Warning>
          Attaching a key [can’t be undone](https://platform.claude.com/docs/en/manage-claude/cmek-key-lifecycle#what-each-action-does). You can’t remove it from the workspace or replace it. If the key is deleted, Anthropic can’t recover the data it protects.
        </Warning>

        1. At the top of the Data retention page, select the workspace from the dropdown menu.
        2. Under **Encryption key**, select the key and click **Save**.
        3. Select the checkbox to confirm that you have read the CMEK documentation, then click **Confirm**.

        You see **Workspace settings updated.** Once the key [takes effect](https://platform.claude.com/docs/en/manage-claude/cmek-how-it-works#when-your-key-takes-effect), your cloud provider’s audit log shows Anthropic’s calls to the key.

        In an organization with [legacy zero data retention (Legacy ZDR)](https://platform.claude.com/docs/en/manage-claude/cmek-data-retention#zdr-organizations), after you select the workspace, select **Standard data retention** so that **Encryption key** appears. After you click **Save**, click **Accept** on the data retention terms.
      </Step>
    </Steps>
  </Tab>

  <Tab title="Claude Enterprise">
    On Claude Enterprise, CMEK applies to the whole organization, and you can add only one key.

    <Warning>
      Adding a key [can’t be undone](https://platform.claude.com/docs/en/manage-claude/cmek-key-lifecycle#what-each-action-does). You can’t remove it from the organization or replace it. If the key is deleted, Anthropic can’t recover the data it protects.
    </Warning>

    Adding the key [turns off or changes some features](https://platform.claude.com/docs/en/manage-claude/cmek-coverage-claude-enterprise#turned-off-or-changed) for every user. To try CMEK first, use a separate organization.

    <Steps>
      <Step title="Open the encryption key settings">
        Open the [Data and privacy](https://claude.ai/admin-settings/data-privacy-controls) page under **Organization settings** in claude.ai and find **Encryption keys**.
      </Step>

      <Step title="Add the key">
        Click **Add key**. Enter a **Display name** and select **Google Cloud KMS**. Select the checkbox to confirm that you have read the CMEK documentation, then click **Continue**.
      </Step>

      <Step title="Enter the key resource name">
        Check that your key has the **Organization label** shown in the dialog box. Paste the key’s full resource name into **Key resource name** and click **Add**.
      </Step>

      <Step title="Confirm that the key was added">
        The check can take up to 30 seconds. When **Encryption key configured.** appears, click **Done**. If **The encryption key couldn’t be added.** appears instead, [find the cause and retry](https://platform.claude.com/docs/en/manage-claude/cmek-troubleshooting#claude-ai-add-fails).

        Your key protects data written from then on. Tell your users [which features changed](https://platform.claude.com/docs/en/manage-claude/cmek-coverage-claude-enterprise#turned-off-or-changed).
      </Step>
    </Steps>
  </Tab>
</Tabs>