---
title: Troubleshoot CMEK
url: https://platform.claude.com/docs/en/manage-claude/cmek-troubleshooting
description: Find the cause and fix for a CMEK error message, a failed verification, or an unexpected log entry.
---

**Verify** in the Claude Console, **Add** on claude.ai, and the Admin API’s validate call all run the same check. When it fails (**Connection failed** in the Claude Console), see the causes for [AWS KMS](https://platform.claude.com/docs/en/manage-claude/cmek-troubleshooting#aws-kms), [Google Cloud KMS](https://platform.claude.com/docs/en/manage-claude/cmek-troubleshooting#google-cloud-kms), or [Azure Key Vault](https://platform.claude.com/docs/en/manage-claude/cmek-troubleshooting#azure-key-vault).

If a feature stopped working, it might be one that customer-managed encryption keys (CMEK) turn off. Check the [Claude Platform list](https://platform.claude.com/docs/en/manage-claude/cmek-coverage-claude-platform#turned-off-or-changed) or [Claude Enterprise list](https://platform.claude.com/docs/en/manage-claude/cmek-coverage-claude-enterprise#turned-off-or-changed).

If nothing here fits, contact your Anthropic account team.

## Requests fail after setup

### `cmek_key_disabled`

```text wrap
Customer-managed encryption key is disabled or revoked. Re-enable the key to restore access.
```

This 400 error means your key management service refused Anthropic’s call. Check these causes in order:

1. The key is disabled.
2. Anthropic’s access to the key was removed. [Your setup page](https://platform.claude.com/docs/en/manage-claude/cmek#set-it-up) shows the access Anthropic needs.
3. On AWS KMS, the key policy [lists workspaces](https://platform.claude.com/docs/en/manage-claude/cmek-aws-kms-workspaces) but not this one.
4. On AWS KMS, an IP condition blocks [Anthropic’s outbound IP addresses](https://platform.claude.com/docs/en/api/ip-addresses#outbound-ip-addresses).

Fix the cause. [Two limits apply](https://platform.claude.com/docs/en/manage-claude/cmek-key-lifecycle#restore-access) when access returns.

### `cmek_key_network_blocked`

```text wrap
The request to your key management service was blocked by its network access controls (for example, a KMS firewall or IP allowlist). Verify that your KMS network rules allow requests from Anthropic's published IP addresses, or contact Anthropic support if your configuration looks correct.
```

This is a 400 error. The key itself might be healthy. Allow [Anthropic’s published IP addresses](https://platform.claude.com/docs/en/api/ip-addresses) in your key management service’s network rules.

### `cmek_key_unreachable`

```text wrap
The workspace's customer-managed encryption key could not be reached. Try again shortly. If this continues, check that the key is available in your key management service, or contact Anthropic support.
```

This 503 error means [Anthropic couldn’t reach your key](https://platform.claude.com/docs/en/manage-claude/cmek-key-lifecycle#unreachable-key). Retry the request.

## Verification fails: AWS KMS

| Cause | Fix |
| ----- | ----- |
| Wrong organization ID | The `org_uuid` condition must list [your Anthropic organization ID](https://platform.claude.com/docs/en/manage-claude/cmek-aws-kms#prerequisites), the UUID without the `org_` prefix. |
| A workspace is missing from the policy | A `compartment_uuid` condition must [list the compartment ID](https://platform.claude.com/docs/en/manage-claude/cmek-aws-kms-workspaces) of each workspace the key is attached to. |
| Access granted through IAM instead of the key policy | Anthropic’s role needs access in [the key policy itself](https://platform.claude.com/docs/en/manage-claude/cmek-aws-kms#key-policy). |

To print the key policy, run:

```bash
aws kms get-key-policy \
  --region <REGION> \
  --key-id <KEY_ARN> \
  --policy-name default
```

### A key that already protects data

If you’re [replacing the policy on a key](https://platform.claude.com/docs/en/manage-claude/cmek-aws-kms-workspaces#replace-the-key-policy) that already protects data, add this statement so Anthropic can still decrypt that data. In its condition, list the compartment ID of every workspace the key is or was attached to.

```json
{
  "Sid": "AllowAnthropicCMEKDecryptExistingData",
  "Effect": "Allow",
  "Principal": {
    "AWS": "arn:aws:iam::915198916910:role/anthropic-cmek-client-us"
  },
  "Action": "kms:Decrypt",
  "Resource": "*",
  "Condition": {
    "StringEquals": {
      "kms:EncryptionContext:anthropic:compartment_uuid": ["<COMPARTMENT_UUID>"]
    }
  }
}
```

## Verification fails: Google Cloud KMS

| Cause | Fix |
| ----- | ----- |
| Wrong organization label | The key needs the [organization label](https://platform.claude.com/docs/en/manage-claude/cmek-google-cloud-kms#organization-label), with your Anthropic organization ID in lowercase. |
| Domain restricted sharing | This organization policy blocks the grant to Anthropic’s service account. [Add an exception](https://platform.claude.com/docs/en/manage-claude/cmek-google-cloud-kms#prerequisites). |
| Disabled or destroyed key version | The key’s primary version must be enabled. |

To check the grant, run:

```bash
gcloud kms keys get-iam-policy <your-key-name> \
  --project=<your-project-id> \
  --location=<region> \
  --keyring=<your-keyring-name>
```

## Verification fails: Azure Key Vault

| Cause | Fix |
| ----- | ----- |
| Wrong organization tag | The key’s current version needs the [organization tag](https://platform.claude.com/docs/en/manage-claude/cmek-azure-key-vault#organization-tag). |
| Unsupported key type, or an AES key shorter than 256 bits | [Create a key](https://platform.claude.com/docs/en/manage-claude/cmek-azure-key-vault#create-the-key-and-grant-access) of a [supported type](https://platform.claude.com/docs/en/manage-claude/cmek-azure-key-vault#choose-a-key-type), then add that key instead. |
| Role assignment not yet in effect | A new role assignment can take a few minutes. Wait, then try again. |
| The vault’s network rules block Anthropic | Check the rules against the [vault settings Anthropic needs](https://platform.claude.com/docs/en/manage-claude/cmek-azure-key-vault#check-your-vault-configuration). |

## Attaching fails on Claude Platform on AWS

Claude Platform on AWS has no **Verify** step, so a problem with the key shows when you attach it.

| Cause | Fix |
| ----- | ----- |
| Key policy mismatch | Print the key policy with the [`get-key-policy` command](https://platform.claude.com/docs/en/manage-claude/cmek-troubleshooting#aws-kms) and compare it with the [policy on the setup page](https://platform.claude.com/docs/en/manage-claude/cmek-claude-platform-on-aws#prepare-the-key-policy). |
| The key policy leaves out the workspace | If your key policy lists workspaces, [add this workspace to each list](https://platform.claude.com/docs/en/manage-claude/cmek-claude-platform-on-aws#add-a-workspace). If it doesn’t, check that the [`aws:SourceArn` condition](https://platform.claude.com/docs/en/manage-claude/cmek-claude-platform-on-aws#source-arn-condition) matches this workspace’s ARN. Don’t remove that condition. |
| The key policy has an `aws:SourceAccount` condition | Remove it from both service principal statements and keep `aws:SourceArn`. Anthropic’s calls to your key send only the source ARN. |
| Key selected while creating a workspace | A key policy that lists workspaces can’t list one that doesn’t exist yet. Create the workspace without the key, then [add it to the key policy](https://platform.claude.com/docs/en/manage-claude/cmek-claude-platform-on-aws#add-a-workspace). |
| Key state or location | The key must be enabled, single-Region, and in the same AWS account and region as the workspace. |
| Missing permissions | The principal you’re signed in as needs `kms:DescribeKey`, `kms:Encrypt`, and `kms:Decrypt` on the key. |

If attaching still fails, find the denied `kms:` event in CloudTrail in the key’s account. It shows the calling principal and, for cryptographic calls, the encryption context. Fix the cause, then click **Save** again.

## Attaching or adding a key is refused

### The workspace doesn’t retain data

```text wrap
CMEK keys can only be attached to workspaces in this organization that have inference data retention enabled.
```

[Your organization uses legacy zero data retention (Legacy ZDR)](https://platform.claude.com/docs/en/manage-claude/cmek-data-retention#zdr-organizations), and a key needs a workspace that retains data. Switch the workspace to **Standard data retention** first.

### The workspace has no Encryption key setting

Only [a workspace that retains data](https://platform.claude.com/docs/en/manage-claude/cmek-data-retention#data-retention) has this setting, so select **Standard data retention** for the workspace first.

### There is no Encryption keys section

In the Claude Console, select **Organization** from the dropdown menu at the top of the Data retention page. If the section is still missing, your role doesn’t include it or CMEK isn’t turned on for your organization. Your Anthropic account team turns CMEK on.

### The workspace already has a key

```text wrap
This workspace already has a different external key attached.
```

A workspace’s key can’t be replaced, so [create a new workspace](https://platform.claude.com/docs/en/manage-claude/cmek-key-lifecycle#change-keys) for a different key.

### Adding a key on claude.ai fails

```text wrap
The encryption key couldn’t be added.
```

The check on your key failed. Find the cause for [AWS KMS](https://platform.claude.com/docs/en/manage-claude/cmek-troubleshooting#aws-kms), [Google Cloud KMS](https://platform.claude.com/docs/en/manage-claude/cmek-troubleshooting#google-cloud-kms), or [Azure Key Vault](https://platform.claude.com/docs/en/manage-claude/cmek-troubleshooting#azure-key-vault). To retry, click **Add key** again. The dialog box opens with your earlier details. Select the checkbox, click **Continue**, then click **Add**.

## Expected errors in CloudTrail

On Claude Platform and Claude Enterprise, Anthropic checks the key whenever you verify it, attach it to a workspace, or view it on claude.ai. Each check adds four expected access-denied errors to CloudTrail.

To filter them out, match all three values:

* `requestParameters.encryptionContext.associatedData`: `Y21lay12YWxpZGF0aW9u`
* `userIdentity.accountId`: `915198916910`
* `resources.ARN`: `arn:aws:kms:<REGION>:<AWS_ACCOUNT_ID>:key/<KEY_ID>`

The first value alone isn’t enough, because any caller can set it.