---
title: Configure Inference hooks
url: https://platform.claude.com/docs/en/manage-claude/inference-hooks-configuration
description: Connect your AI security server, control enforcement and rollout, and, in beta, check uploaded files and their Microsoft Purview sensitivity labels (MIP labels).
---

<Note>
  Inference hooks are available only to Claude Enterprise organizations. Configuring them requires the `organization:manage` permission, which only the Owner and Primary owner roles hold.
</Note>

Inference hooks send what you choose to check to an AI security server you choose, and hold each one for an allow or deny verdict before Claude processes it. By default, that’s prompts and tool calls. This page walks through turning the feature on, connecting your server, choosing what to check, and controlling enforcement. To learn what Inference hooks are and when to use them, see the [Inference hooks overview](https://platform.claude.com/docs/en/manage-claude/inference-hooks). To build the AI security server itself, see [Develop an Inference hooks integration](https://platform.claude.com/docs/en/manage-claude/inference-hooks-endpoint).

## Before you start

You need:

* The `organization:manage` permission in claude.ai, which only the **Owner** and **Primary owner** roles hold. The **Admin** role doesn’t have it.
* An AI security server HTTPS endpoint that accepts verdict requests: an `https://` URL on port 443, on a publicly routable host, reachable without redirects. Reverse-tunnel hosts (ngrok and similar tunnel services) are not supported: Anthropic’s network policy blocks them. Don’t test through a tunnel; host your server on a domain you control. For the full [hosting requirements](https://platform.claude.com/docs/en/manage-claude/inference-hooks-endpoint#receive-a-request), and to build the server and verify signed requests, see [Develop an Inference hooks integration](https://platform.claude.com/docs/en/manage-claude/inference-hooks-endpoint).

## Set up Inference hooks

There are three enforcement states:

* **Off:** With **Enforce verdicts** off, your AI security server is never contacted and nothing is inspected.
* **Shadow:** With **Enforce verdicts** on and **Mode** set to **Shadow mode**, your AI security server receives what you chose to check and returns verdicts, and a deny blocks nothing.
* **Enforcing:** With **Enforce verdicts** on and **Mode** set to **Allow the request** or **Block the request**, a deny blocks the request.

The following steps take a new configuration from off to enforcing.

<Steps>
  <Step title="Allow Inference hooks for your organization">
    In claude.ai, open the **Data and privacy** page under **Organization settings** and find the **Inference hooks** section. Turn on **Allow for your organization**.

    Turning this on unlocks the Inference hooks settings page and always forces **Enforce verdicts** off, so allowing the feature never starts inspection by itself: even a configuration that previously had enforcement on stays uninspected until you turn **Enforce verdicts** back on in the final step.
  </Step>

  <Step title="Open the Inference hooks settings page">
    Still in **Data and privacy**, open the **Inference hooks** section to reach the Inference hooks settings page. It lives under **Data and privacy** rather than as its own entry in the settings nav, so its breadcrumb reads **Data and privacy / Inference hooks**. Until you save an endpoint, the page warns that prompts aren’t being inspected yet, and **Enforce verdicts** stays off with a **Requires endpoint** badge.
  </Step>

  <Step title="Configure your endpoint">
    Click **Configure** to open the **Set up endpoint** dialog box and enter the **Endpoint URL**: the `https://` URL that receives verdict requests. Only `https://` URLs are accepted.

    The dialog box asks for nothing else at this point: custom request headers come in step 5, and failure handling in step 6. Click **Next** to save. Once an endpoint is saved, the button reads **Edit**.
  </Step>

  <Step title="Store your signing secret">
    The first save generates your webhook signing secret and reveals it once. Copy it and store it securely before clicking **Next**: the secret cannot be retrieved later, only [rotated](https://platform.claude.com/docs/en/manage-claude/inference-hooks-configuration#rotate-your-signing-secret).

    Your AI security server uses this secret to verify the signature on every request it receives, including the connection test in the next step. For the verification procedure, see [Verify the signature](https://platform.claude.com/docs/en/manage-claude/inference-hooks-endpoint#verify-the-signature).
  </Step>

  <Step title="Add request headers and test the connection">
    Clicking **Next** on the signing secret dialog box reopens the endpoint dialog box, now with two more controls:

    * **Custom request headers:** up to 16 static headers sent with every verdict request so your AI security server can authenticate the caller. Header values are stored encrypted and never shown again; after saving, only the header names are displayed. Because values are write-only, saving any change to the headers requires re-entering every value. Changing the endpoint URL clears all stored header values so your credentials are never sent to a new destination; re-enter them after a URL change. Header names must use standard HTTP token characters with `-` rather than `_`, and must not collide with reserved names (request-framing headers such as `Content-*` and `Host`, proxy and cookie headers, client-address headers such as `X-Forwarded-*`, the `webhook-*` signature headers, and the `X-Anthropic-*` prefix). Values must be printable ASCII.
    * **Test connection:** Claude sends a synthetic test prompt to the URL and headers currently in the form, not the saved values, so re-enter any stored header values before testing. On success, the result reports whether your AI security server returned an allow or a deny verdict for the test prompt, which surfaces a deny-everything default before you start enforcing. It also shows the round-trip time Anthropic measured for that one test request, on a new connection, including the connection handshake. The test sends no file frame. A verdict shows only that your server answered, not that it inspects file frames or accepts large request bodies; see the **Turn on file checks (beta)** step.

    Click **Save** to store any headers you entered.

    Common failure results:

    | Result | What to check |
    | ----- | ----- |
    | URL rejected | The URL failed a structural check. Use an `https://` URL on port 443. |
    | Private or internal IP | The URL’s host is a private or internal IP address, an IPv6 address, or `localhost`. Use a publicly routable host. |
    | Timeout | The AI security server did not return a verdict within the timeout. |
    | Transport error | DNS resolution, the TLS handshake, or the connection failed, or the hostname resolves to a private address. |
    | Non-200 status | The AI security server responded with a status other than 200. Verdicts must come back as HTTP 200; redirects are not followed and count as failures. |
    | Unparseable response | The AI security server responded, but the body is not a valid verdict. |
    | Signing secret required | Your organization has no signing secret, so the test would be sent unsigned. Click **Generate secret** under **Request signing**, then test again. |
  </Step>

  <Step title="Choose failure handling and timeout">
    Under **Failure handling**, set **Mode** to choose what occurs while the AI security server is unreachable or verdicts time out:

    * **Block the request:** stop inference when your AI security server can’t deliver a verdict (fail closed).
    * **Allow the request:** let the request proceed to the model without inspection (fail open).

    For a file, **Block the request** refuses the file and **Allow the request** lets it proceed. In some failures, a file can be refused under either setting, even with file checks off. If Anthropic can’t read whether your organization may use Inference hooks, a file proceeds unchecked under **Block the request**, and your size limit doesn’t apply.

    The dropdown menu’s third option, **Shadow mode**, is a rollout tool rather than a failure policy; see [Shadow mode](https://platform.claude.com/docs/en/manage-claude/inference-hooks-configuration#shadow-mode).

    Then set **Prompt verdict timeout (ms)**, under the **Check prompts and tool calls** switch: 1 to 10,000ms, with a default of 5,000ms. If the page doesn’t show that switch, the timeout is under **Failure handling**. The budget covers the entire exchange, and a slower verdict counts as an unreachable server, so set the lowest value your server can reliably meet. You can change it while **Check prompts and tool calls** is off, because **Test connection** and the circuit breaker’s recovery checks also use it. File checks have a timeout of their own; see [Choose what to check](https://platform.claude.com/docs/en/manage-claude/inference-hooks-configuration#choose-what-to-check).

    **Mode** saves when you select an option. To save a new timeout, click **Save changes**. When you first save the endpoint, the defaults are **Allow the request** and 5,000ms.
  </Step>

  <Step title="Turn on file checks (beta)">
    <Warning>
      A server that hasn’t been updated for file frames normally answers `allow` to them, because the protocol tells it to allow a frame type that it doesn’t recognize. That server allows every file, whatever your **Failure handling** setting; see [Forward compatibility](https://platform.claude.com/docs/en/manage-claude/inference-hooks-endpoint#forward-compatibility).
    </Warning>

    First, add your rules for the [file frame](https://platform.claude.com/docs/en/manage-claude/inference-hooks-endpoint#the-file-frame). Make your server return a verdict for prompts too, even if it handles only files: **Test connection** sends only a test prompt, and after the [circuit breaker](https://platform.claude.com/docs/en/manage-claude/inference-hooks-configuration#circuit-breaker) trips, recovery checks send only a prompt. If your server doesn’t answer it, the breaker stays tripped until you turn **Enforce verdicts** back on.

    To try your rules first, note your **Mode**, then use [shadow mode](https://platform.claude.com/docs/en/manage-claude/inference-hooks-configuration#shadow-mode). There’s no shadow mode for files alone, so it also stops blocking prompts and tool calls. To keep enforcing those, return `allow` for each file frame, and log the verdict that you would have returned. Failed file frames then count toward the circuit breaker, and a trip also stops prompt checks.

    Then, turn on **Check files** and confirm. Change **Largest file size (MB)** or **File verdict timeout (ms)** if you need to, and click **Save changes**; see [Choose what to check](https://platform.claude.com/docs/en/manage-claude/inference-hooks-configuration#choose-what-to-check). Turn on **Send file content** only if your server needs the file’s bytes and accepts [request bodies up to 64 MiB](https://platform.claude.com/docs/en/manage-claude/inference-hooks-endpoint#request-size), or lower **Largest file size (MB)** so that file frames fit.
  </Step>

  <Step title="Choose a rollout percentage">
    Under **Rollout**, set **Requests inspected (%)** to run inspection on a percentage of requests while you bring your AI security server up. The value ranges from 0 to 100: 100 inspects everything, and 0 turns inspection off.

    Each request rolls once for its whole conversation turn, so a single conversation can be partially inspected across turns. Requests and files outside the sampled percentage proceed without inspection, even when failure handling is set to **Block the request**.
  </Step>

  <Step title="Turn on Enforce verdicts">
    To evaluate verdicts against live traffic without blocking anyone at first, set **Mode** to **Shadow mode** (step 6) before turning on enforcement; see [Shadow mode](https://platform.claude.com/docs/en/manage-claude/inference-hooks-configuration#shadow-mode).

    Turn on **Enforce verdicts** to gate Claude on your AI security server’s verdict for each check you turn on, then confirm in the dialog box, which restates your failure handling choice. Allow about a minute for the change to reach every Anthropic server; requests already in flight complete under the old setting. Turning it off stops all checks, again within about a minute; your configuration is kept.

    **Validate tool calls** sends the tool calls in each of Claude’s responses to your AI security server and waits for its verdict before they run; see [The tool call frame](https://platform.claude.com/docs/en/manage-claude/inference-hooks-endpoint#the-tool-call-frame). It is on by default in a new configuration. It has no effect while **Enforce verdicts** is off. While **Check prompts and tool calls** is off, it shows as off and you can’t change it. A change to it takes about a minute to reach every Anthropic server, as with **Enforce verdicts**.

    If you turned on file checks and your server’s records look right, set **Mode** back to the one you noted, or, if you stayed in your **Mode**, return your real verdicts. Once you’re enforcing, wait about a minute. Then, in a chat on claude.ai, upload one file that your rules deny, and see it refused. Don’t use a plain text or code file, because it might get no file check. Check that your server’s records show the deny. If the file goes through, look at **Recent errors**, your rules, **Enforce verdicts**, **Mode**, **Requests inspected (%)**, and **Who is inspected**.
  </Step>
</Steps>

## Choose what to check

On the Inference hooks settings page, choose what goes to your AI security server. **Enforce verdicts** is the main control, so none of these switches sends anything while it’s off.

* **Check prompts and tool calls:** sends each prompt to your server. It’s on by default.
* **Validate tool calls:** also sends each tool call. It’s on by default, and it works only while **Check prompts and tool calls** is on.
* **Check files:** sends a file frame for each file that a file check covers, and waits for the verdict. It’s off by default.
* **Send file content:** adds the whole file to file frames, where the upload route can send it. The whole file can include parts that the app doesn’t show. It’s off by default, and you can turn it on only while **Check files** is on. See [File content in the file frame](https://platform.claude.com/docs/en/manage-claude/inference-hooks-endpoint#file-frame-content).

Each switch asks you to confirm, then saves on its own.

Before you turn on **Check files**, update your server: one that allows unknown frames allows every file. The **Turn on file checks (beta)** step in [Set up Inference hooks](https://platform.claude.com/docs/en/manage-claude/inference-hooks-configuration#set-up-inference-hooks) says how. A file check doesn’t cover every upload; see [What a file check covers](https://platform.claude.com/docs/en/manage-claude/inference-hooks-file-checks#what-a-file-check-covers). Organizations on a HIPAA-ready Enterprise plan, and a few other organization types, can’t use the file settings, which don’t show for them, or turn off **Check prompts and tool calls**. An organization that moves to that plan loses its file checks, with no notice on the settings page.

You can set these values under **Check files**, even while that switch is off:

* **File verdict timeout (ms):** 1 to 10,000ms, with a default of 10,000ms. It covers the entire exchange, including sending the frame, and a slower verdict counts as an unreachable server.
* **Largest file size (MB):** whole numbers from 1 to 30, with a default of 30. You can lower the limit, and you can’t raise it above 30. A covered file over your limit is refused, except in the cases under [What a file check doesn’t cover](https://platform.claude.com/docs/en/manage-claude/inference-hooks-file-checks#what-a-file-check-doesnt-cover). Here 1 MB means 1,048,576 bytes.

To save a change to either one, click **Save changes** or press Enter. **Discard** drops your edit.

Also under **Check files**, **Files over the limit** saves your choice right away and sets what happens to a covered file over your size limit:

* **Block (default):** refuses the file, except in shadow mode or outside the rollout percentage.
* **Allow with no check:** passes the file with no file frame, so a member can skip the check by making a file larger than the limit.

Turning **Check files** off also turns **Send file content** off, and your file size limit no longer applies. If you turn it back on, **Send file content** stays off until you turn it on again.

A change to a switch or value here takes about a minute to reach every Anthropic server.

### Check Microsoft Purview sensitivity labels (MIP labels) without file content

Your AI security server can decide on a file from its sensitivity labels alone. With **Send file content** off, which is the default, a file frame holds none of the file’s bytes or text.

That’s true of file frames only. While **Check prompts and tool calls** is on, which is the default, Anthropic also sends your server prompt frames, and one can hold text extracted from a file that you allowed.

With that switch off, your server doesn’t get that text. It also gets no members’ prompts, no tool calls, and no [text that an app puts in a message](https://platform.claude.com/docs/en/manage-claude/inference-hooks-file-checks#what-a-file-check-doesnt-cover), so your server checks none of those.

Follow the **Turn on file checks (beta)** step in [Set up Inference hooks](https://platform.claude.com/docs/en/manage-claude/inference-hooks-configuration#set-up-inference-hooks). With your rules, add one that reads `file.sensitivity_labels.type` in each [file frame](https://platform.claude.com/docs/en/manage-claude/inference-hooks-endpoint#the-file-frame). Anthropic reads Microsoft Purview Information Protection labels from Word, Excel, PowerPoint, and PDF files. It reads them from the file’s own bytes, whether **Send file content** is on or off. The frame gives one of four answers, in `sensitivity_labels.type`. What your rule does with each answer is your policy, and it must say what to do with `not_checked` and `unreadable`. Treat a value that you don’t know as `not_checked`.

| Answer | What it means | What to consider |
| ----- | ----- | ----- |
| `found` | `labels` lists the labels that Anthropic found, up to 16. | Compare each `label_id` with the GUIDs of the labels that your rule blocks, and deny on a match. A file names only the label that was applied, so list each sublabel too. Microsoft’s [Create and configure sensitivity labels and their policies](https://learn.microsoft.com/purview/create-sensitivity-labels) shows how to list them. The list can be empty or incomplete, so no match doesn’t show that the file has none of your labels. If `labels` is empty, apply your policy for unlabeled files. |
| `unreadable` | The file can hold a label, but Anthropic couldn’t read one. | If your rule denies this answer, it blocks old Office files with no label. It also blocks encrypted newer Office files and PDF files that need a password or key, if they have no readable label, and files with any other `unreadable` reason, such as damaged files. If it allows this answer, a file gets past a label rule, because a person can cause this answer, for example by encrypting the file. |
| `not_applicable` | Anthropic doesn’t read labels from this kind of file, such as an image or a text file. | Labels tell you nothing about it. A person can cause this answer, for example by putting a labeled file in a ZIP file. Choose allow or deny from the frame’s other fields, and its content if you send it. |
| `not_checked` | Anthropic didn’t read the labels, or the read didn’t finish. Label reads are part of the beta, and while Anthropic pauses them, files that can hold a label give this answer. | If your rule denies this answer, it blocks harmless files at times, because Anthropic can skip a read, and a read can be slow or fail. If it allows this answer, a labeled file gets through whenever a read is skipped or fails, as it does during a pause. A file can also be built to make the read fail. |

A rule that denies `unreadable` doesn’t block every encrypted file: a PDF file that opens with no password normally gives `found`, and an encrypted ZIP file normally gives `not_applicable`. For every answer, reason, and field, see [Sensitivity labels in the file frame](https://platform.claude.com/docs/en/manage-claude/inference-hooks-endpoint#file-frame-sensitivity-labels).

Before you rely on your rule, test it with files that your organization labeled.

A label is only text in the file. Anyone who can edit a file can change or remove its labels. So, a label rule catches mistakes, not a member who sets out to get around it. Don’t allow a file only because no label was found.

## Shadow mode

Shadow mode runs your hook against live traffic so that you can see its verdicts. Your AI security server receives what you chose to check and returns verdicts exactly as it would when enforcing, but a deny blocks nothing: a request proceeds to the model, even when your server denies it or can’t be reached. Use it to tune your policy against your organization’s real traffic before you start enforcing. With **Validate tool calls** on, your server also receives tool call frames in shadow mode, and no tool call is blocked.

With **Check files** on, a few files are still refused in shadow mode, for example if Anthropic can’t read your organization’s settings.

To use shadow mode, set **Mode** to **Shadow mode** under **Failure handling**, then turn on **Enforce verdicts** so prompts flow to your AI security server. While it is active, the settings page shows a **Shadow mode — not blocking** badge. To leave shadow mode, set **Mode** back to **Allow the request** or **Block the request**; verdicts are enforced again once enforcement is on.

## Exclusions

Under **Who is inspected**, with **Limit by role** turned on, select the roles to exclude from Inference hooks. A member who is assigned an excluded role is left out of inspection only if that member is set to **Custom roles**. With **Check files** on, a member who is left out also has no file check, and your [size limit](https://platform.claude.com/docs/en/manage-claude/inference-hooks-file-checks#what-a-file-check-doesnt-cover) doesn’t apply to that member. Only custom roles your organization created can be excluded; the built-in roles aren’t offered. Select them in the role selector, whose placeholder reads **Select roles to exclude**, and manage who holds each role from the roles admin page (**Manage roles**); changing exclusions requires identity management permission. The list is empty by default, and with no roles excluded, every governed request is inspected, unless **Inspect** is set to **Only selected roles**.

Exclusion applies to a user’s interactive sessions. Changes to the exclusion list are recorded in your organization’s [Activity Feed](https://platform.claude.com/docs/en/manage-claude/compliance-activity-feed) as role permission changes (`rbac_role_permission_added` and `rbac_role_permission_removed`).

### Inspect only selected roles

Everything in the **Who is inspected** section sits behind one switch, **Limit by role**. When you turn the switch on, **Inspect** starts on **Everyone except excluded roles**, and the excluded roles are selected under it as described above.

To try Inference hooks on part of your organization first, turn on **Limit by role**, set **Inspect** to **Only selected roles**, and select the roles in the dialog box that opens. From then on, only members who are set to **Custom roles** and are assigned a selected role are inspected. Members set to any other role, such as **User** or **Owner**, are not inspected, even if they are assigned a selected role. That includes you if you are set to **Owner** or **Primary owner**. Remove every excluded role before you switch: an organization uses exclusions or selected roles, not both. After the switch, add or remove roles in the role selector under **Inspect**. To go back to inspecting everyone, turn **Limit by role** off: after you confirm, this removes every excluded role and turns **Only selected roles** off.

While **Only selected roles** is set:

* A custom role whose **Capability access** is **All capabilities** or **All generally available** counts only if you select it, like any other role.
* If no member set to **Custom roles** is assigned a selected role, no member is inspected.
* Requests with no member behind them are not inspected, such as requests made with API keys, and Claude Tag conversations in Slack.

Changes to **Inspect** and to the inspected roles are recorded in your organization’s [Activity Feed](https://platform.claude.com/docs/en/manage-claude/compliance-activity-feed).

## Custom blocked prompt message

Under **Custom blocked prompt message**, set custom text of up to 500 characters that is appended to the error an end user sees when your AI security server denies a request or a file (typically who to contact or where to request an exception). The final message is your AI security server’s per-request `deny_reason` (when present), a blank line, then this text. With no custom text configured, a built-in default directs the user to contact their administrators; you can also switch the appended message off entirely so the user sees only the `deny_reason`.

## Monitor your AI security server

The endpoint health area of the Inference hooks settings page shows:

* **Endpoint status:** Healthy, Tripped, Not enforcing, or Not configured before an endpoint is saved.
* **Failures per minute:** webhook failures over the last 2 minutes, averaged.
* **Block rate:** denials as a share of your AI security server’s verdicts, shown while the rollout percentage is below 100.
* **Circuit breaker tripped:** when the breaker last tripped, if it has.
* **Recent errors:** each entry shows when the failure occurred, an error type, and a category. The category is `webhook_error` for a problem with your endpoint or the connection to it, or `relay_error` for a failure inside Anthropic’s systems. A `DlpWebhookStatusError` entry can also show the HTTP status your AI security server returned and the size of the request body Anthropic sent, such as `HTTP 413` · `1.3 MB`. Entries never include request content or your endpoint URL. The list keeps the 10 most recent failures and clears an hour after the last one.

The error types in **Recent errors** mean:

| Error shown | What it means | Counts toward the circuit breaker |
| ----- | ----- | ----- |
| `DlpWebhookTimeoutError` · `webhook_error` | Your AI security server didn’t return a verdict within the timeout you set. | Yes |
| `DlpWebhookStatusError` · `webhook_error` | Your AI security server answered with an HTTP status other than 200, such as a redirect. | Yes |
| `DlpWebhookResponseError` · `webhook_error` | Your AI security server answered 200, but the body isn’t a valid verdict or is larger than 64 KiB. | Yes |
| `DlpWebhookTransportError` · `webhook_error` | The connection failed or dropped before a complete answer arrived: for example, the hostname didn’t resolve or resolved to a private address, the connection was refused or reset, or the TLS handshake failed. A network problem on Anthropic’s side can also show up this way. | No |
| `DlpWebhookDisallowedAddressError` · `webhook_error` | The endpoint URL’s host is a private or internal IP address, an IPv6 address, or `localhost`. A hostname that resolves to such an address shows as a transport error instead. | Yes |
| `DlpWebhookBlockedError` · `webhook_error` | The endpoint URL isn’t an `https://` URL on port 443, or can’t be parsed, so no request was sent. | No |
| `DlpWebhookRelayError` · `relay_error` | The failure was inside Anthropic’s systems, and your AI security server usually wasn’t contacted. | No |

In shadow mode, no error counts toward the circuit breaker.

The panel is best-effort: if Anthropic cannot read the counters it shows zero failures and no errors rather than an error of its own, so a healthy-looking panel is not by itself proof that your AI security server is healthy. **Failures per minute** counts every failure, including the network and DNS errors that never trip the circuit breaker, so it can be high while **Circuit breaker tripped** stays empty.

## Circuit breaker

Sustained webhook failures attributable to your AI security server trip the circuit breaker, which stops enforcement: your server is no longer contacted, and your **Failure handling** choice applies to every inspected request. With **Block the request** selected, users in your organization are blocked until the breaker resets. When the breaker trips, administrators are also notified in the claude.ai notification center.

Failed file checks count toward the same breaker as failed prompt and tool call checks, and a trip stops checks of every kind. An HTTP `413` from your server is a failure. So, if **Send file content** is on and your server refuses large request bodies, repeated large uploads can trip the breaker. Prompts and files then fail or go uninspected, depending on your **Failure handling** setting. Make your server [accept the full request size](https://platform.claude.com/docs/en/manage-claude/inference-hooks-endpoint#request-size). If it can’t, lower **Largest file size (MB)** so that file frames stay under what it accepts.

Each trip is also recorded in your organization’s [Activity Feed](https://platform.claude.com/docs/en/manage-claude/compliance-activity-feed) as an `inference_hooks_circuit_breaker_tripped` activity, so your security team or vendor can alert on trips from monitoring they already run, such as a SIEM that ingests the feed. One activity is recorded for each trip, not one for each affected request. Recording requires the Compliance API to be enabled for your organization; see [Set up the Compliance API](https://platform.claude.com/docs/en/manage-claude/compliance-api-access).

To recover, fix the server, then turn **Enforce verdicts** back on to reset the breaker.

The breaker can also reset on its own. Starting 3 minutes after the trip, Anthropic checks whether your server has recovered. At most about once per minute, it sends your server a test request in the background. No user request is involved. If your server responds with a valid verdict, allow or deny, the breaker resets and enforcement resumes. Otherwise, the breaker stays tripped and the checks continue. That request is a prompt, so a server that handles only files must answer it too; see the **Turn on file checks (beta)** step in [Set up Inference hooks](https://platform.claude.com/docs/en/manage-claude/inference-hooks-configuration#set-up-inference-hooks).

Automatic recovery runs only while your Inference hooks settings are unchanged since the trip. If you change any Inference hooks setting after a trip, including rotating the signing secret, the checks stop and the breaker no longer resets on its own; turn **Enforce verdicts** back on when your server is fixed. Automatic recovery applies only to trips: if you turn **Enforce verdicts** off yourself, enforcement stays off until you turn it back on.

## Rotate your signing secret

Click **Rotate secret** under **Request signing** to replace your signing secret. If your organization has no secret yet, the same button reads **Generate secret** and creates the first one. Rotation is an immediate cutover: the new secret is generated and revealed once, the old secret can no longer be retrieved, and no request is ever signed with both secrets, so there is no overlap period to rely on.

Requests signed with the previous secret can still arrive briefly after rotation; [Verify the signature](https://platform.claude.com/docs/en/manage-claude/inference-hooks-endpoint#verify-the-signature) covers how your AI security server should handle the switchover.

## Audit trail

Inference hooks activity is recorded in your organization’s [Activity Feed](https://platform.claude.com/docs/en/manage-claude/compliance-activity-feed): configuration changes, denials, circuit breaker trips, and requests that proceeded without inspection because no verdict could be obtained. That last kind is recorded only while **Enforce verdicts** is on and **Mode** is **Allow the request**. Its reason is `endpoint_timeout`, `endpoint_error` for any other problem calling your AI security server, or `internal_error` for a failure on Anthropic’s side. Under **Block the request** or **Shadow mode**, failed requests aren’t recorded individually. The circuit breaker’s automatic recovery isn’t recorded in any mode. While the circuit breaker is tripped, no per-request Inference hooks activities are recorded; the trip activity is the feed’s record of that window. Denial records carry identifiers that let you join each denial to the matching record in your own system. File checks add the same records for denied files and for files that proceeded because no verdict could be obtained. Such a record says that it concerned a file and holds no other file data. A file refused for its size, or refused with no verdict, adds no record. Neither does a file that proceeds because Anthropic can’t read whether your organization may use Inference hooks.

## Turn Inference hooks off

There are two levels of off:

* **Enforce verdicts** off, on the Inference hooks settings page: within about a minute, all checks stop and nothing more goes to your AI security server; requests already in flight complete under the old setting. The settings page stays available, so use this to pause enforcement while you work on your AI security server.
* **Allow for your organization** off, in **Data and privacy** settings: all checks stop, and the Inference hooks settings become unavailable until you turn it back on. Your endpoint configuration, custom headers, and signing secret are kept either way; turning it back on forces **Enforce verdicts** off and clears a tripped circuit breaker, so turn enforcement on again when you are ready.

## Next steps

<CardGroup cols={2}>
  <Card title="File checks (beta)" href="https://platform.claude.com/docs/en/manage-claude/inference-hooks-file-checks">
    What a file check covers.
  </Card>

  <Card title="Develop an Inference hooks integration" href="https://platform.claude.com/docs/en/manage-claude/inference-hooks-endpoint">
    Build the AI security server: the request and verdict schemas, signature verification, and operational semantics.
  </Card>

  <Card title="Inference hooks overview" href="https://platform.claude.com/docs/en/manage-claude/inference-hooks">
    What Inference hooks are, how the verdict round trip works, and what gets sent to your AI security server.
  </Card>
</CardGroup>