---
title: Develop an Inference hooks integration
url: https://platform.claude.com/docs/en/manage-claude/inference-hooks-endpoint
description: Build the AI security server that receives signed Inference hooks requests, verifies them, and returns allow or deny verdicts.
---

<Note>
  Inference hooks are available only to Claude Enterprise organizations.
</Note>

An Inference hooks integration is an AI security server: an HTTPS service that Anthropic calls. For each governed request, your server receives a signed `POST` carrying the conversation transcript and responds with an allow or deny verdict. With [file checks](https://platform.claude.com/docs/en/manage-claude/inference-hooks-file-checks) on, it receives a file frame in the same way. This page documents the protocol for building that server: the request and verdict schemas, signature verification, and the operational contract.

To turn Inference hooks on and point them at your endpoint, see [Configure Inference hooks](https://platform.claude.com/docs/en/manage-claude/inference-hooks-configuration). To learn what Inference hooks are and when to use them, see the [Inference hooks overview](https://platform.claude.com/docs/en/manage-claude/inference-hooks).

## Get a first verdict round trip

The smallest working integration is a server that reads each request and allows it. Run one of the following servers and expose it at a public `https://` URL. For example, put it behind a TLS-terminating reverse proxy on a host you control, not a reverse-tunnel service (see [Receive a request](https://platform.claude.com/docs/en/manage-claude/inference-hooks-endpoint#receive-a-request)). Then have your administrator [set it as the endpoint and test the connection](https://platform.claude.com/docs/en/manage-claude/inference-hooks-configuration). The **Test connection** result reports the allow verdict your server returned.

<CodeGroup exclude="shell">
  ```python Python
  # Run with: python server.py
  from http.server import BaseHTTPRequestHandler, ThreadingHTTPServer


  class VerdictHandler(BaseHTTPRequestHandler):
      protocol_version = "HTTP/1.1"  # keep the connection open between verdicts

      def do_POST(self):
          # Drain the body; transcripts can be megabytes.
          self.rfile.read(int(self.headers.get("Content-Length", 0)))
          verdict = b'{"action": "allow"}'
          self.send_response(200)
          self.send_header("Content-Type", "application/json")
          self.send_header("Content-Length", str(len(verdict)))
          self.end_headers()
          self.wfile.write(verdict)


  ThreadingHTTPServer(("", 8000), VerdictHandler).serve_forever()
  ```

  ```typescript TypeScript
  // Run with: node server.ts
  import { createServer } from "node:http";

  createServer((request, response) => {
    // Drain the body before answering; transcripts can be megabytes.
    request.resume();
    request.on("end", () => {
      response.writeHead(200, { "Content-Type": "application/json" });
      response.end('{"action": "allow"}');
    });
  }).listen(8000);
  ```

  ```csharp C#
  #:sdk Microsoft.NET.Sdk.Web
  #:property PublishAot=false
  // Run with: dotnet run server.cs

  var app = WebApplication.Create();

  app.MapPost("/{**path}", async (HttpRequest request) =>
  {
      // Drain the body; transcripts can be megabytes.
      await request.Body.CopyToAsync(Stream.Null);
      return Results.Text("""{"action": "allow"}""", "application/json");
  });

  app.Run("http://0.0.0.0:8000");
  ```

  ```go Go
  // Run with: go run server.go
  package main

  import (
  	"io"
  	"log"
  	"net/http"
  )

  func main() {
  	http.HandleFunc("POST /", func(writer http.ResponseWriter, request *http.Request) {
  		// Drain the body so the connection can be reused; transcripts can be megabytes.
  		io.Copy(io.Discard, request.Body)
  		writer.Header().Set("Content-Type", "application/json")
  		writer.Write([]byte(`{"action": "allow"}`))
  	})
  	log.Fatal(http.ListenAndServe(":8000", nil))
  }
  ```

  ```java Java
  // Run with: java VerdictServer.java
  import com.sun.net.httpserver.HttpServer;

  void main() throws IOException {
      HttpServer server = HttpServer.create(new InetSocketAddress(8000), 0);
      server.createContext("/", exchange -> {
          // Drain the body without buffering it; transcripts can be megabytes.
          exchange.getRequestBody().transferTo(OutputStream.nullOutputStream());
          byte[] verdict = "{\"action\": \"allow\"}".getBytes(StandardCharsets.UTF_8);
          exchange.getResponseHeaders().set("Content-Type", "application/json");
          exchange.sendResponseHeaders(200, verdict.length);
          try (OutputStream responseBody = exchange.getResponseBody()) {
              responseBody.write(verdict);
          }
      });
      server.setExecutor(Executors.newVirtualThreadPerTaskExecutor());
      server.start();
  }
  ```

  ```php PHP
  <?php
  // Run with: php -S 0.0.0.0:8000 server.php

  // Drain the body; transcripts can be megabytes.
  file_get_contents('php://input');

  http_response_code(200);
  header('Content-Type: application/json');
  echo '{"action": "allow"}';
  ```

  ```ruby Ruby
  # webrick is a regular gem in Ruby 3.4: gem install webrick, or add gem "webrick".
  # Run with: ruby server.rb
  require "webrick"

  server = WEBrick::HTTPServer.new(Port: 8000)
  server.mount_proc("/") do |request, response|
    request.body # Drain the body; transcripts can be megabytes.
    response.status = 200
    response["Content-Type"] = "application/json"
    response.body = '{"action": "allow"}'
  end
  server.start
  ```

  ```rust Rust
  // Run with: cargo run
  // Drain the body; transcripts can be megabytes.
  async fn verdict(_body: Bytes) -> Json<Value> {
      Json(json!({ "action": "allow" }))
  }

  #[tokio::main]
  async fn main() -> std::io::Result<()> {
      let app = Router::new()
          .fallback(post(verdict))
          .layer(DefaultBodyLimit::max(64 * 1024 * 1024));
      let listener = TcpListener::bind("0.0.0.0:8000").await?;
      axum::serve(listener, app).await
  }
  ```
</CodeGroup>

<Note>
  These servers accept every request, including unsigned ones. Add [signature verification](https://platform.claude.com/docs/en/manage-claude/inference-hooks-endpoint#verify-the-signature) before you enforce.
</Note>

## Receive a request

Anthropic sends an HTTPS `POST` to the URL your administrator configures. The whole configured URL is the endpoint: there is no fixed path suffix, so choose any path that suits your server.

Host your AI security server where Anthropic can reach it: an `https://` URL on port 443, on a publicly routable host. Private, loopback, and carrier-grade NAT ranges are refused at connect time. The server must have a certificate that validates against the public CA trust store, and it must respond without redirects. The host must have an IPv4 address, which Anthropic uses even when the host also has IPv6 addresses; a URL whose host is `localhost` or an IPv6 address is refused. The configured URL must be the final destination. Reverse-tunnel hosts (ngrok and similar tunnel services) are not supported: Anthropic’s network policy blocks them. Host your server on a domain you control. [Configure Inference hooks](https://platform.claude.com/docs/en/manage-claude/inference-hooks-configuration) covers how your administrator sets and tests the URL.

Every request carries these fixed headers, along with any [custom request headers](https://platform.claude.com/docs/en/manage-claude/inference-hooks-configuration) your administrator configured and, once your organization has a signing secret, the `webhook-*` signature headers described in [Verify the signature](https://platform.claude.com/docs/en/manage-claude/inference-hooks-endpoint#verify-the-signature):

| Header | Value |
| ----- | ----- |
| `Content-Type` | `application/json` |
| `User-Agent` | `anthropic-dlp/1` |
| `Accept-Encoding` | `identity` |

There are three hook events, told apart by the top-level `type` field. The prompt frame is sent once for each governed inference request, before inference starts. The tool call frame is sent when a model response contains tool calls, before any of them runs, in organizations that have **Validate tool calls** on. The [file frame](https://platform.claude.com/docs/en/manage-claude/inference-hooks-endpoint#the-file-frame) is sent for a file that a file check covers, before the file is stored, in organizations that have **Check files** on. In each case, Anthropic waits until your AI security server responds or the verdict timeout elapses. An organization can receive some frames and not others, so don’t assume that you get every kind.

## The prompt frame

The request body is a JSON object with these fields:

| Field | Type | Description |
| ----- | ----- | ----- |
| `type` | string | The hook event: `"prompt"`, `"tool_call"` (see [The tool call frame](https://platform.claude.com/docs/en/manage-claude/inference-hooks-endpoint#the-tool-call-frame)), or `"file"` (see [The file frame](https://platform.claude.com/docs/en/manage-claude/inference-hooks-endpoint#the-file-frame)). Handle an unrecognized value gracefully (see [Forward compatibility](https://platform.claude.com/docs/en/manage-claude/inference-hooks-endpoint#forward-compatibility)). |
| `request_id` | string | Opaque per-frame identifier for correlation. Equals the `webhook-id` header. |
| `tenant_id` | string or null | Opaque identifier for the organization the request belongs to. |
| `actor` | object | The principal the request is attributed to, discriminated on `type` (`"user"`; for new values, see [Forward compatibility](https://platform.claude.com/docs/en/manage-claude/inference-hooks-endpoint#forward-compatibility)). It holds the user’s `id`, `email_address`, and `groups` (see [User groups](https://platform.claude.com/docs/en/manage-claude/inference-hooks-endpoint#user-groups)), each of which can be null. The `id` is a tagged identifier, such as `user_01AbCd...`, that is stable across requests for the same account. |
| `source` | object | Where the request came from: the Claude product (`application`) and the kind of app (`client`). See [Source values](https://platform.claude.com/docs/en/manage-claude/inference-hooks-endpoint#source-values). |
| `messages` | array | The conversation transcript up to the current model call. See [Content blocks](https://platform.claude.com/docs/en/manage-claude/inference-hooks-endpoint#content-blocks). |
| `session_id` | string or null | Opaque conversation identifier, when one exists. Don’t parse it. For Claude Code it is a best-effort, client-asserted session identifier. |
| `model` | string or null | Public model identifier for this request, when available. |
| `metadata` | object | Reserved extension map of string keys to string values, sent empty today. Require nothing from it, and tolerate its absence, its presence, and any keys that appear. |

An example request body:

```json
{
  "type": "prompt",
  "request_id": "req_abc123",
  "tenant_id": "11111111-1111-1111-1111-111111111111",
  "actor": {
    "type": "user",
    "id": "user_01AbCdEfGhIjKlMnOpQrStUv",
    "email_address": "alice@example.com",
    "groups": [{ "name": "Finance" }]
  },
  "source": {
    "application": "claude-ai",
    "client": "web"
  },
  "session_id": "22222222-2222-2222-2222-222222222222",
  "model": "claude-sonnet-4-5",
  "messages": [
    {
      "role": "user",
      "content": [
        {
          "type": "text",
          "text": "Summarize the attached report."
        },
        {
          "type": "attachment",
          "file_name": "q2-report.txt",
          "media_type": "text/plain",
          "size_bytes": null,
          "text": "Q2 revenue grew 14% quarter over quarter..."
        }
      ]
    }
  ],
  "metadata": {}
}
```

### User groups

`actor.groups` names the [groups](https://platform.claude.com/docs/en/manage-claude/user-management#groups-and-roles) that the user is in, whether they were created in claude.ai or provisioned by your identity provider. Handle each of these cases:

* **A list of objects:** Each object gives the `name` of one group.
* **An empty list:** The user is in no groups.
* **Null or absent:** The groups aren’t known. Expect this on every request whose `actor.id` is null, such as a connection test and many requests from Claude Tag. It also happens when Anthropic can’t look up the groups. Don’t read it as an empty list, and give your server a default policy for it.

Two groups can have the same name, and a name can change. A rule that matches a name applies to every group with that name, and stops applying to a group that is renamed.

### Content blocks

Each entry in `messages` has a `role` of `user` or `assistant` (tool results appear under the `user` role, matching the public Messages API content model) and a `content` array of blocks discriminated by `type`:

| Block `type` | Fields |
| ----- | ----- |
| `text` | `text`: the text content. |
| `tool_use` | `id`: the identifier the matching tool result references. `tool_name`: the tool’s name. `input`: the arguments the model passed to the tool. `tool_info`: on a tool call frame only (left out elsewhere, never `null`), an object that says who runs or provides the tool; see [The tool call frame](https://platform.claude.com/docs/en/manage-claude/inference-hooks-endpoint#the-tool-call-frame). |
| `tool_result` | `content`: the tool’s output as text, with parts joined by newlines; binary parts such as images are replaced by placeholder markers, and raw bytes are never sent. `is_error`: whether the tool call failed. `tool_name`: the tool’s name, so a policy can condition on tool identity without cross-referencing an earlier block. `tool_use_id`: the `id` of the matching `tool_use` block. |
| `attachment` | `file_name`: the original file name or path. `media_type`: the attachment’s media type. `size_bytes`: the size of the original file. `text`: the text content of the attachment when available, such as extracted document text, an audio transcript, or link metadata. A prompt frame never holds raw attachment bytes. |

Apart from `type`, a `text` block’s `text`, and a `tool_result` block’s `content` and `is_error`, any of these fields can be `null` when the value isn’t known; for example, an image arrives as an `attachment` block with `file_name` and `text` set to `null`.

A block whose `type` you don’t recognize is a forward-compatible addition. The only field it guarantees is `type`; your policy may inspect whatever other fields are present, but must not reject the request because of an unrecognized type.

### What the transcript contains

The transcript is the conversation up to the current model call: message text, tool calls and their results, extracted attachment text, and prior turns. It never includes system prompts, tool definitions, Claude’s hidden reasoning, or raw file bytes. Only a [file frame](https://platform.claude.com/docs/en/manage-claude/inference-hooks-endpoint#the-file-frame) can hold a file’s bytes. If Claude gets only an attachment’s file path, the transcript holds only the text that tools return from the file.

Document text can arrive in an `attachment`, `text`, or `tool_result` block, so check all three. For content that isn’t sent, see [Current limitations of Inference hooks](https://platform.claude.com/docs/en/manage-claude/inference-hooks#current-limitations).

A turn whose every block is excluded is omitted entirely, so don’t assume strict user and assistant alternation.

With [async tools](https://platform.claude.com/docs/en/agents-and-tools/tool-use/async-tools), an application can answer a tool call right away and send the tool’s output after the conversation has moved on from the call. Each of these arrives as a `tool_result` block, so several blocks can have the same `tool_use_id`. The API can add short text for Claude to the transcript (see [Text that the API adds](https://platform.claude.com/docs/en/agents-and-tools/tool-use/make-tool-calls-async#text-that-the-api-adds)). Examples are a header in a result and a prefix on each line of late output. A rule that depends on the start of a line or that spans lines can miss that output. Match inside a line where you can.

Transcripts are sent untruncated, so a long conversation with large attachments produces a large request body. In practice the model’s context window keeps bodies under about 10 MB, but the protocol allows up to 64 MiB. Several common defaults are much smaller, including nginx `client_max_body_size` at 1 MB and Express `express.json()` at 100 kB, and a rejected body counts as a webhook failure, so under **Allow the request** failure handling an oversized prompt would reach the model uninspected.

### Source values

`source.application` names the Claude product, and `source.client` names the kind of app it’s used in. For example, Claude Code can be used in a command-line tool or a desktop app.

`source.application` is an open string, not a closed enum. Common values are `claude-ai`, `claude-code`, and `cowork`; [connection tests](https://platform.claude.com/docs/en/manage-claude/inference-hooks-configuration) and automatic circuit-breaker [recovery checks](https://platform.claude.com/docs/en/manage-claude/inference-hooks-endpoint#circuit-breaker) use `config-test`. New values may appear, and your server must not reject a request because of one it doesn’t recognize.

In prompt frames and tool call frames, `source.client` normally describes the app that sent the user’s latest message in the conversation. In a file frame, it describes the app that uploaded the file. It has one of these values:

| `source.client` | Meaning |
| ----- | ----- |
| `"mobile"` | An app on a phone or tablet. |
| `"desktop"` | A desktop app. |
| `"web"` | A page in a browser, including a phone’s. |
| `"cli"` | A command-line tool. |
| `"ide"` | A code editor extension. |
| `null` or absent | The app isn’t known or is none of these. |

When you write a rule on `source.client`, plan for these cases:

* **The value can be `null` or absent for any app, including a mobile app.** It can also be `null` or absent for connection tests, scripts, and scheduled runs. Give your server a default policy for a `null` or absent value.
* **New values might appear.** Treat one you don’t recognize as `null`.
* **A user can control a session on their computer from a phone.** The value can then be the computer’s, such as `"cli"`.

Treat `source.application` and `source.client` as advisory routing metadata, not a trust boundary. Both can depend on what the app reports about itself, which Anthropic doesn’t verify. Don’t rest a security-critical policy decision on them alone.

## The tool call frame

When Claude produces tool calls, Anthropic sends one tool call frame that lists them. One verdict covers the whole frame: you can’t allow some tool calls and deny others. The frame goes to the same endpoint as the prompt frame, with the same headers, signature, and top-level fields. Code that Claude runs in the code execution tool can make tool calls too. Anthropic sends those in separate tool call frames before they run.

Some tool calls might be left out, and a response with only such calls produces no tool call frame. See [Availability in the Inference hooks overview](https://platform.claude.com/docs/en/manage-claude/inference-hooks#availability).

The frame differs from the prompt frame in three ways:

* `type` is `"tool_call"`.
* `messages` holds only the latest message, the `assistant` message Claude just produced: any `text` blocks and one `tool_use` block for each tool call the frame lists, in the order the model produced them. Earlier conversation is left out, because the prompt frame sent before that model call carried it. Read the last entry of `messages`, because the protocol may later add earlier messages before it.
* Each `tool_use` block carries a `tool_info` object that says who runs or provides the tool.

Where `session_id` is set, it is the same on both frames. The tool call frame has its own `request_id`, which is opaque like the prompt frame’s.

The frame holds each call’s arguments, not its result. A result reaches your server only when it is sent back to Claude in a later prompt frame, normally in a `tool_result` block. In Claude Code and Cowork, a result that arrives while Claude works on something else can come in a `text` block of a `user` message instead. Some results are replaced by a placeholder or left out.

### What `tool_info` tells you

`tool_info` says who runs or provides the tool, not what the tool can reach. Only `type` is on every tool. A field that doesn’t apply or isn’t known is left out, never `null`, so a `tool_info` can be just `{"type": "client"}`.

| Field | Present on | Description |
| ----- | ----- | ----- |
| `type` | Every tool | One of the values in the next table. New values might appear. Return a verdict, not an error, for one you don’t recognize. Don’t expect any other field with it. |
| `tool_type` | Every platform tool and some client tools | The versioned type of a tool that Anthropic defines, such as `web_search_20250305`. Match it exactly; don’t parse a name or a date out of it. |
| `toolset_name` | Some tools | A name for the server or group of tools that the tool belongs to. It isn’t a stable identifier. |
| `origin` | Some third-party tools | The scheme, host, and non-default port of the server’s URL. It can be a private or local address, `localhost` included. An absent `origin` means unknown, not safe. |
| `verified_origin` | Every tool that has `origin` | `true` only when Anthropic connects to the server itself. `false` means only that Anthropic hasn’t confirmed the origin. |

`type` has one of these values:

| Value | Meaning |
| ----- | ----- |
| `"platform"` | The Claude API runs the tool while it serves the request. |
| `"application"` | Anthropic runs the tool as part of the application that made the request. |
| `"third_party"` | The tool is on a server that Anthropic knows of, such as a connector or an MCP server. This doesn’t mean Anthropic has vetted the server. |
| `"client"` | Any other tool, usually one that the application calling Claude runs. |

An example `tool_use` block for a tool on an MCP server:

```json
{
  "type": "tool_use",
  "id": "toolu_01GhIjKlMnOpQrStUvWxYzAb",
  "tool_name": "crm_search",
  "input": {
    "query": "accounts renewing in Q4"
  },
  "tool_info": {
    "type": "third_party",
    "toolset_name": "crm",
    "origin": "https://mcp.crm.example.com",
    "verified_origin": true
  }
}
```

### Write rules that keep working

The protocol defines the fields on this page. It doesn’t define which values a given tool arrives with. A tool’s `tool_name`, `input` fields, and `tool_info` values can differ between Claude products and between conversations, and they can change over time. These practices keep your rules working:

* **Scan all of `input` for sensitive content.** This works however the tool is labeled.
* **Deny when any one value matches.** A rule that needs several values to match lets the call through when one of them differs or is missing.
* **Don’t allow on a name or `tool_info.type` alone.** Another tool can have the same values. Only an `origin` with `verified_origin` set to `true` confirms the server’s address.
* **Choose a verdict for calls that match no rule.** Expect names you haven’t seen.
* **Check your rules against your own traffic.** Log the `tool_name` and `tool_info` values you receive and review them regularly.

## The file frame

When a member uploads a file that a [file check](https://platform.claude.com/docs/en/manage-claude/inference-hooks-file-checks) covers, Anthropic sends a file frame before the file is stored or reaches Claude. The frame goes to the same endpoint as the other frames, with the same headers and signature, and one verdict decides that upload. File checks are in beta, and only organizations with **Check files** on receive file frames. **Test connection** doesn’t send one.

It differs from the prompt frame in these ways:

* `type` is `"file"`.
* It has a `file` object, and no `messages` or `model`.
* `session_id` is the conversation identifier that the app sent or `null` where there is no session. It isn’t proof that the conversation exists or belongs to that member, so don’t base a rule on it.

The `file` object has these fields:

| Field | Type | Description |
| ----- | ----- | ----- |
| `file_name` | string | The name that the caller gave, or one that the upload route set in its place. A long name can be cut, usually keeping the extension, so don’t rely on the last characters before the extension. |
| `media_type` | string | Best effort: read from the file’s bytes where possible, otherwise the type that the caller claimed. `application/octet-stream` when neither gives a type. |
| `size_bytes` | integer or null | The file’s size. It can be a value that the caller reported, and it’s `null` when Anthropic doesn’t know the size as it sends the frame. |
| `sensitivity_labels` | object | What Anthropic found when it looked for labels. Always present. See [Sensitivity labels](https://platform.claude.com/docs/en/manage-claude/inference-hooks-endpoint#file-frame-sensitivity-labels). |
| `content` | object | The file itself, or why it isn’t sent. Always present. See [File content](https://platform.claude.com/docs/en/manage-claude/inference-hooks-endpoint#file-frame-content). |

An example request body, with **Send file content** off:

```json
{
  "type": "file",
  "request_id": "req_def456",
  "tenant_id": "11111111-1111-1111-1111-111111111111",
  "session_id": "22222222-2222-2222-2222-222222222222",
  "actor": {
    "type": "user",
    "id": "user_01AbCdEfGhIjKlMnOpQrStUv",
    "email_address": "alice@example.com",
    "groups": [{ "name": "Finance" }]
  },
  "source": {
    "application": "claude-ai",
    "client": "web"
  },
  "metadata": {},
  "file": {
    "file_name": "q2-report.docx",
    "media_type": "application/vnd.openxmlformats-officedocument.wordprocessingml.document",
    "size_bytes": 48213,
    "sensitivity_labels": {
      "type": "found",
      "labels": [
        {
          "type": "mip",
          "label_id": "33333333-3333-3333-3333-333333333333",
          "entra_tenant_id": "44444444-4444-4444-4444-444444444444"
        }
      ]
    },
    "content": {
      "type": "not_sent",
      "reason": "not_enabled"
    }
  }
}
```

### Microsoft Purview sensitivity labels (MIP labels)

`sensitivity_labels` has a `type` of `found`, `unreadable`, `not_applicable`, or `not_checked`. `found` adds `labels`, a list of 0 to 16 labels. `unreadable` and `not_checked` add `reason`.

| `type` | What it means | `reason` values |
| ----- | ----- | ----- |
| `found` | `labels` lists up to 16 labels, in no set order. An empty list means that Anthropic found no label. | No `reason` field |
| `unreadable` | The file can hold a label, but Anthropic couldn’t read one, for a reason that lies in the file. | `encrypted`, `legacy_binary`, `damaged`, `too_large`, or `null` |
| `not_applicable` | Anthropic doesn’t read labels from this kind of file, such as an image or a text file. | No `reason` field |
| `not_checked` | Anthropic didn’t read the labels, or the read didn’t finish. | `time_limit`, `failed`, `not_supported`, or `null` |

Each `reason` means the following:

| Reason | What it means |
| ----- | ----- |
| `encrypted` | The file is encrypted or rights-protected. Not every such file gives this reason. |
| `legacy_binary` | The file is in an older binary Office format and no label could be read. An old file with a readable label gives `found`. |
| `damaged` | The file is damaged. |
| `too_large` | The file’s label data, or the structure that holds it, takes more than the read allows. This has nothing to do with your file size limit. |
| `time_limit` | The read ran out of time. Anthropic waits 1 second for labels. |
| `failed` | The read failed, Anthropic skipped it, or Anthropic couldn’t rely on the answer. |
| `not_supported` | The upload route doesn’t read labels. |
| `null` | No other reason fits. |

[Check Microsoft Purview sensitivity labels (MIP labels) without file content](https://platform.claude.com/docs/en/manage-claude/inference-hooks-configuration#check-labels-only) says what to consider in a rule.

A label of `type` `mip` has these fields:

| Field | Type | Description |
| ----- | ----- | ----- |
| `type` | string | `"mip"`, a Microsoft Purview Information Protection label. |
| `label_id` | string | The label’s GUID, in lowercase, without braces. |
| `entra_tenant_id` | string or null | The GUID of the tenant that the label names, in the same form. `null` when it doesn’t name exactly one as a GUID. |

### File content

`content` is one of these:

| `type` | Fields |
| ----- | ----- |
| `base64` | `data`: the whole file as the upload route received it, in base64 (RFC 4648 section 4, padded). |
| `not_sent` | `reason`: `not_supported` if the upload route doesn’t send content, `not_enabled` if your organization hasn’t turned content on, or `null` if neither fits. |

`sensitivity_labels` doesn’t depend on whether `content` holds the file. With `not_sent`, decide from the rest of the frame, by your own policy. To decide from labels alone, see [Check Microsoft Purview sensitivity labels (MIP labels) without file content](https://platform.claude.com/docs/en/manage-claude/inference-hooks-configuration#check-labels-only).

### Request size

A frame of any kind never exceeds 64 MiB. Before an Owner turns on **Send file content**, your server must accept request bodies up to that limit. Otherwise, an Owner must lower **Largest file size (MB)** so that file frames stay under what your server accepts. A frame with content is about a third larger than the file, so with the default size limit of 30 MiB it can reach about 40 MiB. Lowering the limit doesn’t make prompt frames smaller. Requests aren’t compressed. A file frame without content is small.

Many servers’ default limits are far lower, as [What the transcript contains](https://platform.claude.com/docs/en/manage-claude/inference-hooks-endpoint#what-the-transcript-contains) describes. A rejected file frame is a [webhook failure](https://platform.claude.com/docs/en/manage-claude/inference-hooks-endpoint#webhook-failures), so under **Allow the request** that file proceeds uninspected, and an HTTP `413` from your server is a failure like any other. Outside shadow mode, these failures count toward the [circuit breaker](https://platform.claude.com/docs/en/manage-claude/inference-hooks-endpoint#circuit-breaker), and a trip stops prompt checks too.

### Treat a file frame as untrusted

* The caller can choose `file_name` and can influence `media_type` and `size_bytes`. None of them need match the file. Anthropic can also clean or shorten `file_name`.
* The file in `data` is what the caller sent, unchecked. It can be malformed or built to harm a parser.
* `sensitivity_labels` reports what the file says. A label is only text in the file, so anyone who can edit the file can change or remove one.
* `actor`, `file_name`, and `content` can hold personal data. Keep them out of general-purpose logs.

### Frames and files

Don’t count frames as files. One file can reach your server more than once, in separate frames, each with its own `request_id` and its own verdict. For example, a document that a member attaches in a chat or a project can produce two frames, and nothing links them. A new upload of the same file is a new frame too. Base each verdict only on what the frame holds, so that the same file gets the same answer.

When an upload replaces a stored file, `file_name` is the stored file’s name, and the rest of `file` describes the new file. Nothing in the frame tells a replacement from a new upload.

Not every file reaches your server. Anthropic can refuse a file without sending a frame, for example a file over your size limit, and it can let a file proceed with no frame, for example a file that a file check doesn’t cover. If Anthropic has to send content and can’t read the file, it sends no frame, and your **Failure handling** setting decides the file.

## Return a verdict

Respond with HTTP 200 and a JSON verdict body for both outcomes; the `action` field discriminates. To allow the request:

```json
{
  "action": "allow"
}
```

To deny it:

```json
{
  "action": "deny",
  "deny_reason": "This prompt appears to contain customer payment card data, which your organization's policy does not allow.",
  "reference_id": "scan_01HXPT4R9V"
}
```

| Field | Constraints | Semantics |
| ----- | ----- | ----- |
| `action` | `"allow"` or `"deny"`; required | `allow` lets inference or the file proceed; `deny` rejects inference or the file. |
| `deny_reason` | string or null; at most 500 characters, longer values truncated | Shown to the end user when `action` is `deny`, though on a file frame it might not reach them; ignored on `allow`. |
| `reference_id` | string or null; at most 50 characters from `[A-Za-z0-9._:/-]` | Your own identifier for this evaluation. It’s recorded on the denial’s `inference_hooks_request_denied` [compliance activity](https://platform.claude.com/docs/en/manage-claude/compliance-activity-feed) and never shown to the end user. Keep it opaque: no request content and no personal data. |

A deny is never discarded over a formatting problem: an oversize `deny_reason` is truncated, a malformed `reference_id` is silently dropped, and the `action` is still honored.

The reverse doesn’t hold. Anything other than HTTP 200 with a parseable verdict is a webhook failure, and your organization’s [failure handling](https://platform.claude.com/docs/en/manage-claude/inference-hooks-configuration) applies instead of a verdict. In particular:

* Don’t signal a deny with an error status. A non-200 response is a failure, not a deny.
* Any `action` value other than `allow` or `deny` is treated as a webhook failure.

Anthropic reads at most 64 KiB of the response body, and the body must be uncompressed. Redirects are not followed, and cookies are ignored. Unknown fields in the verdict body are ignored, so you can return a richer object alongside the fields documented here.

A tool call frame takes the same verdict body, and every rule in this section applies to it unchanged. `allow` lets the tool calls run and the response continues; `deny` stops all of them and ends the response with the same error as a denied prompt, including your `deny_reason`. Text delivered before the first tool call is not taken back.

A file frame takes the same verdict body too. `allow` lets the file proceed. `deny` refuses that upload: Anthropic doesn’t store the file or pass that copy to Claude. A deny might not stop text that the app reads itself and sends with the message; see [What a file check doesn’t cover](https://platform.claude.com/docs/en/manage-claude/inference-hooks-file-checks#what-a-file-check-doesnt-cover). Unlike on other frames, `deny_reason` might not reach the member; see [How a file check works](https://platform.claude.com/docs/en/manage-claude/inference-hooks-file-checks#how-a-file-check-works).

## Verify the signature

Requests are signed according to the [Standard Webhooks](https://www.standardwebhooks.com/) specification, using three headers. Anthropic sends the header names in lowercase, and proxies are free to re-case them, so look them up case-insensitively.

| Header | Contents |
| ----- | ----- |
| `webhook-id` | Unique identifier for this delivery. Equals the body’s `request_id`. Use it as an idempotency key and as the first component of the signed payload. |
| `webhook-timestamp` | Unix time in seconds, as a decimal string, when the request was signed. Reject a timestamp more than 5 minutes from your server’s clock, in either direction. |
| `webhook-signature` | One or more space-separated `v1,<base64>` values, each an HMAC-SHA256 over `{webhook-id}.{webhook-timestamp}.{raw body bytes}`. Accept the request if any value matches yours, using a constant-time comparison. |

Two details cause most verification bugs:

* **Verify raw bytes.** Compute the HMAC over the body exactly as received, before any JSON parsing or re-encoding.
* **Decode the secret with a standard base64 decoder.** The signing secret is the value after the `whsec_` prefix, encoded with the standard base64 alphabet (`+` and `/`), as is the signature in the header. A URL-safe decoder derives the wrong key bytes whenever the secret contains `+` or `/`, which is most of the time.

Once your organization has a signing secret, every request Anthropic sends is signed, including the connection test, because the setup flow generates the secret before the first test. [Enabling Inference hooks requires a secret](https://platform.claude.com/docs/en/manage-claude/inference-hooks-configuration), so reject any request that arrives unsigned. One exception: an organization that enabled Inference hooks before the secret was required keeps sending unsigned requests until its administrator generates one. Accept unsigned requests only until your administrator confirms the secret exists, then reject them.

[Rotating the secret](https://platform.claude.com/docs/en/manage-claude/inference-hooks-configuration#rotate-your-signing-secret) is an immediate cutover, but requests signed with the previous secret can still arrive for about a minute afterward, plus anything already in flight. Have your AI security server accept signatures from both secrets during the switchover so those stragglers aren’t rejected.

The following samples are server implementations: an AI security server is a long-running HTTPS service rather than a one-shot request. Where a language’s standard library has HMAC, the sample uses no other library. The [Standard Webhooks](https://www.standardwebhooks.com/) project also publishes verification libraries for most languages.

<CodeGroup exclude="shell">
  ```python Python
  import base64
  import hashlib
  import hmac
  import time

  TOLERANCE_SECONDS = 300


  def verify(secret: str, headers: dict[str, str], body: bytes) -> bool:
      """Return True if the body was signed by Anthropic for this organization.

      Anthropic sends header names in lowercase, but proxies are free to
      re-case them, so normalize the lookup to lowercase.
      """
      lowercased = {name.lower(): value for name, value in headers.items()}
      try:
          message_id = lowercased["webhook-id"]
          timestamp = lowercased["webhook-timestamp"]
          signatures = lowercased["webhook-signature"]
      except KeyError:
          return False  # unsigned request: not from Anthropic

      try:
          signed_at = int(timestamp)
      except ValueError:
          return False
      if abs(time.time() - signed_at) > TOLERANCE_SECONDS:
          return False  # replayed, or the clocks disagree

      try:
          key = base64.b64decode(secret.removeprefix("whsec_"), validate=True)
      except ValueError:
          return False  # misconfigured secret: reject rather than crash
      if not key:
          return False  # empty key: anyone could forge a signature

      payload = f"{message_id}.{timestamp}.".encode() + body
      expected = b"v1," + base64.b64encode(
          hmac.new(key, payload, hashlib.sha256).digest()
      )

      # Compare bytes: compare_digest on str raises on non-ASCII input.
      return any(
          hmac.compare_digest(expected, candidate.encode())
          for candidate in signatures.split()
      )
  ```

  ```typescript TypeScript
  import { createHmac, timingSafeEqual } from "node:crypto";
  import type { IncomingHttpHeaders } from "node:http";

  const TOLERANCE_SECONDS = 300;

  /**
   * Returns true if the body was signed by Anthropic for this organization.
   *
   * Node lowercases incoming header names, matching how Anthropic sends
   * them, so look them up in lowercase.
   */
  export function verify(secret: string, headers: IncomingHttpHeaders, body: Buffer): boolean {
    const messageId = headers["webhook-id"];
    const timestamp = headers["webhook-timestamp"];
    const signatures = headers["webhook-signature"];
    if (
      typeof messageId !== "string" ||
      typeof timestamp !== "string" ||
      typeof signatures !== "string"
    ) {
      return false; // unsigned request: not from Anthropic
    }

    const signedAt = Number(timestamp);
    if (
      !Number.isFinite(signedAt) ||
      Math.abs(Date.now() / 1000 - signedAt) > TOLERANCE_SECONDS
    ) {
      return false; // replayed, or the clocks disagree
    }

    const key = Buffer.from(secret.replace(/^whsec_/, ""), "base64");
    if (key.length === 0) {
      return false; // empty key: anyone could forge a signature
    }

    const payload = Buffer.concat([Buffer.from(`${messageId}.${timestamp}.`), body]);
    const expected = Buffer.from(
      "v1," + createHmac("sha256", key).update(payload).digest("base64")
    );

    return signatures.split(" ").some((candidate) => {
      const candidateBytes = Buffer.from(candidate);
      return (
        candidateBytes.length === expected.length && timingSafeEqual(candidateBytes, expected)
      );
    });
  }
  ```

  ```csharp C#
  using System.Security.Cryptography;
  using System.Text;

  static class InferenceHooks
  {
      private const int ToleranceSeconds = 300;

      /// <summary>
      /// Returns true if the body was signed by Anthropic for this organization.
      /// Anthropic sends header names in lowercase, but proxies are free to
      /// re-case them, so match them case-insensitively.
      /// </summary>
      public static bool Verify(string secret, IReadOnlyDictionary<string, string> headers, byte[] body)
      {
          // TryAdd keeps the first value if a proxy delivered case-duplicate
          // names; the copying constructor would throw on them instead.
          var lookup = new Dictionary<string, string>(StringComparer.OrdinalIgnoreCase);
          foreach (var (name, value) in headers)
          {
              lookup.TryAdd(name, value);
          }

          if (!lookup.TryGetValue("webhook-id", out var messageId) ||
              !lookup.TryGetValue("webhook-timestamp", out var timestamp) ||
              !lookup.TryGetValue("webhook-signature", out var signatures))
          {
              return false; // unsigned request: not from Anthropic
          }

          if (!long.TryParse(timestamp, out var signedAt) ||
              Math.Abs(DateTimeOffset.UtcNow.ToUnixTimeSeconds() - signedAt) > ToleranceSeconds)
          {
              return false; // replayed, or the clocks disagree
          }

          // Standard base64 alphabet: a URL-safe decoder derives the wrong key bytes.
          var encodedKey = secret.StartsWith("whsec_") ? secret["whsec_".Length..] : secret;
          byte[] key;
          try
          {
              key = Convert.FromBase64String(encodedKey);
          }
          catch (FormatException)
          {
              return false; // misconfigured secret: reject rather than crash
          }
          if (key.Length == 0)
          {
              return false; // empty key: anyone could forge a signature
          }

          byte[] payload = [.. Encoding.UTF8.GetBytes($"{messageId}.{timestamp}."), .. body];
          var expected = Encoding.UTF8.GetBytes(
              "v1," + Convert.ToBase64String(HMACSHA256.HashData(key, payload)));

          // FixedTimeEquals is constant-time and returns false on a length mismatch.
          return signatures.Split(' ', StringSplitOptions.RemoveEmptyEntries).Any(candidate =>
              CryptographicOperations.FixedTimeEquals(Encoding.UTF8.GetBytes(candidate), expected));
      }
  }
  ```

  ```go Go
  package hooks

  import (
  	"crypto/hmac"
  	"crypto/sha256"
  	"encoding/base64"
  	"net/http"
  	"strconv"
  	"strings"
  	"time"
  )

  const toleranceSeconds = 300

  // verify reports whether body was signed by Anthropic for this organization.
  // net/http canonicalizes header names on lookup, so re-cased names still match.
  func verify(secret string, header http.Header, body []byte) bool {
  	messageID := header.Get("webhook-id")
  	timestamp := header.Get("webhook-timestamp")
  	signatures := header.Get("webhook-signature")
  	if messageID == "" || timestamp == "" || signatures == "" {
  		return false // unsigned request: not from Anthropic
  	}

  	signedAt, err := strconv.ParseInt(timestamp, 10, 64)
  	if err != nil {
  		return false
  	}
  	age := time.Now().Unix() - signedAt
  	if age > toleranceSeconds || age < -toleranceSeconds {
  		return false // replayed, or the clocks disagree
  	}

  	// Standard base64 alphabet: a URL-safe decoder derives the wrong key bytes.
  	key, err := base64.StdEncoding.DecodeString(strings.TrimPrefix(secret, "whsec_"))
  	if err != nil {
  		return false
  	}
  	if len(key) == 0 {
  		return false // empty key: anyone could forge a signature
  	}

  	mac := hmac.New(sha256.New, key)
  	mac.Write([]byte(messageID + "." + timestamp + "."))
  	mac.Write(body)
  	expected := "v1," + base64.StdEncoding.EncodeToString(mac.Sum(nil))

  	for _, candidate := range strings.Fields(signatures) {
  		if hmac.Equal([]byte(candidate), []byte(expected)) { // constant-time
  			return true
  		}
  	}
  	return false
  }
  ```

  ```java Java
  import java.nio.charset.StandardCharsets;
  import java.security.GeneralSecurityException;
  import java.security.MessageDigest;
  import java.time.Instant;
  import java.util.Base64;
  import java.util.HashMap;
  import java.util.Locale;
  import java.util.Map;
  import javax.crypto.Mac;
  import javax.crypto.spec.SecretKeySpec;

  public final class InferenceHookVerifier {
      private static final long TOLERANCE_SECONDS = 300;

      /**
       * Returns true if the body was signed by Anthropic for this organization.
       *
       * <p>Anthropic sends header names in lowercase, but proxies are free to
       * re-case them, so normalize the lookup to lowercase.
       */
      public static boolean verify(String secret, Map<String, String> headers, byte[] body) {
          Map<String, String> lowercased = new HashMap<>();
          headers.forEach((name, value) -> lowercased.put(name.toLowerCase(Locale.ROOT), value));

          String messageId = lowercased.get("webhook-id");
          String timestamp = lowercased.get("webhook-timestamp");
          String signatures = lowercased.get("webhook-signature");
          if (messageId == null || timestamp == null || signatures == null) {
              return false; // unsigned request: not from Anthropic
          }

          long signedAt;
          try {
              signedAt = Long.parseLong(timestamp);
          } catch (NumberFormatException _) {
              return false;
          }
          if (Math.abs(Instant.now().getEpochSecond() - signedAt) > TOLERANCE_SECONDS) {
              return false; // replayed, or the clocks disagree
          }

          // Standard base64 alphabet: a URL-safe decoder derives the wrong key bytes.
          byte[] key;
          try {
              key = Base64.getDecoder().decode(
                  secret.startsWith("whsec_") ? secret.substring("whsec_".length()) : secret);
          } catch (IllegalArgumentException _) {
              return false; // misconfigured secret: reject rather than crash
          }

          byte[] expected;
          try {
              Mac mac = Mac.getInstance("HmacSHA256");
              mac.init(new SecretKeySpec(key, "HmacSHA256"));
              mac.update((messageId + "." + timestamp + ".").getBytes(StandardCharsets.UTF_8));
              expected = ("v1," + Base64.getEncoder().encodeToString(mac.doFinal(body)))
                  .getBytes(StandardCharsets.UTF_8);
          } catch (GeneralSecurityException impossible) {
              // Every JVM ships HmacSHA256, so this never fires at runtime.
              throw new IllegalStateException(impossible);
          }

          for (String candidate : signatures.split(" ")) {
              if (MessageDigest.isEqual(candidate.getBytes(StandardCharsets.UTF_8), expected)) {
                  return true; // MessageDigest.isEqual is constant-time
              }
          }
          return false;
      }
  }
  ```

  ```php PHP
  const TOLERANCE_SECONDS = 300;

  /**
   * Returns true if the body was signed by Anthropic for this organization.
   *
   * Anthropic sends header names in lowercase, but proxies are free to
   * re-case them, so normalize the lookup to lowercase.
   */
  function verify(string $secret, array $headers, string $body): bool
  {
      $lowercased = array_change_key_case($headers, CASE_LOWER);
      $messageId = $lowercased['webhook-id'] ?? null;
      $timestamp = $lowercased['webhook-timestamp'] ?? null;
      $signatures = $lowercased['webhook-signature'] ?? null;
      if ($messageId === null || $timestamp === null || $signatures === null) {
          return false; // unsigned request: not from Anthropic
      }

      $signedAt = filter_var($timestamp, FILTER_VALIDATE_INT);
      if ($signedAt === false || abs(time() - $signedAt) > TOLERANCE_SECONDS) {
          return false; // replayed, or the clocks disagree
      }

      // Standard base64 alphabet: a URL-safe decoder derives the wrong key bytes.
      $encodedKey = str_starts_with($secret, 'whsec_') ? substr($secret, strlen('whsec_')) : $secret;
      $key = base64_decode($encodedKey, strict: true);
      if ($key === false) {
          return false;
      }
      if ($key === '') {
          return false; // empty key: anyone could forge a signature
      }

      $payload = "{$messageId}.{$timestamp}." . $body;
      $expected = 'v1,' . base64_encode(hash_hmac('sha256', $payload, $key, binary: true));

      foreach (explode(' ', $signatures) as $candidate) {
          if (hash_equals($expected, $candidate)) { // constant-time
              return true;
          }
      }
      return false;
  }
  ```

  ```ruby Ruby
  # base64 is a bundled gem in Ruby 3.4: Bundler-managed apps add gem "base64".
  require "base64"
  require "openssl"

  TOLERANCE_SECONDS = 300

  # Returns true if the body was signed by Anthropic for this organization.
  #
  # Anthropic sends header names in lowercase, but proxies are free to
  # re-case them, so normalize the lookup to lowercase.
  def verify(secret, headers, body)
    lowercased = headers.transform_keys(&:downcase)
    message_id = lowercased["webhook-id"]
    timestamp = lowercased["webhook-timestamp"]
    signatures = lowercased["webhook-signature"]
    if message_id.nil? || timestamp.nil? || signatures.nil?
      return false # unsigned request: not from Anthropic
    end

    signed_at = Integer(timestamp, exception: false)
    if signed_at.nil? || (Time.now.to_i - signed_at).abs > TOLERANCE_SECONDS
      return false # replayed, or the clocks disagree
    end

    # Standard base64 alphabet: a URL-safe decoder derives the wrong key bytes.
    begin
      key = Base64.strict_decode64(secret.delete_prefix("whsec_"))
    rescue ArgumentError
      return false # misconfigured secret: reject rather than crash
    end
    return false if key.empty? # empty key: anyone could forge a signature

    # Feed the body separately so its encoding never has to match the prefix's.
    hmac = OpenSSL::HMAC.new(key, "SHA256")
    hmac.update("#{message_id}.#{timestamp}.")
    hmac.update(body)
    expected = "v1," + Base64.strict_encode64(hmac.digest)

    signatures.split(" ").any? do |candidate|
      # fixed_length_secure_compare raises on a length mismatch, so screen lengths first.
      candidate.bytesize == expected.bytesize &&
        OpenSSL.fixed_length_secure_compare(candidate, expected)
    end
  end
  ```

  ```rust Rust
  use std::time::{SystemTime, UNIX_EPOCH};

  use base64::prelude::*;
  use hmac::{Hmac, KeyInit, Mac};
  use http::HeaderMap;
  use sha2::Sha256;

  const TOLERANCE_SECONDS: u64 = 300;

  /// Returns true if the body was signed by Anthropic for this organization.
  fn verify(secret: &str, headers: &HeaderMap, body: &[u8]) -> bool {
      // HeaderMap looks names up case-insensitively.
      let header = |name| headers.get(name)?.to_str().ok();
      let (Some(message_id), Some(timestamp), Some(signatures)) = (
          header("webhook-id"),
          header("webhook-timestamp"),
          header("webhook-signature"),
      ) else {
          return false; // unsigned request: not from Anthropic
      };

      let now = SystemTime::now().duration_since(UNIX_EPOCH);
      let (Ok(now), Ok(signed_at)) = (now, timestamp.parse()) else {
          return false;
      };
      if now.as_secs().abs_diff(signed_at) > TOLERANCE_SECONDS {
          return false; // replayed, or the clocks disagree
      }

      let key = match BASE64_STANDARD.decode(secret.trim_prefix("whsec_")) {
          Ok(key) if !key.is_empty() => key,
          _ => return false, // misconfigured secret: reject rather than crash
      };

      let mac = Hmac::<Sha256>::new_from_slice(&key)
          .expect("HMAC takes a key of any length")
          .chain_update(format!("{message_id}.{timestamp}."))
          .chain_update(body);

      // verify_slice() compares in constant time.
      signatures
          .split_whitespace()
          .filter_map(|candidate| BASE64_STANDARD.decode(candidate.strip_prefix("v1,")?).ok())
          .any(|signature| mac.clone().verify_slice(&signature).is_ok())
  }
  ```
</CodeGroup>

## Operational semantics

### Timeout and retry

Your administrator sets a verdict timeout between 1 and 10,000ms (5,000ms by default). The budget covers the entire exchange: connection, TLS handshake, request, and response. The same timeout applies to tool call frames. File frames have a timeout of their own, **File verdict timeout (ms)**: also 1 to 10,000ms, with a default of 10,000ms. It covers sending the frame too, so a large frame on a slow link can time out.

Anthropic retries exactly once, after a 100ms delay, and only when the connection attempt fails. The retry shares the same timeout budget and carries the same `webhook-id` and the same signature. Once your AI security server has responded, the exchange is never retried.

### Webhook failures

Timeouts, non-200 statuses (redirects included), unparseable or oversized response bodies, and unreachable endpoints are all webhook failures. A webhook failure never becomes a deny; instead, your organization’s [failure handling](https://platform.claude.com/docs/en/manage-claude/inference-hooks-configuration) setting determines whether the affected request or file is blocked or proceeds without inspection.

### Circuit breaker

Sustained webhook failures attributable to your AI security server trip a circuit breaker that stops enforcement: Anthropic stops contacting your server, and failure handling applies to every request.

Starting 3 minutes after the trip, Anthropic checks whether your server has recovered. At most about once per minute, it sends your server the same synthetic test prompt that **Test connection** sends (`source.application` is `config-test`). The prompt is signed like any other request and carries no user content. Respond to it normally. A valid verdict, allow or deny, resets the breaker and enforcement resumes; a webhook failure leaves the breaker tripped, and the checks continue. Answer that prompt even if your server handles only files. An Owner can turn **Enforce verdicts** back on at any time. Configuration changes by an Owner stop the automatic checks; see [Circuit breaker in Configure Inference hooks](https://platform.claude.com/docs/en/manage-claude/inference-hooks-configuration#circuit-breaker).

Prompt, tool call, and file frames share one circuit breaker, and failures on any of them count toward it. So, failed file frames can stop all checks, including the checks on prompts and tool calls. The test prompt from **Test connection** doesn’t count.

Each trip is recorded as an `inference_hooks_circuit_breaker_tripped` activity in the [Activity Feed](https://platform.claude.com/docs/en/manage-claude/compliance-activity-feed), one activity for each trip. While the breaker is tripped, no per-request Inference hooks activities are recorded, so the trip activity is the feed’s only record of the tripped window.

### Latency

Enforcement adds your AI security server’s round trip to the latency of every governed request in your organization. With **Validate tool calls** on, a response that produces a tool call frame also waits for its verdict, in shadow mode as well. With file checks on, each checked upload waits for its verdict too, in shadow mode as well. Keep the verdict fast, and load-test your server before rolling it out to a large organization.

### Source IP addresses

Requests to your AI security server originate from `160.79.104.0/21` or `153.61.216.0/21`, part of Anthropic’s published [outbound IP ranges](https://platform.claude.com/docs/en/api/ip-addresses#outbound-ip-addresses). Allowlist those blocks, not the inbound ranges on the same page, which don’t cover all of them. Allowlisting narrows your server’s exposure, but it is not a substitute for signature verification: the blocks carry Anthropic egress traffic beyond Inference hooks.

## Forward compatibility

The protocol grows without breaking correctly written servers. Your server must ignore:

* Unknown fields anywhere in a frame. A tool’s arguments in `input` aren’t protocol fields, so don’t skip them when you scan.
* Unknown keys in `metadata`.
* New `source.application` values.
* New `source.client` values. Treat them as `null`.
* New `actor.type` values. `actor` is a union discriminated on `type`, and `"user"` is the only kind sent today; a future kind guarantees only that `type` is present.
* Content blocks with an unrecognized `type`.
* A `sensitivity_labels` or `content` object with an unrecognized `type`. Treat the first as `not_checked` and the second as `not_sent`.
* A label with an unrecognized `type`. Only `type` is sure to be there.
* A `reason` value that you don’t recognize. Treat it as `null`.
* Messages with a `role` other than `user` or `assistant`, which a later revision may add.

Never reject a request because of an unrecognized block type or field; read the fields you know and skip the rest.

A frame of a new event type is an addition your server can’t handle by skipping a field: the request still needs a verdict. When the top-level `type` is a value you don’t recognize, return an allow verdict rather than an error status; an error response is a [webhook failure](https://platform.claude.com/docs/en/manage-claude/inference-hooks-endpoint#webhook-failures), and sustained failures trip the [circuit breaker](https://platform.claude.com/docs/en/manage-claude/inference-hooks-endpoint#circuit-breaker).

A server that allows unknown frames allows every file until you add rules for the file frame, so update it before an Owner turns on **Check files**.

## Design your integration

A production AI security server makes a few design choices beyond the wire protocol.

**Deduplicate on `webhook-id`.** The `webhook-id` header is unique for each delivery and equals the body’s `request_id`, and a connection-failure retry reuses it, so it works as an idempotency key. If you record verdicts, key the records on it.

**Record verdicts and join denials.** Store each verdict you return along with its `reference_id`. Every denial is recorded as an `inference_hooks_request_denied` compliance activity carrying the `reference_id` your server returned, so you can join denials in the [Activity Feed](https://platform.claude.com/docs/en/manage-claude/compliance-activity-feed) to the matching records in your own system.

**Archive with an always-allow server.** To capture transcripts in real time without policing them, return `{"action": "allow"}` unconditionally and persist the frame after responding. This is a push-based alternative to polling the [Compliance API](https://platform.claude.com/docs/en/manage-claude/compliance-api), and answering before you persist keeps your round trip out of the user’s critical path.

**Write `deny_reason` for the end user.** The text you return is what the user sees when their request is blocked, truncated at 500 characters. Tell them what to change, such as which kind of content to remove, rather than emitting a scanner code that only your team can interpret.

## Next steps

<CardGroup cols={2}>
  <Card title="Configure Inference hooks" href="https://platform.claude.com/docs/en/manage-claude/inference-hooks-configuration">
    Enable Inference hooks, connect and test your endpoint, and control enforcement, failure handling, and rollout.
  </Card>

  <Card title="Inference hooks overview" href="https://platform.claude.com/docs/en/manage-claude/inference-hooks">
    What Inference hooks are, how the verdict round trip works, and when to use them.
  </Card>
</CardGroup>