---
title: File checks (beta)
url: https://platform.claude.com/docs/en/manage-claude/inference-hooks-file-checks
description: Check files that members upload on claude.ai with your AI security server before they're stored.
---

A file check sends the details of a file that a member uploads on claude.ai to your AI security server. Your server can allow or deny the upload before the file is stored or reaches Claude. The request, called a file frame, holds the following:

* The file’s metadata and sensitivity labels, and its content only if **Send file content** is on
* The member’s ID, email address, and [group names](https://platform.claude.com/docs/en/manage-claude/inference-hooks-endpoint#user-groups), each when available
* The app that the member used, and the conversation ID if the app sends one

File checks are in beta for Claude Enterprise organizations, and some organizations, such as those on a HIPAA-ready Enterprise plan, can’t use them; see [Choose what to check](https://platform.claude.com/docs/en/manage-claude/inference-hooks-configuration#choose-what-to-check).

Security teams can check MIP labels without inspecting the full file. See [Check Microsoft Purview sensitivity labels (MIP labels) without file content](https://platform.claude.com/docs/en/manage-claude/inference-hooks-configuration#check-labels-only).

## How a file check works

With **Check files** and **Enforce verdicts** on, outside shadow mode and inside the rollout percentage, a covered upload goes through these steps:

1. A member attaches a file on claude.ai.
2. If the file is over your organization’s [size limit](https://platform.claude.com/docs/en/manage-claude/inference-hooks-configuration#choose-what-to-check), Anthropic refuses it by default. No file frame is sent.
3. Anthropic reads the file’s [sensitivity labels](https://platform.claude.com/docs/en/manage-claude/inference-hooks-configuration#check-labels-only).
4. Anthropic sends a [file frame](https://platform.claude.com/docs/en/manage-claude/inference-hooks-endpoint#the-file-frame) to your AI security server. The frame holds the whole file only if **Send file content** is on. The upload waits.
5. Your server returns a verdict within the **File verdict timeout (ms)** that you set.
6. On `allow`, the file proceeds as usual. On `deny`, that upload is refused: Anthropic doesn’t store the file or pass that upload to Claude.

```mermaid
---
config:
  flowchart:
    nodeSpacing: 20
    rankSpacing: 22
    wrappingWidth: 100
    padding: 10
---
flowchart LR
  accTitle: How a file check works
  accDescr: A member attaches a file. A file over the size limit gets no check and is refused by default. Otherwise, Anthropic reads its labels and sends a file frame to your server, which returns a verdict that allows or denies the upload.
  s1["1. A member attaches a file"] --> s2["2. Anthropic checks the size limit"]
  s2 --> s3["3. Anthropic reads the labels"]
  s3 --> s4["4. Anthropic sends a file frame, with content only if configured"]
  s4 --> s5["5. Your server returns a verdict"]
  s5 --> s6["6. Allow: proceeds. Deny: refused"]
  s2 --> refused["Over the limit: refused by default, no file frame sent"]
```

These steps show what happens when your server answers. If it doesn’t, **Failure handling** determines what happens; see [Set up Inference hooks](https://platform.claude.com/docs/en/manage-claude/inference-hooks-configuration#set-up-inference-hooks). File checks use the same endpoint, signing secret, and **Failure handling** setting as prompt checks. [Shadow mode](https://platform.claude.com/docs/en/manage-claude/inference-hooks-configuration#shadow-mode), the rollout percentage, and **Limit by role** apply to them too.

When a file is refused, the member usually sees a message, and the file isn’t sent. They might need to remove it before they can send what they typed. After a deny, the message is usually your server’s `deny_reason` followed by your [custom blocked prompt message](https://platform.claude.com/docs/en/manage-claude/inference-hooks-configuration#custom-blocked-prompt-message). Some screens and older versions of the apps can show a general error or no text instead.

Tell your members that a file’s details go to your server when they attach it, not when they send the message.

## What a file check covers

A file check covers these uploads, including in Claude Desktop and the mobile apps, apart from the cases under [What a file check doesn’t cover](https://platform.claude.com/docs/en/manage-claude/inference-hooks-file-checks#what-a-file-check-doesnt-cover):

* Files that a member attaches in a chat, including a chat in the [unified Claude experience](https://support.claude.com/en/articles/17444462-set-up-and-manage-the-new-unified-claude-experience-for-your-enterprise-organization), or in a project. A plain text or code file that the app reads itself is an exception. For the new version of projects, see the next section.
* Files that a member attaches from a connector and that are stored as files, such as images.
* Project documents that a member saves, or that Claude Code or Cowork on a member’s computer writes while it’s signed in with the member’s account.
* Files, such as a spreadsheet, that Claude saves to a project from the environment where it runs code. This doesn’t include project documents that Claude writes there.

An upload that this page doesn’t list might not be checked. Zero data retention and customer-managed keys don’t change how file checks work.

## What a file check doesn’t cover

A file check covers some uploads on claude.ai, and it’s not a hard boundary. It doesn’t cover every Claude product or every way that content reaches Claude. These aren’t checked, or aren’t always checked:

* **Products and screens other than chats and projects.** Claude Code, Cowork, cloud sessions (including a chat that continues as one), [the new version of projects](https://support.claude.com/en/articles/9517075), the Files API, Claude Tag, and Claude in Chrome.
* **Large files.** A covered file over your size limit gets no file frame, and Anthropic doesn’t refuse it in shadow mode, outside the rollout percentage, or under [**Allow with no check**](https://platform.claude.com/docs/en/manage-claude/inference-hooks-configuration#choose-what-to-check).
* **Content that a member doesn’t upload on claude.ai.** Files that Claude fetches or sends through a connector, or moves from a linked computer. Text that syncs from a connected source, such as Google Drive. Files from Slack, Microsoft Teams, Discord, or email, and meeting content.
* **Files that the app sends as text.** The app can read a plain text or code file itself and send its text with the message, as it usually does in the unified Claude experience. Pasted text and voice text go the same way. This text gets no file check, and it can be stored before your server answers. Only a prompt check can see it, and of a long text it might see only part, or nothing, so keep **Check prompts and tool calls** on. If the app also uploads a copy, a deny of the copy might not stop the text.

A member who sets out to get around the check can do so.