---
title: Compliance API
url: https://platform.claude.com/docs/en/manage-claude/compliance-api
description: Programmatic access to your organization's Claude activity, chats, files, projects, sessions in Claude apps, and users for compliance, audit, and governance.
---

The Compliance API gives Claude Enterprise and Claude Console customers programmatic access to their organization’s Activity Feed. For Claude Enterprise organizations, it also covers the directory of users, roles, and groups across every linked organization; the effective settings in force for each organization; the underlying chats, files, and projects in claude.ai organizations; and sessions in Cowork, Claude Code, Claude Science, Claude for Microsoft 365, the Claude add-ins for Google Docs, Google Sheets, and Google Slides, Claude in Chrome, Claude Tag, and the new projects experience. Security, legal, and compliance teams use it to audit activity, retrieve or delete content, and feed events into downstream tooling.

<Note>
  What you can reach depends on your credential. To compare the key types, see [Which key do you need?](https://platform.claude.com/docs/en/manage-claude/compliance-api-access#which-key-do-you-need) on the Compliance API setup page.
</Note>

The following call returns the most recent activity event in your organization. Any key with the `read:compliance_activities` scope can make it. To create a key and grant it that scope, see [Set up the Compliance API](https://platform.claude.com/docs/en/manage-claude/compliance-api-access).

```bash cURL
curl --fail-with-body -sS \
  "https://api.anthropic.com/v1/compliance/activities?limit=1" \
  -H "x-api-key: $ANTHROPIC_COMPLIANCE_ACCESS_KEY" \
  -H "anthropic-version: 2026-10-21"
```

A successful response returns a JSON object containing `data` (an array of `Activity` records), `has_more`, `first_id`, and `last_id`:

```json Response
{
  "data": [
    {
      "id": "activity_01DeFgHjKmNpQrStUvWxYzAb",
      "created_at": "2026-04-10T08:09:10Z",
      "organization_id": "org_01Wv6QeBcDfGhJkLmNpQrSt8",
      "organization_uuid": "abcdef01-2345-6789-abcd-ef0123456789",
      "actor": {
        "type": "user_actor",
        "email_address": "user@example.com",
        "user_id": "user_01TuVwXyZaBcDeFgH2JkLmN4",
        "ip_address": "192.0.2.34",
        "user_agent": "Mozilla/5.0..."
      },
      "type": "claude_chat_created",
      "claude_chat_id": "claude_chat_01CdEfGhJkMnPqRsTuVwXyZa",
      "claude_project_id": "claude_proj_01KGp4eZNug9ri4kE35RSppq"
    }
  ],
  "has_more": true,
  "first_id": "activity_01DeFgHjKmNpQrStUvWxYzAb",
  "last_id": "activity_01DeFgHjKmNpQrStUvWxYzAb"
}
```

***

## How the Compliance API works

Every endpoint lives under `/v1/compliance/*` and takes the `anthropic-version` header ([API versions](https://platform.claude.com/docs/en/api/versioning)) on every request. How you send a request depends on your organization:

* **Organizations with a Compliance Access Key or an Admin API key:** Send requests to `https://api.anthropic.com` and pass the key in the `x-api-key` header. To provision a key, see [Set up the Compliance API](https://platform.claude.com/docs/en/manage-claude/compliance-api-access).
* **Claude Models on Google Cloud (Anthropic managed) organizations:** You don’t create these keys. To read the Activity Feed or call the [Safety Cases API](https://platform.claude.com/docs/en/manage-claude/enterprise-frontier-safeguards/safety-cases-api?cloud=gcp#get-access), use the platform’s credentials and its base URL without the workspace. See [Making requests on Claude Models on Google Cloud (Anthropic managed)](https://platform.claude.com/docs/en/build-with-claude/claude-models-on-google-cloud/anthropic-managed#making-requests).
* **Claude Platform on AWS organizations:** You don’t create these keys. To read the Activity Feed or call the [Safety Cases API](https://platform.claude.com/docs/en/manage-claude/enterprise-frontier-safeguards/safety-cases-api?cloud=aws#get-access), use the platform’s base URL and credentials. See [Making requests on Claude Platform on AWS](https://platform.claude.com/docs/en/build-with-claude/claude-platform-on-aws#making-requests).

A credential’s type and scopes determine what it reaches:

* The Activity Feed (`GET /v1/compliance/activities`) is available to any key that carries the `read:compliance_activities` scope. For filters, pagination, and the full `Activity` object, see [Query the Activity Feed](https://platform.claude.com/docs/en/manage-claude/compliance-activity-feed).
* The Safety Case endpoints accept some Compliance Access Keys and Console Admin API keys. See [Get access to the Safety Cases API](https://platform.claude.com/docs/en/manage-claude/enterprise-frontier-safeguards/safety-cases-api#get-access).
* To [read a flagged message](https://platform.claude.com/docs/en/manage-claude/enterprise-frontier-safeguards/safety-cases-api#read-a-message), use an access token instead of a key.
* The remaining endpoints require a Compliance Access Key carrying the relevant scope.

A Claude Enterprise tenant has one parent organization (the top-level container that centralizes identity) with linked organizations of two kinds: claude.ai organizations, where users chat and store content, and Claude Console organizations, where users manage Claude API workloads. For a key that covers the parent organization, the directory endpoints (organizations, users, roles, and groups) return data from every linked organization of either kind. The content endpoints (chats, files, projects, project attachments, and sessions) serve Claude Enterprise data only:

| Content endpoints | What they return |
| ----- | ----- |
| Chat, file, and project endpoints | claude.ai chats, files, and projects. |
| Local session endpoints | Transcripts of sessions on users’ machines (local sessions), captured while users are signed in with their Claude Enterprise account: sessions in Cowork, Claude Code, Claude Science, Claude for Microsoft 365, the Claude add-ins for Google Docs, Google Sheets, and Google Slides, and Claude in Chrome. |
| Remote session endpoints | Transcripts of remote sessions: Cowork sessions started on claude.ai web or mobile, and Claude Tag sessions started in Slack. Remote sessions run in the cloud in Anthropic-managed environments. Claude Tag sessions can also run on a self-hosted runner pool. Sessions in the [new projects experience](https://platform.claude.com/docs/en/manage-claude/compliance-content-data#the-new-projects-experience) are remote sessions too, wherever they run. |

A standalone Claude Console organization (one with no parent organization) is not part of a Claude Enterprise tenant; it uses Admin API keys.

All `/v1/compliance/*` endpoints share a rate limit of 600 requests per minute for each parent organization (for a standalone Claude Console organization, for each organization). The local session endpoints count only against that shared limit, and the remote session endpoints carry a second request budget on top. See [429 Too Many Requests](https://platform.claude.com/docs/en/manage-claude/compliance-errors#429-too-many-requests) for the response headers and retry contract.

***

## Versioning

You must send the `anthropic-version` header on every request. Set it to an available version, for example, `2026-10-21`; see [API versions](https://platform.claude.com/docs/en/api/versioning) for the list.

If the `anthropic-version` value is empty or is not an available version, every endpoint returns a [400 `invalid_request_error`](https://platform.claude.com/docs/en/manage-claude/compliance-errors#missing-or-invalid-version-header). If a request omits the header, some endpoints return a 400 `invalid_request_error`, and the others process it as version `2023-06-01`. Always send the header, so that the same code works on every endpoint.

***

## Compliance API versus related features

A few adjacent features overlap with the Compliance API; here is how to choose.

### Export audit logs

The audit log export is a separate feature on the [Data and privacy](https://claude.ai/admin-settings/data-privacy-controls) page under **Organization settings** in claude.ai. It lets owners and primary owners download a CSV of organization events. It’s significantly narrower than the Compliance API: a capped lookback window, CSV download only, and no access to chat, file, or project content. Standardize on the Compliance API for ongoing programmatic use.

### Analytics API

Anthropic provides two analytics APIs: the Claude Enterprise Analytics API and the [Claude Code Analytics API](https://platform.claude.com/docs/en/manage-claude/claude-code-analytics-api). Both return aggregated usage and cost figures for IT, FinOps, and platform teams, whereas the Compliance API returns per-event records for security, legal, and compliance teams. The two API families answer different questions, use different keys, and are provisioned separately.

### OpenTelemetry logging

[Cowork’s OpenTelemetry logging](https://support.claude.com/en/articles/14477985-monitor-claude-cowork-activity-with-opentelemetry) and [Claude Code monitoring](https://code.claude.com/docs/en/monitoring-usage) stream per-event telemetry, including token, cost, and host metadata, to a collector you run as activity occurs, whereas the Compliance API returns retained per-session transcripts from Anthropic on request and works with your existing Compliance Access Key. OpenTelemetry logging can also capture prompts and responses, but Anthropic recommends the Compliance API for retrieving the content of Cowork and Claude Code sessions. For a table comparing local sessions, remote sessions, and OpenTelemetry logging, see the introduction to [Retrieve session transcripts](https://platform.claude.com/docs/en/manage-claude/compliance-sessions).

### Inference hooks

[Inference hooks](https://platform.claude.com/docs/en/manage-claude/inference-hooks) act inline: your organization’s AI security server receives each governed prompt before inference and can deny it in real time, whereas the Compliance API retrieves records after the fact and returns richer data, such as organization settings and full non-text files.

***

## In this section

<CardGroup>
  <Card href="https://platform.claude.com/docs/en/manage-claude/compliance-api-access" title="Set up the Compliance API">
    Enable the Compliance API for your organization, then create a Compliance Access Key (with scoped permissions) or an Admin API key, and learn which to use.
  </Card>

  <Card href="https://platform.claude.com/docs/en/manage-claude/compliance-activity-feed" title="Query the Activity Feed">
    Retrieve, filter, and paginate the shared Activity Feed. Supported by both key types.
  </Card>

  <Card href="https://platform.claude.com/docs/en/manage-claude/compliance-content-data" title="Retrieve and delete chats, files, and projects">
    Read chat content, files, and project attachments; delete chats, files, and projects on demand. Compliance Access Key required.
  </Card>

  <Card href="https://platform.claude.com/docs/en/manage-claude/compliance-sessions" title="Retrieve session transcripts">
    List the sessions your users run in Claude apps and agents, such as Cowork and Claude Code, and retrieve their transcripts. Compliance Access Key required.
  </Card>

  <Card href="https://platform.claude.com/docs/en/manage-claude/compliance-org-data" title="List organizations, users, roles, groups, and settings">
    Enumerate linked organizations, members, roles, and directory groups, and read each organization’s effective settings.
  </Card>

  <Card href="https://platform.claude.com/docs/en/manage-claude/compliance-integration-patterns" title="Design your compliance integration">
    Choose a feed-consumption pattern, plan SIEM correlation, and decide your retention approach.
  </Card>

  <Card href="https://platform.claude.com/docs/en/manage-claude/compliance-security-posture/overview" title="Security posture in the Compliance API">
    Get changes on the Security posture page into your SIEM and other security tools.
  </Card>

  <Card href="https://platform.claude.com/docs/en/manage-claude/compliance-errors" title="Handle Compliance API errors">
    Common 400, 401, 403, 404, 409, 429, and 5xx responses from the Compliance API, with the cause and fix for each.
  </Card>

  <Card href="https://platform.claude.com/docs/en/api/compliance" title="API reference">
    Endpoint paths, parameters, and response schemas for every Compliance API call.
  </Card>

  <Card href="https://platform.claude.com/docs/en/manage-claude/compliance-faq" title="Compliance API FAQ">
    Answers to common key, scope, availability, and integration questions.
  </Card>
</CardGroup>