---
title: Design your compliance integration
url: https://platform.claude.com/docs/en/manage-claude/compliance-integration-patterns
description: Choose between polling and cursor-driven Activity Feed consumption, correlate Compliance API events with your SIEM, and plan retention.
---

<Note>
  To enable the Compliance API, see [Set up the Compliance API](https://platform.claude.com/docs/en/manage-claude/compliance-api-access).
</Note>

<Check>
  **Required scope:** `read:compliance_activities` on the Compliance Access Key or Admin API key.
</Check>

A production Compliance API integration makes three design choices: how it consumes the Activity Feed, how its output correlates with your security information and event management (SIEM) system, and where long-term copies of activity and content live. These choices are independent of the endpoints themselves; this page helps you evaluate the tradeoffs.

This page assumes you have read the following pages:

* [Query the Activity Feed](https://platform.claude.com/docs/en/manage-claude/compliance-activity-feed), which defines the parameters and pagination contract referenced throughout.
* [Retrieve and delete chats, files, and projects](https://platform.claude.com/docs/en/manage-claude/compliance-content-data), which defines the chat, file, and project endpoints and the `deleted_at` semantics referenced in [Plan content retention](https://platform.claude.com/docs/en/manage-claude/compliance-integration-patterns#plan-content-retention).
* [Retrieve session transcripts](https://platform.claude.com/docs/en/manage-claude/compliance-sessions), which defines the local and remote session endpoints.

For the base URL and credentials on [Claude Models on Google Cloud (Anthropic managed)](https://platform.claude.com/docs/en/build-with-claude/claude-models-on-google-cloud/anthropic-managed) and [Claude Platform on AWS](https://platform.claude.com/docs/en/build-with-claude/claude-platform-on-aws), see [How the Compliance API works](https://platform.claude.com/docs/en/manage-claude/compliance-api#how-the-compliance-api-works).

## Choose a feed-consumption pattern

The Activity Feed supports two consumption patterns: periodic window polling bounded by `created_at.gte` and `created_at.lt`, and cursor-driven incremental reads that persist a cursor from one response and pass it on the next request. Both return identical `Activity` objects; the difference is the state your client persists between calls.

Both patterns share these constraints:

* Activities are queryable within 1 minute of occurring and retained for 6 years. Recording is not retroactive: it begins when the Compliance API is first enabled for your organization, and activity from before enablement is not backfilled. Access Transparency events are an exception. If your organization is enrolled in [Access Transparency](https://platform.claude.com/docs/en/manage-claude/access-transparency), these events are recorded even while the Compliance API is off. The feed can therefore include some from before the Compliance API was first enabled.
* The maximum `limit` for each page is 5,000.
* Cursor values are opaque strings that you must not parse.
* Requests are limited to 600 per minute for each [parent organization](https://platform.claude.com/docs/en/manage-claude/compliance-api#how-the-compliance-api-works), shared across every key, every linked organization, and every `/v1/compliance/*` endpoint; unlike the local session endpoints, the remote session endpoints carry a second request budget on top. See [429 Too Many Requests](https://platform.claude.com/docs/en/manage-claude/compliance-errors#429-too-many-requests) for the response headers and retry contract.

| Pattern | Choose when |
| ----- | ----- |
| Window polling | Your pipeline runs on a fixed schedule, you prefer stateless workers, and you can tolerate replaying or overlapping windows |
| Cursor-driven incremental reads | You want the lowest latency between an activity occurring and your pipeline ingesting it, you want to avoid re-reading pages you already drained, and you have a durable place to persist a cursor between runs |

### Window polling

Set `created_at.lt` at least 1 minute in the past so that every activity in the window is already queryable. Use `created_at.gte` for the lower bound and `created_at.lt` for the upper bound so that consecutive windows tile without gaps or overlap; reuse the previous window’s `lt` value as the next window’s `gte`.

```bash cURL
curl --fail-with-body -sS -G \
  "https://api.anthropic.com/v1/compliance/activities" \
  -H "x-api-key: $ANTHROPIC_COMPLIANCE_ACCESS_KEY" \
  -H "anthropic-version: 2026-10-21" \
  --data-urlencode "created_at.gte=2026-04-20T07:00:00Z" \
  --data-urlencode "created_at.lt=2026-04-20T08:00:00Z" \
  --data-urlencode "limit=5000"
```

When the response has `has_more: true`, the window might contain more than one page of activities. Either page within the window by passing the response’s `last_id` as `after_id` on the next request (stopping when `has_more` is `false`), or choose a smaller time window. See [Paginate results](https://platform.claude.com/docs/en/manage-claude/compliance-activity-feed#paginate-results) for the full contract.

Even with clean tiling, an activity that indexes after its window has closed never appears in a later window. Deduplicate on the activity `id` and either widen each new window so it overlaps the previous one by a few minutes or run a periodic reconciliation pass that re-queries an older window.

<Warning>
  A `created_at.lt` bound too close to the present silently and permanently drops late-indexed activities: once `created_at.gte` advances past them, no later window can recover them. Treat the 1-minute queryability figure as the documented indexing lag, not a soft recommendation. Security posture activities can take longer than 1 minute to become queryable; see [Send Security posture events to your SIEM](https://platform.claude.com/docs/en/manage-claude/compliance-security-posture/send-events#run-it-on-a-schedule).
</Warning>

### Cursor-driven incremental reads

```bash cURL
# before_id is the first_id from a previous response
curl --fail-with-body -sS -G \
  "https://api.anthropic.com/v1/compliance/activities" \
  -H "x-api-key: $ANTHROPIC_COMPLIANCE_ACCESS_KEY" \
  -H "anthropic-version: 2026-10-21" \
  --data-urlencode "limit=5000" \
  --data-urlencode "before_id=activity_01DeFgHjKmNpQrStUvWxYzAb"
```

Page through until `has_more` is `false`, then persist `first_id` from the final response and pass it unchanged as `before_id` on the next run to retrieve activities newer than the saved cursor. To walk in the opposite direction for a backfill, persist `last_id` and pass it as `after_id` instead. For the full cursor-versus-page-token reference and retry semantics, see [Paginate results](https://platform.claude.com/docs/en/manage-claude/compliance-activity-feed#paginate-results).

A production **catch-up** loop fetches activities recorded since your last poll by driving iteration off `has_more` and `first_id`:

```text
cursor = stored_cursor
loop:
  page = GET /v1/compliance/activities?before_id={cursor}&limit=5000
  store(page.data)
  if page.first_id is not null:
    cursor = page.first_id
  if not page.has_more: break
persist(cursor)
```

Cursors survive key rotation; see [Manage and rotate keys](https://platform.claude.com/docs/en/manage-claude/compliance-api-access#manage-and-rotate-keys).

<Warning>
  Each page is adjacent to the cursor you pass: the loop walks forward toward the present, one page at a time. Do not treat a single response as caught up while `has_more` is `true`. Persist the cursor only after `has_more` is `false`; the unfetched pages are the newer ones between this response’s `first_id` and the present, and they stay unread until you finish the loop or run again.
</Warning>

## Correlate with your SIEM

Each `Activity` carries fields you can join against events already in your SIEM (Splunk, Datadog, Microsoft Sentinel, Cribl, or similar):

| Compliance API field | Join target |
| ----- | ----- |
| `actor.user_id` | Your identity provider’s stable user identifier |
| `actor.email_address` | Directory email when a stable ID is unavailable |
| `actor.ip_address` | Network, VPN, and endpoint logs |
| `actor.user_agent` | Endpoint and device inventory, and the client app that made the request |
| `created_at` | Time-window correlation across any source |

`actor.user_id` and `actor.email_address` are present when `actor.type` is `user_actor`. `actor.ip_address` and `actor.user_agent` are absent on some actor types, such as `anthropic_actor` and `scim_directory_sync_actor`. Check the discriminator before reading any of these fields. `user_id` is a stable, opaque identifier for the user account: it is consistent across every Compliance API endpoint and activity payload, and it does not change when the user’s email or display name changes. Use `user_id`, not `email_address`, as the primary join key.

Most calls to the Compliance API itself emit `compliance_api_accessed` activities. Ingest these alongside other activity types so your SIEM records who queried compliance data, and when. Pass `activity_types[]=compliance_api_accessed` to scope the query. Then, in your client, read `actor.api_key_id` from each activity whose `actor.type` is `api_actor`. That value attributes the access to a specific Compliance Access Key or Admin API key.

Some calls to the Compliance API leave no activity in the Activity Feed, including calls that succeed. So, a gap in these activities does not show that nobody queried compliance data.

## Plan content retention

Six retention horizons govern what you can retrieve later:

| Data | Retained for | Controlled by |
| ----- | ----- | ----- |
| Activity Feed records | 6 years | Anthropic |
| Chat, file, and project content | Your organization’s claude.ai retention policy, unless a user deletes it sooner | Your organization |
| Local session transcripts (sessions on users’ machines) | 6 years by default, or your organization’s custom conversation retention period when a finite one is set; 30 days in organizations with HIPAA readiness enabled | Anthropic by default; your organization when it sets a custom period |
| Remote session transcripts (sessions in the cloud), other than Claude Tag | No default period; see [Retention and deletion](https://platform.claude.com/docs/en/manage-claude/compliance-sessions#retention-and-deletion) | Your users by default; also your organization’s retention policy for sessions that Claude starts from a chat |
| Claude Tag session transcripts (sessions in the cloud) | No default period; deleted with their channel or Slack workspace (see [Retention and deletion](https://platform.claude.com/docs/en/manage-claude/compliance-sessions#retention-and-deletion)) | Your organization |
| Content hard-deleted through the Compliance API | Not retained; deletion is permanent | The caller of the `DELETE` endpoint |

To learn how the rest of the Claude Platform handles retention, see [API and data retention](https://platform.claude.com/docs/en/manage-claude/api-and-data-retention).

Decide between export-and-archive and on-demand API retrieval as follows:

* If your legal-hold or audit horizon exceeds 6 years for activity metadata or local session transcripts, export Activity Feed pages and local session transcripts to your own archive as you ingest them.
* If your content-retention policy is shorter than your eDiscovery horizon, export chat and file content before the retention window expires. The Compliance API can’t return content that retention has already removed.
* If your organization sets a finite custom conversation retention period, export each local session transcript that you must keep past that period before it expires. The period applies even when it’s shorter than 6 years. Lengthening it later doesn’t restore expired transcripts. To learn when a change to the period takes effect, see [Sessions on users’ machines](https://platform.claude.com/docs/en/manage-claude/compliance-sessions#retrieve-local-sessions).
* If you must retain chat content or remote session transcripts after they are deleted (for example, under a legal hold), export chat, file, artifact, and remote session content to your own archive as you ingest it; the Compliance API cannot return content that has already been deleted.
* If you must retain Claude Tag session transcripts, export them to your own archive as you ingest them. Removing a channel, deleting it in Slack, or disconnecting a Slack workspace deletes them, and the Compliance API cannot return them after that.
* If a workflow might issue a Compliance API hard-delete (for example, to enforce data loss prevention rules), retrieve and archive the target content first. There is no recovery window after a hard-delete. For what to export, see [Delete a project or file in the new projects experience](https://platform.claude.com/docs/en/manage-claude/compliance-content-data#delete-a-project-or-file-in-the-new-projects-experience).

In every other case, rely on direct API retrieval and avoid maintaining a parallel copy.

### Delivery guarantees and completeness

Treat the Activity Feed as **at-least-once**: a correctly paginated traversal returns every activity at least once, but a retry after a partial failure can re-deliver activities you already stored. Deduplicate on the activity `id` field.

The list endpoints do not return a `total_count` field or a checksum. To attest that an export run is complete, log:

* The starting cursor and the terminal `last_id`.
* The number of records exported.
* The run timestamp and the `request-id` of the final page.

Activity volume is not a completeness check. The `claude_*_viewed` activity types, such as `claude_chat_viewed`, follow each app’s loading pattern (see [Understand the Activity object](https://platform.claude.com/docs/en/manage-claude/compliance-activity-feed#understand-the-activity-object)). A period with chat messages but no `claude_chat_viewed` activities does not on its own indicate missing data. Rely on the traversal and the overlap or reconciliation pass described in [Window polling](https://platform.claude.com/docs/en/manage-claude/compliance-integration-patterns#window-polling) instead.

The content endpoints (chats, files, projects, project attachments, and local and remote session transcripts) serve Claude Enterprise data only. The Activity Feed surfaces administrative and resource events organization-wide. The Compliance API does not include:

* Prompt text or model responses from Claude Console, or from Claude API workloads authenticated with an API key. The exception is a [flagged message](https://platform.claude.com/docs/en/manage-claude/enterprise-frontier-safeguards/safety-cases-api#read-a-message) that the Safety Cases API returns.
* On-device activity in local sessions that is never sent to Anthropic, such as local files that Claude did not read.
* Claude Code usage authenticated with a Claude Console Developer API key, run through any [cloud platform](https://platform.claude.com/docs/en/api/overview#claude-api-vs-cloud-platforms), or run in a [Claude Code cloud session](https://code.claude.com/docs/en/claude-code-on-the-web). A Claude Code cloud session runs on cloud infrastructure instead of the user’s machine. The remote session endpoints return a Claude Code cloud session only when it belongs to a project in the [new projects experience](https://platform.claude.com/docs/en/manage-claude/compliance-content-data#the-new-projects-experience).
* Local sessions from products other than Cowork and Claude Code in organizations with [HIPAA readiness](https://platform.claude.com/docs/en/manage-claude/api-and-data-retention#hipaa-readiness) enabled, and local sessions for which [zero data retention](https://platform.claude.com/docs/en/manage-claude/api-and-data-retention#zero-data-retention-zdr-scope) is in effect.
* Thinking blocks, and images or other binary content, inside session transcripts (transcripts carry user prompts, assistant responses, and tool activity only; local session transcripts show a placeholder `text` block where binary content was omitted).
* The original file for a chat attachment that claude.ai stored as extracted text, such as some Word, PowerPoint, and PDF uploads (the file content endpoint returns the extracted text; see [Retrieve files and artifacts](https://platform.claude.com/docs/en/manage-claude/compliance-content-data#retrieve-files-and-artifacts)).
* The system prompt of local sessions (a marker message stands in for it).
* Tool definitions and MCP server configuration in session transcripts (local or remote), and citation metadata on `text` blocks in local session transcripts.
* Local session transcript content in an organization whose [customer-managed encryption key](https://platform.claude.com/docs/en/manage-claude/cmek) cannot currently be used. Those requests return [503 Service Unavailable](https://platform.claude.com/docs/en/manage-claude/compliance-errors#local-sessions-temporarily-unavailable), and session metadata is still listed.
* Content removed by your organization’s retention policy.
* Content of chats that users delete in claude.ai (the chats are still listed, with `deleted_at` populated).
* Remote sessions that have been deleted (deleted sessions are not listed, and the messages endpoint returns 404 for them).
* Content hard-deleted through the Compliance API.

See the [Compliance API FAQ](https://platform.claude.com/docs/en/manage-claude/compliance-faq#data-coverage-and-retention) for more on what the Compliance API does and does not capture.

For chain of custody, store the exported records with provenance metadata: source endpoint, query parameters, run timestamp, and a content hash of each record.

## Next steps

<CardGroup cols={2}>
  <Card title="Query the Activity Feed" href="https://platform.claude.com/docs/en/manage-claude/compliance-activity-feed">
    Filter parameters, pagination, and the `Activity` object schema.
  </Card>

  <Card title="Retrieve and delete chats, files, and projects" href="https://platform.claude.com/docs/en/manage-claude/compliance-content-data">
    The chat, file, and project endpoints, including hard delete.
  </Card>

  <Card title="Retrieve session transcripts" href="https://platform.claude.com/docs/en/manage-claude/compliance-sessions">
    List the sessions your users run in Claude apps and agents, such as Cowork and Claude Code, and retrieve their transcripts.
  </Card>
</CardGroup>