---
title: List organizations, users, roles, groups, and settings
url: https://platform.claude.com/docs/en/manage-claude/compliance-org-data
description: Enumerate organizations under your parent organization (their users, roles, and groups) and read each organization's effective settings through the Compliance API.
---

<Note>
  To enable the Compliance API, see [Set up the Compliance API](https://platform.claude.com/docs/en/manage-claude/compliance-api-access).
</Note>

<Check>
  **Required scope:** `read:compliance_org_data` on the Compliance Access Key. The user, user-preference, and group-member endpoints require `read:compliance_user_data` instead.

  Compliance Access Keys (`sk-ant-api01-...`) created in claude.ai, or at [admin.claude.com](https://admin.claude.com) if your parent organization is enrolled in Centralized Management, are the only key type accepted. See [Set up the Compliance API](https://platform.claude.com/docs/en/manage-claude/compliance-api-access) to provision one. Calls authenticated with an Admin API key (`sk-ant-admin01-...`) return [403 Forbidden](https://platform.claude.com/docs/en/manage-claude/compliance-errors#403-forbidden).
</Check>

The endpoints on this page expose the directory side of a Claude Enterprise organization: its linked organizations, the users in each one, the roles defined on each, and its role-based access control (RBAC) or SCIM (System for Cross-domain Identity Management)-provisioned groups and their members. Use them to seed eDiscovery user lists, build reporting dashboards, and reconcile group membership against an external system of record. A Compliance Access Key that covers the parent organization returns data from every linked organization underneath, so a single key reaches the entire tree. The [effective-settings endpoint](https://platform.claude.com/docs/en/manage-claude/compliance-org-data#get-effective-organization-settings) complements the directory: it returns the data-privacy, security, and capability settings actually in force for one organization.

## List organizations

The [List organizations](https://platform.claude.com/docs/en/api/compliance/organizations/list) endpoint returns every organization that the key covers.

The response is a `data` array of organization records sorted by `created_at` ascending, plus `has_more` and `next_page` for pagination. When `has_more` is `true`, pass the returned `next_page` token back unchanged as the `page` query parameter on your next request. See [List organizations](https://platform.claude.com/docs/en/api/compliance/organizations/list) in the API reference for the `limit` and `page` parameter defaults and ranges.

```bash cURL
curl --fail-with-body -sS \
  "https://api.anthropic.com/v1/compliance/organizations" \
  -H "x-api-key: $ANTHROPIC_COMPLIANCE_ACCESS_KEY" \
  -H "anthropic-version: 2026-10-21"
```

```json Response
{
  "data": [
    {
      "uuid": "91012d09-e48b-438e-a489-1bebfd8fa6f9",
      "name": "Acme Engineering",
      "created_at": "2025-06-01T10:00:00Z",
      "organization_type": "claude_enterprise"
    },
    {
      "uuid": "5a1b2c3d-4e5f-6789-abcd-ef0123456789",
      "name": "Acme API",
      "created_at": "2025-07-15T14:30:00Z",
      "organization_type": "claude_platform"
    }
  ],
  "has_more": false,
  "next_page": null
}
```

The `organization_type` field gives the kind of organization: `claude_enterprise` for a claude.ai organization on the Enterprise plan, `claude_team` for a claude.ai organization on the Team plan, or `claude_platform` for a Claude Console organization. It is `null` for an organization of any other kind, such as a claude.ai organization on another plan. Anthropic can add values, so treat a value you don’t recognize as you would `null`.

The `uuid` field is the canonical identifier for downstream lookups. The following table maps it to the other organization identifiers across the Compliance API:

| Field | Where | Relationship to `uuid` |
| ----- | ----- | ----- |
| `{org_uuid}` | Path parameter on per-organization endpoints on this page | Same value |
| `organization_uuid` | Activity Feed, chat, project, and session records | Same value; join on these two fields directly |
| `organization_id` | Activity Feed, chat, and project records | Same organization, `org_`-prefixed. Deprecated on chat and project records; use `organization_uuid` instead. |
| `organization_ids[]` | Filter on [Query the Activity Feed](https://platform.claude.com/docs/en/manage-claude/compliance-activity-feed), [Retrieve chats and messages](https://platform.claude.com/docs/en/manage-claude/compliance-content-data#retrieve-chats-and-messages), and the [remote session list](https://platform.claude.com/docs/en/manage-claude/compliance-sessions#retrieve-remote-sessions) (the local session list has no organization filter) | Accepts `uuid` or the `org_`-prefixed form |
| `organization_id` | [Effective organization settings](https://platform.claude.com/docs/en/manage-claude/compliance-org-data#get-effective-organization-settings) response | Same value, bare UUID; this response does **not** use the `org_`-prefixed form that `organization_id` carries on Activity Feed, chat, and project records |

Most other Anthropic APIs use the `org_`-prefixed form.

To track organization-membership changes over time, relist this endpoint periodically, following the `next_page` token through every page on each pass. The Activity Feed also surfaces membership events through the `org_deletion_requested`, `org_deleted_via_bulk`, `org_parent_join_proposal_created`, and `org_join_proposal_decided` activity types; see [Query the Activity Feed](https://platform.claude.com/docs/en/manage-claude/compliance-activity-feed).

## List organization users

The [List organization users](https://platform.claude.com/docs/en/api/compliance/organizations/users/list) endpoint returns a paginated list of user records for one organization.

This endpoint requires `read:compliance_user_data`, not `read:compliance_org_data`. Create the Compliance Access Key with both scopes when you intend to use it for directory enumeration; otherwise the call returns [403 Forbidden](https://platform.claude.com/docs/en/manage-claude/compliance-errors#403-forbidden).

See [List organization users](https://platform.claude.com/docs/en/api/compliance/organizations/users/list) in the API reference for the `limit` and `page` query parameter defaults and ranges.

Results are sorted by organization join date ascending. Unlike the Activity Feed’s `before_id`/`after_id` cursors (see [Paginate results](https://platform.claude.com/docs/en/manage-claude/compliance-activity-feed#paginate-results)), the directory endpoints paginate with a `next_page` token: when `has_more` is `true`, pass `next_page` back unchanged as the `page` query parameter on the next request.

```bash cURL
curl --fail-with-body -sS -G \
  "https://api.anthropic.com/v1/compliance/organizations/91012d09-e48b-438e-a489-1bebfd8fa6f9/users" \
  -H "x-api-key: $ANTHROPIC_COMPLIANCE_ACCESS_KEY" \
  -H "anthropic-version: 2026-10-21" \
  --data-urlencode "limit=500"
```

```json Response
{
  "data": [
    {
      "id": "user_01WxYzAbCdEfGhJkMnPqRsTu",
      "full_name": "Priya Sharma",
      "email": "priya@example.com",
      "organization_role": "admin",
      "created_at": "2025-06-01T10:00:00Z"
    }
  ],
  "has_more": true,
  "next_page": "page_8aW5kZXgicG9zaXRpb25fdG9rZW5fOTE0"
}
```

The user IDs returned here are the same `user_...` identifiers accepted by the [Query the Activity Feed](https://platform.claude.com/docs/en/manage-claude/compliance-activity-feed) `actor_ids[]` filter. The `user_ids[]` filters on [Retrieve chats and messages](https://platform.claude.com/docs/en/manage-claude/compliance-content-data#retrieve-chats-and-messages) and the [remote session list](https://platform.claude.com/docs/en/manage-claude/compliance-sessions#retrieve-remote-sessions) accept the same identifiers. The [local session list](https://platform.claude.com/docs/en/manage-claude/compliance-sessions#retrieve-local-sessions) has no user filter, so attribute local sessions by the `user.id` on each session object. The `organization_role` field carries the user’s built-in membership level within the listed organization (one of `admin`, `billing`, `claude_code_user`, `developer`, `managed`, `membership_admin`, `owner`, `primary_owner`, or `user`), an axis independent of any custom RBAC role assignments returned by [List roles](https://platform.claude.com/docs/en/manage-claude/compliance-org-data#list-roles). A typical eDiscovery flow lists users for one or more organizations, filters against your own external records, and feeds the resulting IDs into chat and project queries.

A user only appears here while they are an active member of the organization. Removed users are dropped from the list immediately. Their historical activity remains queryable through the Activity Feed for the full retention window, indexed by the same `user_...` ID.

## List user preferences

The `GET /v1/compliance/organizations/{org_uuid}/user_preferences` endpoint returns the instructions that current members of one organization saved for Claude. It covers **Instructions for Claude** in claude.ai (`conversation_preferences`) and **Global instructions** in Cowork (`cowork_global_instructions`). Both are account-level settings, so the endpoint returns the same text under every Claude Enterprise organization a member belongs to. This endpoint is in beta and is available only for Claude Enterprise organizations.

This endpoint requires `read:compliance_user_data`, not `read:compliance_org_data`; a call with a key that lacks `read:compliance_user_data` returns [403 Forbidden](https://platform.claude.com/docs/en/manage-claude/compliance-errors#403-forbidden).

By default, the response lists only members who have set at least one of the two values and whose instructions are not withheld. Pass `include_unset=true` to list every current member, with `null` for values that are not set and for [withheld instructions](https://platform.claude.com/docs/en/manage-claude/compliance-org-data#withheld-instructions). To narrow either list to specific members, pass up to 10 user IDs in `user_ids[]`.

Results paginate with `limit` (default 20, maximum 100) and `page`. As on the [organization users endpoint](https://platform.claude.com/docs/en/manage-claude/compliance-org-data#list-organization-users), pass `next_page` back unchanged as `page`. This endpoint has two more pagination rules:

* Send the same `include_unset` and `user_ids[]` values with every page, or the call returns [400 Bad Request](https://platform.claude.com/docs/en/manage-claude/compliance-errors#invalid-pagination-cursor).
* Keep requesting pages until `next_page` is `null`, which is also when `has_more` is `false`. A page can hold fewer results than `limit`, or none, and still not be the last.

The following request returns the first page of the default list:

```bash cURL
curl --fail-with-body -sS \
  "https://api.anthropic.com/v1/compliance/organizations/91012d09-e48b-438e-a489-1bebfd8fa6f9/user_preferences" \
  -H "x-api-key: $ANTHROPIC_COMPLIANCE_ACCESS_KEY" \
  -H "anthropic-version: 2026-10-21"
```

```json Response
{
  "data": [
    {
      "user": {
        "id": "user_01WxYzAbCdEfGhJkMnPqRsTu",
        "email_address": "priya@example.com"
      },
      "conversation_preferences": "Keep answers brief and cite sources.",
      "cowork_global_instructions": null
    }
  ],
  "has_more": false,
  "next_page": null
}
```

### Withheld instructions

The endpoint withholds both `conversation_preferences` and `cowork_global_instructions` for a member who did any of the following:

* Chose to start fresh in a [domain claim](https://support.claude.com/en/articles/14625619-claim-and-migrate-accounts-on-your-domain). A domain claim asks people to either move their personal account’s data into an organization or start fresh without that data.
* Missed the deadline to respond to a domain claim.
* Started [moving their personal account’s data](https://support.claude.com/en/articles/9267400-move-your-personal-claude-account-to-a-team-or-enterprise-organization) into an organization before September 1, 2026 (UTC). The move counts with or without a domain claim, and even if it didn’t finish.

The claim or move can involve any organization, including one outside your parent organization.

The endpoint treats these members as having no instructions, even if they save new ones later:

* By default, the response leaves these members out.
* With `include_unset=true`, the response lists them with `null` for both values.

You can’t tell from the response whether a member’s instructions are withheld or not set. Don’t treat a missing member or a `null` value as proof that the member has no instructions.

## List roles

The [List Compliance Roles](https://platform.claude.com/docs/en/api/compliance/organizations/roles/list) endpoint returns a paginated list of role records defined on one organization, and [Get Compliance Role](https://platform.claude.com/docs/en/api/compliance/organizations/roles/retrieve) returns one role by ID.

Both role endpoints require `read:compliance_org_data`. The list endpoint accepts the same `limit` and `page` parameters as the [organization users endpoint](https://platform.claude.com/docs/en/manage-claude/compliance-org-data#list-organization-users).

```bash cURL
curl --fail-with-body -sS \
  "https://api.anthropic.com/v1/compliance/organizations/91012d09-e48b-438e-a489-1bebfd8fa6f9/roles" \
  -H "x-api-key: $ANTHROPIC_COMPLIANCE_ACCESS_KEY" \
  -H "anthropic-version: 2026-10-21"
```

```json Response
{
  "data": [
    {
      "id": "rbac_role_01N2pQrS8tUvWxYz5AbCdEfGh",
      "name": "Compliance Reviewer",
      "description": "Read-only access to chat and project content for legal review.",
      "created_at": "2025-06-01T10:00:00Z",
      "updated_at": "2025-06-15T14:30:00Z"
    }
  ],
  "has_more": false,
  "next_page": null
}
```

See the [List Compliance Roles](https://platform.claude.com/docs/en/api/compliance/organizations/roles/list) response schema for the full role record shape. To list the permissions currently granted to a role, use [List Compliance Role Permissions](https://platform.claude.com/docs/en/api/compliance/organizations/roles/permissions/list). To audit historical role assignments and permission changes, query the RBAC activity types (for example, `rbac_role_assigned` and `rbac_role_permission_added`) through the Activity Feed; see [Filter activities](https://platform.claude.com/docs/en/manage-claude/compliance-activity-feed#filter-activities).

## List groups and members

The [List Compliance Groups](https://platform.claude.com/docs/en/api/compliance/groups/list) endpoint returns a paginated list of RBAC and SCIM-provisioned groups, and [Get Compliance Group](https://platform.claude.com/docs/en/api/compliance/groups/retrieve) returns one group by ID. The [List Compliance Group Members](https://platform.claude.com/docs/en/api/compliance/groups/members/list) endpoint returns the members of one group.

The group list and retrieval endpoints require `read:compliance_org_data`. The members endpoint requires `read:compliance_user_data`. Create the key with both scopes to walk groups end to end. Both list endpoints accept the same `limit` and `page` parameters as the [organization users endpoint](https://platform.claude.com/docs/en/manage-claude/compliance-org-data#list-organization-users).

See the [List Compliance Groups](https://platform.claude.com/docs/en/api/compliance/groups/list) response schema for the full group record shape. The `roles` array lists role IDs assigned to the group, matching IDs from [List roles](https://platform.claude.com/docs/en/manage-claude/compliance-org-data#list-roles). `source_type` is the discriminator between groups created manually through claude.ai (`direct`) and groups synced from an external identity provider through SCIM (`scim`).

List groups, then for each group list its members:

```bash cURL
curl --fail-with-body -sS -G \
  "https://api.anthropic.com/v1/compliance/groups" \
  -H "x-api-key: $ANTHROPIC_COMPLIANCE_ACCESS_KEY" \
  -H "anthropic-version: 2026-10-21"
```

```json Response
{
  "data": [
    {
      "id": "rbac_group_01P9qRsTuVwXyZa2BcDeFgHjK",
      "name": "Engineering",
      "description": "Engineering team members",
      "source_type": "scim",
      "roles": ["rbac_role_01N2pQrS8tUvWxYz5AbCdEfGh"],
      "created_at": "2025-06-01T10:00:00Z",
      "updated_at": "2025-06-15T14:30:00Z"
    }
  ],
  "has_more": false,
  "next_page": null
}
```

For each group ID, list its members:

```bash cURL
curl --fail-with-body -sS -G \
  "https://api.anthropic.com/v1/compliance/groups/rbac_group_01P9qRsTuVwXyZa2BcDeFgHjK/members" \
  -H "x-api-key: $ANTHROPIC_COMPLIANCE_ACCESS_KEY" \
  -H "anthropic-version: 2026-10-21"
```

```json Response
{
  "data": [
    {
      "user_id": "user_01WxYzAbCdEfGhJkMnPqRsTu",
      "email": "priya@example.com",
      "created_at": "2025-06-01T10:00:00Z",
      "updated_at": "2025-06-15T14:30:00Z"
    }
  ],
  "has_more": false,
  "next_page": null
}
```

See the [List Compliance Group Members](https://platform.claude.com/docs/en/api/compliance/groups/members/list) response schema for the full member record shape. The `user_id` field is the same `user_...` identifier that the Activity Feed, chat list, and remote session list accept. It also matches `user.id` on local session objects and on user-owned remote session objects. Agent-owned remote sessions carry a human’s ID in `started_by_user.id` instead, when one is recorded. To get a member’s full name, look it up through the organization users list.

## Get effective organization settings

The [Get effective organization settings](https://platform.claude.com/docs/en/api/compliance/organizations/settings/retrieve) endpoint returns the settings in force for one organization under your parent: the enforced state after regulatory restrictions (such as HIPAA), feature-availability rules, organization-type defaults, and inter-feature dependencies are applied, which can differ from what an administrator configured. Use it to attest that retention windows, content redaction, single sign-on enforcement, the IP allowlist, and session-duration controls match your documented baseline, without administrator Console access.

This endpoint requires `read:compliance_org_data`; a key without that scope returns [403 Forbidden](https://platform.claude.com/docs/en/manage-claude/compliance-errors#403-forbidden). The target must be one of the parent’s linked organizations: the parent organization itself is not a valid target. All of the following return the same [404 Not Found](https://platform.claude.com/docs/en/manage-claude/compliance-errors#404-not-found):

* An unknown organization
* An organization ID that is not a valid UUID
* An organization outside your parent’s tree
* A parent organization that does not have access to this endpoint

A 404 therefore does not reveal whether an organization exists. The settings endpoint is enabled per parent organization separately from the rest of the Compliance API; if every request returns 404, contact your Anthropic representative.

<Note>
  Before June 30, 2026, this endpoint required the separate `read:compliance_org_settings` scope. That scope has been retired: it can no longer be selected or granted when creating a key, and a key that carries only the retired scope returns [403 Forbidden](https://platform.claude.com/docs/en/manage-claude/compliance-errors#403-forbidden). Create a new Compliance Access Key with `read:compliance_org_data` instead.
</Note>

```bash cURL
curl --fail-with-body -sS \
  "https://api.anthropic.com/v1/compliance/organizations/91012d09-e48b-438e-a489-1bebfd8fa6f9/settings" \
  -H "x-api-key: $ANTHROPIC_COMPLIANCE_ACCESS_KEY" \
  -H "anthropic-version: 2026-10-21"
```

The response is a list of typed setting rows, and which rows appear varies by organization: a setting the organization’s administrators cannot change, because it is controlled by Anthropic policy or not available to the organization, is omitted from the list. Treat a missing row as “not controllable by this organization’s administrators”, not as “off”. The following abridged example shows three of the rows a response can contain:

```json Response
{
  "type": "effective_organization_settings",
  "organization_id": "91012d09-e48b-438e-a489-1bebfd8fa6f9",
  "settings": [
    {
      "name": "data_retention_periods",
      "type": "data_retention",
      "value": {
        "chat": {
          "type": "fixed",
          "timescale": "day",
          "duration": 90
        }
      }
    },
    {
      "name": "content_redaction_enabled",
      "type": "boolean",
      "value": true
    },
    {
      "name": "ip_allowlist_ip_ranges",
      "type": "string_list",
      "value": ["10.0.0.0/8", "203.0.113.0/24"]
    }
  ],
  "api_keys": [
    {
      "type": "compliance_api_key",
      "id": "apikey_01Hx7k2mP9nQ4rS6tU8vW0xY",
      "name": "Compliance Export Key",
      "scopes": ["read:compliance_activities", "read:compliance_org_data"],
      "is_active": true,
      "created_at": "2026-03-14T09:30:00Z",
      "created_by_id": "user_01Jz3a4bC5dE6fG7hI8jK9lM",
      "expires_at": null
    }
  ]
}
```

Each row carries `name`, `type`, and `value`; the `type` field (`boolean`, `integer`, `string_list`, `provisioning_mode`, or `data_retention`) tells you the shape of `value`. The full list of setting names, and the `value` schema for each type, is in [Get effective organization settings](https://platform.claude.com/docs/en/api/compliance/organizations/settings/retrieve) in the API reference.

The `api_keys` array lists every Compliance Access Key configured for your parent organization, so the same list is returned regardless of which linked organization you query. The exception is a key for one organization, which lists only that organization’s keys. Each entry carries the key’s `type` (`compliance_api_key`), `id`, `name`, `scopes`, `is_active` flag, `created_at` and `expires_at` timestamps, and `created_by_id` (the ID of the user who created the key, or `null`). The key’s secret value is never returned. Deactivated keys are included with `is_active: false` so you can review keys that previously had access, and keys that carry only the retired `read:compliance_org_settings` scope remain in the list for audit and cleanup visibility even though that scope no longer grants access.

The top-level `organization_id` is the organization’s bare UUID: the same value as `uuid` in the organizations list, not the `org_`-prefixed form that `organization_id` carries on Activity Feed, chat, and project records (see the [organization identifier table](https://platform.claude.com/docs/en/manage-claude/compliance-org-data#list-organizations)).

Rows reflect the enforced state rather than the last-stored configuration, as in these examples:

* `sso_provisioning_mode` reports a configured SCIM mode only while directory sync is enabled.
* `ip_allowlist_enabled` is `true` only while the allowlist is on and has at least one active range.
* `code_execution_network_egress_enabled` is `false` whenever code execution is off.

The response reflects the state at read time; nothing is snapshotted. Changes to most of these settings surface as events in the [Activity Feed](https://platform.claude.com/docs/en/manage-claude/compliance-activity-feed); use this endpoint for the current resolved state and the feed to audit who changed what, and when. For the current results of Anthropic’s recommended security controls, see [Security posture in the Compliance API](https://platform.claude.com/docs/en/manage-claude/compliance-security-posture/overview).

## Read plugins and plugin marketplaces

Your organization’s plugins and plugin marketplaces are part of the Admin API’s [Plugins API](https://platform.claude.com/docs/en/manage-claude/plugins-api) rather than the Compliance API. While the Compliance API is on, a Compliance Access Key with `read:compliance_org_data` can call the Plugins API’s read endpoints directly:

* List plugins and retrieve a plugin
* List a plugin’s versions, retrieve a version, and download a version’s files
* List a plugin’s installation settings and its shares
* List plugin marketplaces and retrieve a marketplace

Each call reads one organization. A key that covers the parent organization reads the linked organization it was created in. To [read a different organization](https://platform.claude.com/docs/en/manage-claude/plugins-api#reading-another-organization-under-the-same-parent), pass the `organization_id` query parameter (a linked organization’s UUID or its `org_`-prefixed ID). A key restricted to one organization reads only that organization. A key with no organization of its own must always pass `organization_id`. These calls count against the Admin API’s [rate limits](https://platform.claude.com/docs/en/manage-claude/plugins-api#rate-limiting), not the Compliance API’s.

To create, change, or delete plugins, or to change their installation settings or a marketplace’s settings, use an [Enterprise Admin API key](https://platform.claude.com/docs/en/manage-claude/admin-api-keys#create-a-key-for-a-claude-enterprise-organization) with `write:plugins`. Of the read calls, the [Activity Feed](https://platform.claude.com/docs/en/manage-claude/compliance-activity-feed) can record only one: a download of a plugin’s files from a member’s personal marketplace (`claude_plugin_archive_accessed`). See the [Plugins API](https://platform.claude.com/docs/en/manage-claude/plugins-api) guide for each endpoint, request examples, and the [events the API records](https://platform.claude.com/docs/en/manage-claude/plugins-api#activity-feed-events).

## Read connectors and connector requests

Your organization’s connectors and its members’ requests for connectors are part of the Admin API’s Connectors API rather than the Compliance API. While the Compliance API is on, a Compliance Access Key with `read:compliance_org_data` can call the Connectors API’s read endpoints directly. The Connectors API is in beta for Claude Enterprise organizations, and it isn’t available to organizations with HIPAA readiness enabled.

Each path in this table starts with `/v1/organizations`:

| Endpoint | Returns |
| ----- | ----- |
| `GET /connectors`<br />`GET /connectors/{connector_id}` | Your organization’s connectors, including any that Anthropic added. Each one shows whether it’s on, which tools it restricts, and who added it. |
| `GET /connectors/{connector_id}/rbac_roles` | What each custom role allows on one connector. |
| `GET /connector_requests`<br />`GET /connector_requests/{directory_connector_id}` | One entry for each connector that current members asked for, with its status (`pending`, `approved`, or `denied`) and who decided. |
| `GET /connector_requests/{directory_connector_id}/requesters` | One entry for each time a current member asked. |
| `GET /connector_request_blocks`<br />`GET /connector_request_blocks/{directory_connector_id}` | The connectors that your organization has blocked from requests. |

Wherever an entry names a member, it carries their user ID, name, and email address. `{connector_id}` is a connector’s `id`, and `{directory_connector_id}` is the `directory_connector.id` of a request or block.

Send the `anthropic-beta: ce-connectors-2026-09-16` header on every request; without it, these endpoints return 404 Not Found. The `organization_id` query parameter works as it does for [plugins and plugin marketplaces](https://platform.claude.com/docs/en/manage-claude/compliance-org-data#read-plugins-and-plugin-marketplaces).

### Connector request activities in the Activity Feed

A Compliance Access Key can’t approve or deny requests or set or remove blocks. Those writes need an Enterprise Admin API key with the [write scope for connector requests](https://platform.claude.com/docs/en/manage-claude/enterprise-admin-api-key-scopes#connectors-api). The [Activity Feed](https://platform.claude.com/docs/en/manage-claude/compliance-activity-feed) records them in the key’s organization, with the key as an `api_actor`. Reads record no activity, and neither do writes that change nothing. To read the feed, a key needs `read:compliance_activities` or `read:org_audit`.

| Activity | Recorded when |
| ----- | ----- |
| `admin_request_created` | A member asks for a connector in claude.ai. The actor is the member, the `request_type` is `enable_connector`, and the activity doesn’t name the connector. |
| `admin_connector_request_resolved` | A key approves a request (`decision` is `approved`), or a key or an owner denies one (`decision` is `dismissed`). `resolved_count` is the number of waiting members that the decision answered. |
| `mcp_server_created` | A key’s approval adds the connector, or an owner adds it in claude.ai. An owner approves a request that way, which normally records only this activity. |

Watch for two things in `admin_connector_request_resolved`:

* **Blocks:** The activity doesn’t say whether a block was set or removed. Setting a block records `dismissed`. Removing one on its own records `approved` with a `resolved_count` of `0`.
* **IDs:** Its `mcp_server_id` identifies the directory connector that the request was for. It isn’t a connector’s `id`, and for a decision made in claude.ai it can be an older identifier.

## Next steps

<CardGroup cols={2}>
  <Card title="Compliance organizations API reference" href="https://platform.claude.com/docs/en/api/compliance/organizations">
    The full request and response schema for every organization, user, role, group, and settings endpoint.
  </Card>

  <Card title="Handle Compliance API errors" href="https://platform.claude.com/docs/en/manage-claude/compliance-errors">
    Verbatim error payloads and the fix for each.
  </Card>
</CardGroup>