---
title: Query the Activity Feed
url: https://platform.claude.com/docs/en/manage-claude/compliance-activity-feed
description: Retrieve, filter, and paginate your organization's Compliance API Activity Feed.
---

<Note>
  To enable the Compliance API, see [Set up the Compliance API](https://platform.claude.com/docs/en/manage-claude/compliance-api-access).
</Note>

<Check>
  **Required scope:** `read:compliance_activities` on the Compliance Access Key or Admin API key.

  Both Compliance Access Keys (`sk-ant-api01-...`) carrying this scope and Admin API keys (`sk-ant-admin01-...`) can call the Activity Feed. See [Set up the Compliance API](https://platform.claude.com/docs/en/manage-claude/compliance-api-access) for the conditions under which each key type carries the scope.
</Check>

The Activity Feed records authentication, chat, file, project, administrative, and platform activity across your organization and returns it in reverse chronological order.

* **Availability:** Activities are queryable within 1 minute of occurring, with two exceptions. Some `ccr_session_deleted` activities take longer; see [Understand the Activity object](https://platform.claude.com/docs/en/manage-claude/compliance-activity-feed#understand-the-activity-object). Security posture activities can also take longer; see [Send Security posture events to your SIEM](https://platform.claude.com/docs/en/manage-claude/compliance-security-posture/send-events#run-it-on-a-schedule).
* **Retention:** Activities are retained for 6 years.
* **No backfill:** Recording begins when the Compliance API is first enabled for your organization. Earlier activity is not backfilled.
* **Access Transparency:** If your organization is enrolled in [Access Transparency](https://platform.claude.com/docs/en/manage-claude/access-transparency), those events are recorded even while the Compliance API is off, so the feed can include some from before it was first enabled.

```bash cURL
curl --fail-with-body -sS \
  "https://api.anthropic.com/v1/compliance/activities?limit=1" \
  -H "x-api-key: $ANTHROPIC_COMPLIANCE_ACCESS_KEY" \
  -H "anthropic-version: 2026-10-21"
```

```json Response
{
  "data": [
    {
      "id": "activity_01DeFgHjKmNpQrStUvWxYzAb",
      "created_at": "2026-04-10T08:09:10Z",
      "organization_id": "org_01Wv6QeBcDfGhJkLmNpQrSt8",
      "organization_uuid": "abcdef01-2345-6789-abcd-ef0123456789",
      "actor": {
        "type": "user_actor",
        "email_address": "user@example.com",
        "user_id": "user_01TuVwXyZaBcDeFgH2JkLmN4",
        "ip_address": "192.0.2.34",
        "user_agent": "Mozilla/5.0..."
      },
      "type": "claude_chat_created",
      "claude_chat_id": "claude_chat_01CdEfGhJkMnPqRsTuVwXyZa",
      "claude_project_id": "claude_proj_01KGp4eZNug9ri4kE35RSppq"
    }
  ],
  "has_more": true,
  "first_id": "activity_01DeFgHjKmNpQrStUvWxYzAb",
  "last_id": "activity_01DeFgHjKmNpQrStUvWxYzAb"
}
```

On [Claude Models on Google Cloud (Anthropic managed)](https://platform.claude.com/docs/en/build-with-claude/claude-models-on-google-cloud/anthropic-managed) and [Claude Platform on AWS](https://platform.claude.com/docs/en/build-with-claude/claude-platform-on-aws), use the platform’s base URL and credentials instead of a key. See [How the Compliance API works](https://platform.claude.com/docs/en/manage-claude/compliance-api#how-the-compliance-api-works).

## Filter activities

Filter by organization, actor, activity type, or a `created_at` time window using the dotted sub-parameters `created_at.gte`, `.gt`, `.lte`, and `.lt`. See the [API reference](https://platform.claude.com/docs/en/api/compliance/activities/list) for each parameter’s type and accepted values.

Repeatable parameters use array-bracket query syntax: pass `activity_types[]=...`, `actor_ids[]=...`, or `organization_ids[]=...` once for each value. A request that filters by `organization_ids[]` does not return [activities that belong to an account](https://platform.claude.com/docs/en/manage-claude/compliance-activity-feed#activities-that-belong-to-an-account). To read an organization’s sign-ins and sign-outs, use a key restricted to it; see [Activities copied to each organization](https://platform.claude.com/docs/en/manage-claude/compliance-activity-feed#activities-copied-to-each-organization).

```bash cURL
curl --fail-with-body -sS -G \
  "https://api.anthropic.com/v1/compliance/activities" \
  --data-urlencode "activity_types[]=claude_file_uploaded" \
  --data-urlencode "activity_types[]=claude_chat_created" \
  --data-urlencode "created_at.gte=2026-04-01T00:00:00Z" \
  -H "x-api-key: $ANTHROPIC_COMPLIANCE_ACCESS_KEY" \
  -H "anthropic-version: 2026-10-21"
```

The Activity Feed produces hundreds of distinct activity types. See [Query compliance activities](https://platform.claude.com/docs/en/api/compliance/activities/list) in the API reference for the full list of values that `activity_types[]` accepts.

## Paginate results

Activities are returned newest first, with ties in `created_at` broken by activity ID, and capped at `limit` results in each response (default 100, max 5,000). See the [API reference](https://platform.claude.com/docs/en/api/compliance/activities/list) for the full response schema.

The Compliance API uses two pagination schemes depending on the endpoint family:

| Endpoint family | Sort order | Scheme | Parameters |
| ----- | ----- | ----- | ----- |
| Activities | Newest first | Cursor | `after_id`, `before_id` (returned as `first_id`, `last_id`) |
| Chats and chat messages | Oldest first | Cursor | `after_id`, `before_id` (returned as `first_id`, `last_id`) |
| Organizations, projects, project attachments, users, roles, role permissions, groups, group members | Endpoint-specific | Page token | `page` (returned as `next_page`) |
| Local and remote sessions and session messages | Sessions newest first; messages oldest first by default | Page token | `page` (returned as `next_page`) |

Files do not paginate: they are retrieved individually by ID.

Pagination cursors and page tokens are opaque strings: pass them back unchanged. Their internal format is not stable, and parsing them will break without notice. Only one of `after_id` or `before_id` may be set in each request, and both schemes return `has_more` so you know when to stop. The session endpoints (local and remote) are the exception: they return `next_page` without `has_more`, so stop when `next_page` is `null`.

To page through activities:

* Pass the response’s `last_id` as `after_id` to advance to the next page in result order. With activities sorted newest first, the next page contains older entries.
* Pass `first_id` as `before_id` to return to the previous page.
* Stop when `has_more` is `false`. A page can hold fewer than `limit` activities while `has_more` is `true`.

The cursor parameter sets the page direction; the endpoint’s sort order sets the time direction. The same `after_id` parameter reaches older activities here. Chats sort oldest first; see [Retrieve and delete chats, files, and projects](https://platform.claude.com/docs/en/manage-claude/compliance-content-data) for the cursor semantics there.

<Note>
  **Cursors are safe to reuse on retry.** A cursor or page token from a successfully returned page remains valid; a request that fails (5xx, timeout, network error) does not advance your position. Retry the same request with the same cursor. Only move to the next cursor after you have stored the page it points past.

  Page tokens on the local session endpoints are the exception over longer pauses. On the [local session messages endpoint](https://platform.claude.com/docs/en/manage-claude/compliance-sessions#retrieve-a-local-session-transcript), a walk’s `page` tokens expire 24 hours after its first page (a walk is one pass through the pages), so finish or resume within that window, or restart without the `page` parameter. On the [local session list](https://platform.claude.com/docs/en/manage-claude/compliance-sessions#retrieve-local-sessions), an older `page` token is still accepted but is re-evaluated against the current retention boundary and can skip sessions, so complete list walks within 24 hours as well.
</Note>

```bash cURL
# Fetch the first page (newest activities first).
curl --fail-with-body -sS \
  "https://api.anthropic.com/v1/compliance/activities?limit=2" \
  -H "x-api-key: $ANTHROPIC_COMPLIANCE_ACCESS_KEY" \
  -H "anthropic-version: 2026-10-21"

# LAST_ID is the last_id from the first response. Pass it back unchanged to fetch the next (older) page.
curl --fail-with-body -sS -G \
  "https://api.anthropic.com/v1/compliance/activities" \
  -H "x-api-key: $ANTHROPIC_COMPLIANCE_ACCESS_KEY" \
  -H "anthropic-version: 2026-10-21" \
  --data-urlencode "limit=2" \
  --data-urlencode "after_id=$LAST_ID"
```

A production **backfill** loop pages through older activities by driving iteration off `has_more` and `last_id`:

1. Start from your stored cursor (or omit `after_id` to start from the beginning).
2. Page through with `after_id=<last_id>` until `has_more` is `false`.
3. Persist the final `last_id` only after you’ve stored every page it covers.

```text
cursor = stored_cursor
loop:
  if cursor is not null:
    page = GET /v1/compliance/activities?after_id={cursor}&limit=100
  else:
    page = GET /v1/compliance/activities?limit=100
  store(page.data)
  if page.last_id is not null:
    cursor = page.last_id
  if not page.has_more: break
persist(cursor)
```

## Understand the Activity object

Every entry in `data` is an Activity with this top-level shape:

| Field | Type | Description |
| ----- | ----- | ----- |
| `id` | string | Unique identifier for the activity. |
| `created_at` | RFC 3339 string | When the activity occurred. |
| `organization_id` | string or null | Organization where the activity occurred, or `null` for events not tied to an organization, such as [activities that belong to an account](https://platform.claude.com/docs/en/manage-claude/compliance-activity-feed#activities-that-belong-to-an-account). On a [copy of an activity](https://platform.claude.com/docs/en/manage-claude/compliance-activity-feed#activities-copied-to-each-organization), the organization it was copied to. |
| `organization_uuid` | string or null | Same scoping as `organization_id`, expressed as a UUID. |
| `actor` | Actor union | Who or what performed the activity. See the following actor table. |
| `type` | string | The activity type, for example `claude_chat_created`. |
| *additional fields* | varies | Type-specific fields, for example `claude_chat_id` on chat events or `claude_file_id` on file events. See [Query compliance activities](https://platform.claude.com/docs/en/api/compliance/activities/list) in the API reference for the per-type field list. |

The `actor` field is a discriminated union. The `type` discriminator tells you which other fields are present:

| `actor.type` | When it appears | Key fields |
| ----- | ----- | ----- |
| `user_actor` | A signed-in claude.ai or Claude Console user took the action. Processes Anthropic runs on the user’s behalf can also appear as this type; see the paragraph after this table. | `email_address`, `user_id`, `ip_address`, `user_agent` |
| `api_actor` | A request called the Claude API or the Compliance API with a customer-issued API key. Compliance API calls produce this actor type for both Compliance Access Keys and Admin API keys. | `api_key_id`, `ip_address`, `user_agent` |
| `admin_api_key_actor` | An organization admin used an Admin API key to manage users, invites, workspaces, or API keys. | `admin_api_key_id`, `ip_address`, `user_agent` |
| `unauthenticated_user_actor` | An action occurred before sign-in completed, for example `sso_login_initiated`. | `unauthenticated_email_address`, `ip_address`, `user_agent` |
| `anthropic_actor` | Anthropic acted on the organization, for example through internal tooling. | `email_address` (always `null`; present for shape consistency with `user_actor`, because Anthropic operators are not represented by individual email) |
| `system_actor` | Automated background processing performed by Anthropic systems, acting without a user or customer credential. | `service` (nullable; the name of the automated process that performed the action, when known) |
| `scim_directory_sync_actor` | An identity provider (such as Okta, Microsoft Entra ID, or JumpCloud) pushed a change through SCIM directory sync. | `workos_event_id`, `directory_id`, `idp_connection_type` (nullable; for example `OktaSCIMV2`, `AzureSCIMV2`) |

A `user_actor` activity does not always mean the user took the action. Processes that Anthropic runs on a user’s behalf can appear as `user_actor` for that user rather than as `system_actor`.

On the memory activities `platform_memory_store_created`, `platform_memory_created`, `platform_memory_updated`, and `platform_memory_deleted`, an `ip_address` of `0.0.0.0` means that no client address was recorded. That value does not show whether the user or Anthropic acted.

A `claude_*_viewed` activity means a Claude app loaded content, not that a person viewed it. Types such as `claude_chat_viewed`, `claude_file_viewed`, and `claude_project_viewed` are recorded each time a Claude app loads the chat, file, or project from Anthropic’s servers. Repeated loads are not deduplicated. The web, desktop, and mobile apps load content at different moments, sometimes in the background, and can display a cached copy without loading it. Counts of these activities vary by platform as a result, and they do not correspond to messages sent or screens viewed.

A missing `*_deleted` activity does not mean the content still exists. When your organization’s retention policy deletes a chat, project, or published artifact, the Activity Feed records no `claude_chat_deleted`, `claude_project_deleted`, or `claude_published_artifact_deleted` activity. An admin’s change to the policy is recorded as a `data_retention_periods` update in `claude_organization_settings_updated`.

A `ccr_session_deleted` activity records the deletion of a session in the cloud. It can take hours or days to arrive after the Compliance API or your retention policy deletes the session’s chat. Its `created_at` is the time of the deletion, so to collect it, query older time windows again and deduplicate on `id`. Sessions that are deleted because a user deleted a scheduled task get no such activity; see [Limits for scheduled tasks](https://platform.claude.com/docs/en/manage-claude/compliance-sessions#limits-for-scheduled-tasks).

Activities such as `claude_organization_settings_updated` record a change that someone saves to a setting. When Anthropic changes a setting’s default, the Activity Feed records no activity. For a setting’s current value, call [Get effective organization settings](https://platform.claude.com/docs/en/manage-claude/compliance-org-data#get-effective-organization-settings).

Activities about a file, project document, or artifact do not include its name or title. As of September 24, 2026, the `filename` and `title` fields on these activities are always `null`, an empty string, or omitted, including on activities recorded before that date. To look up a name or title, pass the activity’s `claude_file_*`, `claude_proj_doc_*`, or `claude_artifact_version_*` ID to the matching metadata endpoint in [Retrieve files and artifacts](https://platform.claude.com/docs/en/manage-claude/compliance-content-data#retrieve-files-and-artifacts), using a Compliance Access Key with the `read:compliance_user_data` scope. You cannot look up a name or title after the file, document, or artifact is deleted, or when the activity has no such ID.

<Note>
  **Build forward-compatible handlers.** Pass through unrecognized `type` and `actor.type` values, and ignore fields your handler does not expect, so your integration keeps working when new activity types ship.
</Note>

## Activities copied to each organization

Sign-ins, sign-outs, and some setting changes are recorded once for your [parent organization](https://platform.claude.com/docs/en/manage-claude/compliance-api#how-the-compliance-api-works). The feed also records a copy for each linked organization that the activity applies to. A [key restricted to one organization](https://platform.claude.com/docs/en/manage-claude/compliance-api-access#set-up-the-compliance-api) reads its organization’s copies.

The feed copies these activity types only:

| Activity | Types | Linked organizations that get a copy |
| ----- | ----- | ----- |
| Sign-in or sign-out | `sso_login_succeeded`, `magic_link_login_succeeded`, `social_login_succeeded`, `user_logged_out` | The member’s organizations |
| Failed sign-in | `sso_login_failed`, `magic_link_login_failed` | The organizations of the member with that email address |
| Security setting change | `org_sso_toggled`, `org_domain_sso_enforcement_updated`, `org_connector_domain_guard_updated`, `org_compliance_api_settings_updated` | Every organization that the setting applies to |

If a setting was changed from one organization’s settings page, that organization has the original activity instead of a copy.

Which key you use decides whether a request returns copies:

* **Key for one organization:** The request returns that organization’s copies.
* **Key for the parent organization:** The request never returns copies, even when it filters by `organization_ids[]`. To read the original activities, leave out that filter.

A copy has its own `id`, and its `organization_id` is the organization it was copied to.

The feed doesn’t backfill copies. Activities from before December 2026 have none.

## Activities that belong to an account

Some activities belong to a member’s account rather than to one organization, so their `organization_id` is `null`. The Activity Feed records them only for members whose email address is on a domain that your [parent organization](https://platform.claude.com/docs/en/manage-claude/compliance-api#how-the-compliance-api-works) has verified. These activities are:

* Sign-ins by email link or social login: `magic_link_login_succeeded`, `social_login_succeeded`
* Sign-outs: `user_logged_out`
* Account deletion: `account_deleted`
* Trusted devices: `trusted_device_enrolled`, `trusted_device_credential_rotated`, `trusted_device_revoked`
* Step-up verification: `step_up_authentication_succeeded`, `step_up_authentication_failed`, `step_up_credential_enrolled`
* Changes to personal settings: `claude_user_settings_updated`

Some `claude_user_settings_updated` activities have an `organization_id`. Those belong to that organization, and this section does not apply to them. SSO sign-in activities (`sso_login_*`) are not on this list.

Until about 17:00 UTC on November 13, 2026, the feed could also record these activities for members on other domains. Those activities stay in the feed.

Only a [key for the parent organization](https://platform.claude.com/docs/en/manage-claude/compliance-api-access#set-up-the-compliance-api) returns these activities. An organization with no parent organization does not receive them. A key for one linked organization returns [copies of sign-ins and sign-outs](https://platform.claude.com/docs/en/manage-claude/compliance-activity-feed#activities-copied-to-each-organization) instead.

To record these activities for members on other domains, verify those domains.

The feed returns placeholders for some details of these activities if they were recorded for a member on a domain you have not verified. The `ip_address` is `0.0.0.0` and the `user_agent` is `UNKNOWN`. In `claude_user_settings_updated`, each `previous_value` and `current_value` is `null`. Verifying the domain restores most of these details.

<Warning>
  If your parent organization requires SSO, a newly verified domain requires it too, for the same products. Everyone with an email address on that domain, member or not, must then sign in with SSO. In that case, anyone who is not set up in your identity provider cannot sign in.
</Warning>

To verify a domain, follow the **Verify your domain(s)** step in [Set up single sign-on (SSO)](https://support.claude.com/en/articles/13132885-set-up-single-sign-on-sso). Each subdomain counts separately: verifying `example.com` does not cover `eu.example.com`. Recording starts when you verify a domain, and the feed does not backfill earlier activity. The feed does not record these activities for members whose domain you cannot verify, such as `gmail.com`.

## Consent activities

The feed returns consent activities (`user_consent_recorded`, `user_consent_revoked`) only when they have an `organization_id`, regardless of when they were recorded.

## Microsoft Purview sensitivity labels (MIP labels)

The Activity Feed shows the sensitivity labels of files that members upload to a chat or project. See [Microsoft Purview sensitivity labels (MIP labels)](https://platform.claude.com/docs/en/manage-claude/compliance-content-data#sensitivity-labels).

## Next steps

<CardGroup cols={2}>
  <Card title="API reference" href="https://platform.claude.com/docs/en/api/compliance/activities/list">
    The full request and response schema for `GET /v1/compliance/activities`, including every supported `activity_types[]` value.
  </Card>

  <Card title="Retrieve and delete chats, files, and projects" href="https://platform.claude.com/docs/en/manage-claude/compliance-content-data">
    Query and delete the underlying content for activities you find in the feed (Compliance Access Key required).
  </Card>

  <Card title="Design your compliance integration" href="https://platform.claude.com/docs/en/manage-claude/compliance-integration-patterns">
    Choose a polling or batch consumption pattern and plan SIEM correlation.
  </Card>

  <Card title="Handle Compliance API errors" href="https://platform.claude.com/docs/en/manage-claude/compliance-errors">
    The full error catalog.
  </Card>
</CardGroup>