---
title: Retrieve and delete chats, files, and projects
url: https://platform.claude.com/docs/en/manage-claude/compliance-content-data
description: Access chat content, file attachments, and projects for claude.ai organizations through the Compliance API.
---

<Note>
  The endpoints on this page are available only to Claude Enterprise organizations. They retrieve and delete claude.ai chats, files, and projects; transcripts of sessions in apps such as Cowork and Claude Code are covered on [Retrieve session transcripts](https://platform.claude.com/docs/en/manage-claude/compliance-sessions). See [Set up the Compliance API](https://platform.claude.com/docs/en/manage-claude/compliance-api-access).
</Note>

<Check>
  **Required scope:** `read:compliance_user_data` on the Compliance Access Key. The delete endpoints also require `delete:compliance_user_data`.

  **Prerequisite:** None for listing chats organization-wide. To filter the chat list to specific users, you need user IDs from [List organization users](https://platform.claude.com/docs/en/manage-claude/compliance-org-data#list-organization-users). The other endpoints on this page take resource IDs directly.
</Check>

The endpoints on this page expose Claude Enterprise chat content, file uploads, projects, and project attachments to compliance reviewers. They support eDiscovery (electronic discovery) exports, data loss prevention (DLP) enforcement, and account-deletion responses. Chat, file, and project content is retained for as long as your organization’s retention policy allows. When a user deletes a chat in claude.ai, its message content, attached files, tool-generated files, and artifacts are deleted with it, except as described in [Content that remains after a delete](https://platform.claude.com/docs/en/manage-claude/compliance-content-data#content-that-remains-after-a-delete). The Compliance API still lists the chat, with `deleted_at` populated and an empty `name`, and returns its messages without their content. Chats that have been hard-deleted (through the Compliance API itself, or after the organization’s retention window expires) are not retrievable.

Both scopes are granted only on Compliance Access Keys (`sk-ant-api01-...`) created in claude.ai; see [Set up the Compliance API](https://platform.claude.com/docs/en/manage-claude/compliance-api-access) to provision one. The `read:compliance_user_data` scope covers retrieval; `delete:compliance_user_data` is required only for the delete endpoints. The chat, file, project, and attachment endpoints are not available to Admin API keys (`sk-ant-admin01-...`); calls authenticated with an Admin API key return [403 Forbidden](https://platform.claude.com/docs/en/manage-claude/compliance-errors#403-forbidden).

Endpoints on this page paginate two ways; see [Paginate results](https://platform.claude.com/docs/en/manage-claude/compliance-activity-feed#paginate-results) for the full reference. Each section notes which scheme applies.

## Retrieve chats and messages

Use [List chats](https://platform.claude.com/docs/en/api/compliance/apps/chats/list) to page through chat metadata, then [Get chat messages](https://platform.claude.com/docs/en/api/compliance/apps/chats/messages/list) to fetch the full message content of one chat.

These endpoints return chats in the unified Claude experience like any other chat: a chat that continues in a session in the cloud comes back as one chat. The work Claude does there appears in each message’s `content` as `tool_use` blocks (the tool’s `name` and `input`) and `tool_result` blocks (its output, matched by `tool_use_id`). A `tool_result` block can also hold [connector text kept in a file](https://platform.claude.com/docs/en/manage-claude/compliance-sessions#connector-text-in-files). For exceptions, see [What chat messages do not return](https://platform.claude.com/docs/en/manage-claude/compliance-content-data#what-chat-messages-do-not-return).

The chat list endpoint defaults to organization-wide scope: leave off `user_ids[]` to include every chat that your key covers. Add `order_by=updated_at` to sort by last update time. This combination is the recommended way to export chats and keep an export current, because one paginated loop picks up new chats, chats with new messages, and chats deleted in claude.ai for every user without enumerating users first. The following request lists chats updated since a given date.

```bash cURL
curl --fail-with-body -sS -G \
  "https://api.anthropic.com/v1/compliance/apps/chats" \
  -H "x-api-key: $ANTHROPIC_COMPLIANCE_ACCESS_KEY" \
  -H "anthropic-version: 2026-10-21" \
  --data-urlencode "order_by=updated_at" \
  --data-urlencode "updated_at.gte=2025-06-01T00:00:00Z" \
  --data-urlencode "limit=100"
```

```json Response
{
  "data": [
    {
      "id": "claude_chat_01H5CWunD7RpVJ5bHa8RCkja",
      "name": "Product Requirements Discussion",
      "created_at": "2026-04-10T08:09:10Z",
      "updated_at": "2026-04-10T09:10:11Z",
      "deleted_at": null,
      "href": "https://claude.ai/chat/abcdef01-2345-6789-abcd-ef0123456789",
      "model": "claude-opus-5-6",
      "organization_uuid": "91012d09-e48b-438e-a489-1bebfd8fa6f9",
      "project_id": null,
      "user": {
        "id": "user_01WxYzAbCdEfGhJkMnPqRsTu",
        "email_address": "user@example.com"
      },
      "tags": {
        "cost_code": "CC-4410"
      }
    }
  ],
  "has_more": true,
  "first_id": "eyJrIjogInVwZGF0ZWRfYXQiLCAidCI6ICIyMDI2LTA0LTEwVDA5OjEwOjExKzAwOjAwIiwgImlkIjogImFiY2RlZjAxLS4uLiJ9",
  "last_id": "eyJrIjogInVwZGF0ZWRfYXQiLCAidCI6ICIyMDI2LTA0LTEwVDA5OjEwOjExKzAwOjAwIiwgImlkIjogImFiY2RlZjAxLS4uLiJ9"
}
```

Results sort ascending by the `order_by` field, oldest first, with ties broken by `id`. Pagination uses the standard `first_id`/`last_id`/`has_more` cursor fields described in [Paginate results](https://platform.claude.com/docs/en/manage-claude/compliance-activity-feed#paginate-results). To walk forward toward newer chats, pass the response’s `last_id` back as `after_id` on the next request.

That forward walk is also how you keep an export current across runs: persist the final page’s `last_id` and resume from it as `after_id` on the next run. Because the list is ordered by `updated_at`, a chat reappears ahead of your saved cursor when it receives a new message, is moved into or out of a project, or is deleted in claude.ai. Each incremental run therefore returns both brand-new chats and older chats that have since changed in one of those ways. Other edits, such as a rename, are not guaranteed to make a chat reappear. Process results idempotently, keyed by chat `id`, to handle those reappearances. A chat that comes back with `deleted_at` populated has no content left to fetch, so treat it as deleted rather than updated.

A few constraints apply to these organization-wide queries. Cursors are opaque and bound to the sort key, so an `after_id` issued under one `order_by` value is rejected with a 400 error under the other. Time-filter bounds must match the sort key too: pair `updated_at.*` bounds with `order_by=updated_at`, and `created_at.*` bounds with the default `order_by=created_at`. Backward pagination with `before_id` is not supported, and the `project_ids[]` filter is not available. See [List chats](https://platform.claude.com/docs/en/api/compliance/apps/chats/list) for the full filter reference.

To scope the list to specific users instead (for example, a legal hold on named custodians), pass 1–10 `user_ids[]` values. Obtain the IDs from [List organization users](https://platform.claude.com/docs/en/manage-claude/compliance-org-data#list-organization-users). User-filtered queries always sort by `created_at` (passing `order_by=updated_at` returns a 400 error) and support both `after_id` and `before_id`. Filtering by `project_ids[]` is only available in this user-filtered form. Combining `user_ids[]` with any `updated_at.*` bound is deprecated and will be rejected with a 400 error after September 22, 2026. To keep a custodian set current by update time, run the organization-wide `order_by=updated_at` walk without `user_ids[]` and select the custodians’ chats from its results. Keep the user-filtered listing for `created_at`-ordered exports.

```bash cURL
curl --fail-with-body -sS -G \
  "https://api.anthropic.com/v1/compliance/apps/chats" \
  -H "x-api-key: $ANTHROPIC_COMPLIANCE_ACCESS_KEY" \
  -H "anthropic-version: 2026-10-21" \
  --data-urlencode "user_ids[]=user_01WxYzAbCdEfGhJkMnPqRsTu" \
  --data-urlencode "created_at.gte=2025-06-01T00:00:00Z" \
  --data-urlencode "limit=100"
```

The list response carries chat metadata only. To pull the actual chat content, attached files, and inline artifacts (structured documents Claude generates inside a chat), follow up with the messages endpoint for each chat ID:

```bash cURL
curl --fail-with-body -sS \
  "https://api.anthropic.com/v1/compliance/apps/chats/claude_chat_01H5CWunD7RpVJ5bHa8RCkja/messages" \
  -H "x-api-key: $ANTHROPIC_COMPLIANCE_ACCESS_KEY" \
  -H "anthropic-version: 2026-10-21"
```

The messages endpoint returns the chat’s metadata plus a `chat_messages` array sorted by `created_at`. When `limit` is omitted, the full message set is returned in one response; pass `limit`, `after_id`, or `before_id` to page through very long chats. The endpoint also accepts `created_at.*` and `updated_at.*` range bounds (`gt`, `gte`, `lt`, `lte`) and an `order` parameter (`asc` or `desc`). See [Get chat messages](https://platform.claude.com/docs/en/api/compliance/apps/chats/messages/list) for the full parameter list. For user messages, `created_at` is when the message was sent; for assistant messages, it is when Claude finished generating the message. Each message carries its text content and, when present, any uploaded files (typically on user messages), any tool-generated files, and any artifacts the assistant produced or updated (typically on assistant messages):

```json Response
{
  "id": "claude_chat_01H5CWunD7RpVJ5bHa8RCkja",
  "name": "Product Requirements Discussion",
  "created_at": "2026-04-10T08:09:10Z",
  "updated_at": "2026-04-10T09:10:11Z",
  "deleted_at": null,
  "href": "https://claude.ai/chat/abcdef01-2345-6789-abcd-ef0123456789",
  "model": "claude-opus-5-6",
  "organization_uuid": "91012d09-e48b-438e-a489-1bebfd8fa6f9",
  "project_id": null,
  "user": {
    "id": "user_01WxYzAbCdEfGhJkMnPqRsTu",
    "email_address": "user@example.com"
  },
  "tags": {
    "cost_code": "CC-4410"
  },
  "chat_messages": [
    {
      "id": "claude_chat_msg_01VnBPkLmtj7YdW5QrXKEA8c",
      "role": "user",
      "created_at": "2026-04-10T08:09:10Z",
      "content": [
        {
          "type": "text",
          "text": "Can you help me draft requirements for our new dashboard feature?"
        }
      ],
      "files": [
        {
          "id": "claude_file_01UaT9wBcDfGhJkLmNpQrSv7",
          "filename": "dashboard_mockup_v1.pdf",
          "mime_type": "application/pdf",
          "size_bytes": 482133,
          "md5": "56367e4d2705cc9c025ad07424e944f0",
          "created_at": "2026-04-10T08:09:10Z"
        }
      ]
    },
    {
      "id": "claude_chat_msg_01M8tFcHwbQ2kY6NpEjRZv4D",
      "role": "assistant",
      "created_at": "2026-04-10T08:09:11Z",
      "content": [
        {
          "type": "text",
          "text": "I'd be happy to help you draft requirements for your dashboard feature..."
        }
      ],
      "generated_files": [
        {
          "id": "claude_gen_file_01TbR8wAcCeFhJkLnPqStUvX",
          "filename": "requirements_summary.csv",
          "mime_type": "text/csv",
          "size_bytes": 2048,
          "md5": "89968669461d95416549937168269d6b"
        },
        {
          "id": "claude_file_01Qm7RzKdTgWnYbVx3HcLpE5",
          "filename": "requirements_tracker.xlsx",
          "mime_type": "application/vnd.openxmlformats-officedocument.spreadsheetml.sheet",
          "size_bytes": 18432,
          "md5": "5ccf4e7dd3bdfa729883d6764631ac60"
        }
      ],
      "artifacts": [
        {
          "id": "claude_artifact_01HqRsTuVwXyZa2BcDeFgH4J",
          "version_id": "claude_artifact_version_01KmNpQrSt3UvWxYz5AbCdEfG",
          "title": "Dashboard Requirements Draft",
          "artifact_type": "text/markdown"
        }
      ]
    }
  ],
  "has_more": false,
  "first_id": "eyJtc2dfdXVpZCI6ICIwZjcwYjA2Ni0uLi4ifQ==",
  "last_id": "eyJtc2dfdXVpZCI6ICJhNGUwYjE3Mi0uLi4ifQ=="
}
```

Each message lists its files and artifacts in three arrays. Any of them can be `null`, although the preceding example omits the `null` ones.

* **`files`:** The files and text attachments (for example, PDFs, images, spreadsheets, documents, and pasted text) the user attached to the message, as claude.ai stored them. On an assistant message, `files` can also include files that Claude gave the user from a session in the cloud.
* **`generated_files`:** Files the assistant created during the conversation through tool use (for example, PDFs, spreadsheets, or slide decks).
* **`artifacts`:** Versioned documents (for example, code or Markdown) the assistant generated or updated in its response. An artifact can be revised across multiple assistant turns in the same chat. Each revision appears as a new `version_id` under the same artifact `id`.

An artifact that Claude creates in a chat can instead be a code artifact (ID prefix `cart_`). Code artifacts are not in `artifacts`. [List code artifacts](https://platform.claude.com/docs/en/api/compliance/apps/code/artifacts/list) returns them, but does not identify the chat that each one came from.

A report from Claude’s Research feature can also be missing from `artifacts`. Its text is in the message’s `content` instead.

To download an entry, pass its `id` (or `version_id` for artifacts) to the content endpoint for its array in [Retrieve files and artifacts](https://platform.claude.com/docs/en/manage-claude/compliance-content-data#retrieve-files-and-artifacts). When you download content or get metadata, treat IDs as opaque strings. Choose the endpoint by where the ID came from, not by how it starts. The prefix matters only when you [delete files that Claude gave a user](https://platform.claude.com/docs/en/manage-claude/compliance-content-data#content-that-remains-after-a-delete).

### Tags on a chat

Users can set tags, such as a cost code, on a chat that isn’t in a project. Tags are available to eligible Claude Enterprise organizations. To find out whether your organization is eligible, see [Track spend by cost code with project tags](https://support.claude.com/en/articles/18251257-track-spend-by-cost-code-with-project-tags) in the Claude Help Center.

[List chats](https://platform.claude.com/docs/en/api/compliance/apps/chats/list) and [Get chat messages](https://platform.claude.com/docs/en/api/compliance/apps/chats/messages/list) return a chat’s tags in a `tags` object. The object maps each tag’s key to the tag’s current value, such as `{"cost_code": "CC-4410"}`.

`tags` is never `null`: a chat with no tags has `{}`. A chat also has `{}` in cases such as these:

* The chat is in a project. `tags` never holds the [project’s tags](https://platform.claude.com/docs/en/manage-claude/compliance-content-data#tags-on-a-project). If the chat moves out of the project, `tags` holds the chat’s own tags again.
* The chat is deleted, so `deleted_at` is set.
* The chat’s organization isn’t eligible for tags.

If the API can’t read a chat’s tags, the request returns a 503 error. Retry the request with backoff, as [500 Internal Server Error](https://platform.claude.com/docs/en/manage-claude/compliance-errors#500-internal-server-error) describes. On List chats, one chat with unreadable tags fails the whole page of results.

A tag change might not change a chat’s `updated_at`, so an export that you keep current by `updated_at` can miss the tag change. To follow tag changes, read the `claude_chat_tags_updated` activity in the [Activity Feed](https://platform.claude.com/docs/en/manage-claude/compliance-activity-feed). This activity has the following limits:

* The activity lists the IDs (ID prefix `tkey_`) of the tag keys that changed, never a tag key’s text or a value. To read a tag key’s text, [get the tag key by its ID](https://platform.claude.com/docs/en/manage-claude/project-tags/rules-and-limits#endpoints) with an Enterprise Admin API key that has the [`read:project_tags` scope](https://platform.claude.com/docs/en/manage-claude/enterprise-admin-api-key-scopes#admin-api-project-tags).
* Moving the chat into or out of a project doesn’t record the activity.

Users can also set tags on a session. See [Tags on a local session](https://platform.claude.com/docs/en/manage-claude/compliance-sessions#tags-on-a-local-session) and [Tags on a remote session](https://platform.claude.com/docs/en/manage-claude/compliance-sessions#tags-on-a-remote-session).

### What chat messages do not return

When a chat continues in a session in the cloud, [Get chat messages](https://platform.claude.com/docs/en/api/compliance/apps/chats/messages/list) does not return everything that occurs in the session:

* **Files that Claude does not give the user:** Some files stay in the session, such as intermediate files that a script writes. They are not in `files` or `generated_files`, and no endpoint downloads them.
* **Subagent tool calls:** When Claude delegates work to a subagent, the chat includes the delegation, its result, and the files and artifacts the subagent creates or sends. The subagent’s other tool calls, including connector and web calls, are in the [remote session transcript](https://platform.claude.com/docs/en/manage-claude/compliance-sessions#retrieve-a-remote-session-transcript), where they are not marked as a subagent’s. Calls inside a skill or another subagent that a subagent runs are not always returned.
* **Network connections:** No endpoint lists the network connections that the session attempts. Network activity is visible only through the tool calls and results that the endpoints return.

## Retrieve files and artifacts

Files and artifacts are downloaded by ID. They aren’t listed independently, except for the artifacts returned by [List code artifacts](https://platform.claude.com/docs/en/api/compliance/apps/code/artifacts/list), such as Claude Docs documents (see the end of this section). All other IDs come from the chat messages endpoint in [Retrieve chats and messages](https://platform.claude.com/docs/en/manage-claude/compliance-content-data#retrieve-chats-and-messages) (the `files`, `generated_files`, and `artifacts` arrays on each message) or, for project-level uploads, from the [project attachments endpoint](https://platform.claude.com/docs/en/manage-claude/compliance-content-data#retrieve-projects-and-attachments).

Choose the endpoint by where the ID came from and the data you need. The two endpoints listed for `generated_files` accept every ID in that array.

| You have | You want | Use this endpoint |
| ----- | ----- | ----- |
| An ID from `files`, or a `project_file` attachment’s ID | The file’s content | [Download file content](https://platform.claude.com/docs/en/api/compliance/apps/chats/files/download) |
| An ID from `files`, or a `project_file` attachment’s ID | The file’s metadata only | [Get file metadata](https://platform.claude.com/docs/en/api/compliance/apps/chats/files/retrieve) |
| An ID from `generated_files` | The file’s content | [Download a Claude-generated file](https://platform.claude.com/docs/en/api/compliance/apps/chats/generated_files/download) |
| An ID from `generated_files` | The file’s metadata only | [Get generated-file metadata](https://platform.claude.com/docs/en/api/compliance/apps/chats/generated_files/retrieve) |
| A `version_id` from `artifacts` | One artifact version’s text | [Download artifact content](https://platform.claude.com/docs/en/api/compliance/apps/artifacts/download) |
| A `version_id` from `artifacts` | The artifact version’s metadata only | [Get artifact metadata](https://platform.claude.com/docs/en/api/compliance/apps/artifacts/retrieve) |
| A `project_doc` attachment’s ID | The document’s plain-text content | [Get project document content](https://platform.claude.com/docs/en/api/compliance/apps/projects/documents/retrieve) |
| A `project_doc` attachment’s ID | The document’s metadata only | [Get project document metadata](https://platform.claude.com/docs/en/api/compliance/apps/projects/documents/metadata) |

The file content endpoint streams the content that claude.ai stored for the file as a chunked binary response. That content is not always identical to the file the user uploaded. Images can be served as a processed copy rather than the uploaded bytes. Some documents attached to chats (for example, Word files, PowerPoint files, and some PDFs) are stored as the text claude.ai extracted from them. For these documents, the endpoint returns the extracted text under the original file name, and the original document is not available through the Compliance API. The `size_bytes` and `md5` fields describe the stored content rather than the uploaded file. The file name and `mime_type` can still name the uploaded document’s format. Identify a file’s format from the returned bytes, not from its name or declared type.

The response carries these headers:

* `Content-Disposition: attachment; filename*=utf-8''<percent-encoded filename>` carries the file name in RFC 5987 extended form. The extended form is used for every file name, not only non-ASCII ones.
* `Content-Type` carries the MIME type recorded for the stored content, which for a document stored as extracted text can still name the original document format.
* `Content-MD5` carries the MD5 digest of the served bytes, base64-encoded as specified in RFC 1864.
* `Transfer-Encoding: chunked` is always set.

This example downloads a file listed in `files`. For an ID from `generated_files`, replace `files` in the path with `generated-files`.

```bash cURL
curl --fail-with-body -sS \
  "https://api.anthropic.com/v1/compliance/apps/chats/files/claude_file_01UaT9wBcDfGhJkLmNpQrSv7/content" \
  -H "x-api-key: $ANTHROPIC_COMPLIANCE_ACCESS_KEY" \
  -H "anthropic-version: 2026-10-21" \
  --output "dashboard_mockup_v1.pdf"
```

In curl, the `--remote-header-name` (`-J`) option, which normally saves a download under the `Content-Disposition` file name, does not read the `filename*` form, so name the saved file yourself with `--output`. In a script, take the name from the file’s `filename` field in the chat messages or [Get file metadata](https://platform.claude.com/docs/en/api/compliance/apps/chats/files/retrieve) response, or decode `filename*`. Either way, treat it as untrusted before using it as an output path:

* Keep only the base name.
* Allow only characters that are safe on your filesystem.
* Refuse names that begin with `-` or `.`.

Unlike the file content endpoint, the artifact content endpoint returns a JSON object. Pass the `version_id` from one of the entries in an assistant message’s `artifacts` array, not the artifact’s stable `id`; each new version of an artifact has its own `version_id`. The response’s `content` field holds exactly that version’s text, and its `title` and `artifact_type` fields describe the artifact. [Get artifact metadata](https://platform.claude.com/docs/en/api/compliance/apps/artifacts/retrieve) computes `size_bytes` and `md5` over the UTF-8 encoding of that text, so compare them with the `content` value rather than the whole response body.

Claude Docs documents are listed separately, by [List code artifacts](https://platform.claude.com/docs/en/api/compliance/apps/code/artifacts/list), with `artifact_type` set to `claude_docs`. A document’s `versions` list is empty and its `published_version_id` is `null`. To download a document’s current text, call `GET /v1/compliance/apps/code/artifacts/{artifact_id}/content?multi_file_format=zip`. It returns a ZIP archive with one Word (.docx) file for each tab that holds text. Comments, uploaded files, and edit history aren’t included. Downloading Claude Docs through the Compliance API is in beta.

### Microsoft Purview sensitivity labels (MIP labels)

These places in the Compliance API can return the sensitivity labels that a file had at upload:

* [Get file metadata](https://platform.claude.com/docs/en/api/compliance/apps/chats/files/retrieve), for files in chats
* The `files` entries of [Get chat messages](https://platform.claude.com/docs/en/api/compliance/apps/chats/messages/list)
* `claude_file_uploaded`, `claude_project_file_uploaded`, and `claude_project_document_uploaded` activities in the [Activity Feed](https://platform.claude.com/docs/en/manage-claude/compliance-activity-feed)

Organizations use Microsoft Purview Information Protection to classify files with [sensitivity labels](https://learn.microsoft.com/purview/sensitivity-labels) (MIP labels), such as Confidential. The Compliance API shows the sensitivity labels of Word, Excel, PowerPoint, and PDF files that members upload to a chat or project. Anthropic reads them from the file, so Microsoft Purview needs no setup.

Labels are in beta for Claude Enterprise organizations, with nothing to turn on. Some organizations, such as those on a HIPAA-ready Enterprise plan or with zero data retention, don’t get them.

Some content that reaches Claude only as text has no labels in these places. Examples include:

* Text from [Claude connectors](https://claude.com/docs/connectors/getting-started)
* Word and PowerPoint files in a project on claude.ai
* Word and PowerPoint files in a chat with [code execution](https://support.claude.com/en/articles/12111783-create-and-edit-files-with-claude) off

Each place can have this field:

```json
{
  "purview_sensitivity_labels": {
    "type": "found",
    "labels": [
      {
        "label_id": "1e5447a7-0548-4856-b1af-4c253c3ad016",
        "entra_tenant_id": "f44a5b26-9898-45b5-9cf1-e62a1a758d3c",
        "set_at": "2026-09-30T14:02:11Z",
        "has_protection": false
      }
    ]
  }
}
```

The `type` field says whether Anthropic read the labels:

| `type` | What it means |
| ----- | ----- |
| `found` | `labels` lists up to 16 labels that Anthropic found. The list can be empty or incomplete. |
| `unreadable` | Anthropic couldn’t read a label, for example from a damaged, password-protected, or older-format Office file. |
| `not_applicable` | Anthropic doesn’t read labels from this kind of file, such as an image. |
| `not_checked` | Anthropic didn’t read the labels, as with files over 30 MiB, or the read didn’t finish. |
| No field, or `null` | Anthropic recorded no answer. Causes include an organization that doesn’t get labels, an upload from before labels were on, and some ways of adding a file. |

Treat a `type` that isn’t in this table as `not_checked`.

In file metadata and chat messages, `purview_sensitivity_labels` is always absent or `null` for project files. A file without the field can still have a label, and the Activity Feed might show it.

Each entry in `labels` has `label_id`, the label’s GUID. The other fields can be `null` or absent. Anyone who can edit the file can change or remove these values before upload. For field descriptions, see [Get file metadata](https://platform.claude.com/docs/en/api/compliance/apps/chats/files/retrieve).

An entry in `labels` can include `label_name`, the label name stored in the file. File metadata and chat messages can return it, but the Activity Feed doesn’t. Files uploaded before December 9, 2026, have no `label_name`, and some newer files don’t store one.

`label_name` can differ from the label’s display name in Microsoft Purview. To map each `label_id` to its display name, [list your labels in Microsoft Purview](https://learn.microsoft.com/purview/create-sensitivity-labels).

To allow or deny uploads by label, see [label checks in Inference hooks](https://platform.claude.com/docs/en/manage-claude/inference-hooks-configuration#check-labels-only).

## Retrieve projects and attachments

Projects bundle related chats together with custom instructions, knowledge base content, and attached files or text documents. The Compliance API exposes project metadata, project details, and the list of attachments belonging to a project.

* [List projects](https://platform.claude.com/docs/en/api/compliance/apps/projects/list)
* [Get project details](https://platform.claude.com/docs/en/api/compliance/apps/projects/retrieve)
* [List project attachments](https://platform.claude.com/docs/en/api/compliance/apps/projects/attachments/list)
* [Get project document content](https://platform.claude.com/docs/en/api/compliance/apps/projects/documents/retrieve)

The same endpoints also return projects in the new projects experience, in which Claude runs the work in [remote sessions](https://platform.claude.com/docs/en/manage-claude/compliance-sessions#retrieve-remote-sessions). See [The new projects experience](https://platform.claude.com/docs/en/manage-claude/compliance-content-data#the-new-projects-experience) for how they differ.

Project results are sorted by creation date ascending. Attachment results are sorted by `created_at` ascending, with ties broken by `id`. Project list and attachment list responses paginate with an opaque `next_page` page token instead of the `first_id`/`last_id` cursors used by chats and the Activity Feed. Pass the token back as the `page` query parameter on the next request. A page of either list can hold fewer entries than `limit`, or none, even when `has_more` is `true`. Keep paginating until `has_more` is `false`. For a project in the new projects experience, attachment results are sorted by file path instead of `created_at`.

### Tags on a project

[Get project details](https://platform.claude.com/docs/en/api/compliance/apps/projects/retrieve) returns the project’s tags in a `tags` object. [List projects](https://platform.claude.com/docs/en/api/compliance/apps/projects/list) doesn’t return tags.

A project’s `tags` object works like a [chat’s `tags` object](https://platform.claude.com/docs/en/manage-claude/compliance-content-data#tags-on-a-chat). The object is never `null`. It’s `{}` in cases such as a deleted project or an organization that isn’t eligible for tags. The request returns a 503 error if the API can’t read the tags. A tag change might not change `updated_at`.

To follow tag changes, read the `claude_project_tags_updated` activity in the [Activity Feed](https://platform.claude.com/docs/en/manage-claude/compliance-activity-feed). The activity lists the IDs of the tag keys that changed, never a tag key’s text or a value. To read a tag key’s text, see [Tags on a chat](https://platform.claude.com/docs/en/manage-claude/compliance-content-data#tags-on-a-chat).

### Project files versus project documents

A project attachment has one of two shapes. The `type` field on each entry says which one.

| `type` | What it holds | ID prefix | Content endpoint |
| ----- | ----- | ----- | ----- |
| `project_file` | A file upload, such as a PDF, image, or spreadsheet | `claude_file_`, or `claude_proj_file_` in the new projects experience | [Download file content](https://platform.claude.com/docs/en/api/compliance/apps/chats/files/download) |
| `project_doc` | A plain-text document (always `text/plain`). This includes a document, such as a Word file, that claude.ai converts to text when it is added to a project. | `claude_proj_doc_` | [Get project document content](https://platform.claude.com/docs/en/api/compliance/apps/projects/documents/retrieve) |

A consumer that walks the attachment list must branch on `type` and call the matching content endpoint for each entry. The following request lists one page of attachments; paginate by passing `next_page` back as the `page` parameter until `has_more` is `false`.

```bash cURL
curl --fail-with-body -sS -G \
  "https://api.anthropic.com/v1/compliance/apps/projects/claude_proj_01KGp4eZNug9ri4kE35RSppq/attachments" \
  -H "x-api-key: $ANTHROPIC_COMPLIANCE_ACCESS_KEY" \
  -H "anthropic-version: 2026-10-21"
```

```json Response
{
  "data": [
    {
      "id": "claude_file_01UaT9wBcDfGhJkLmNpQrSv7",
      "created_at": "2026-04-10T08:09:10Z",
      "filename": "dashboard_mockup_v1.pdf",
      "mime_type": "application/pdf",
      "size_bytes": 482133,
      "md5": "56367e4d2705cc9c025ad07424e944f0",
      "type": "project_file"
    },
    {
      "id": "claude_proj_doc_01YnT8sBcWvUtXzQpMkRfDgH",
      "created_at": "2026-04-10T08:09:11Z",
      "filename": "requirements.md",
      "mime_type": "text/plain",
      "type": "project_doc"
    }
  ],
  "has_more": false,
  "next_page": null
}
```

### The new projects experience

In the new projects experience, a project is one ongoing conversation in which Claude coordinates related work and starts a thread for each task. See [Let Claude coordinate ongoing work with Projects](https://code.claude.com/docs/en/claude-projects). A classic project bundles chats.

The project endpoints return both kinds in one list and with the same fields. `is_coordinated` says which kind a project is: `true` for a project in the new projects experience, `false` for a classic project.

A project in the new projects experience differs from a classic project as follows:

* **IDs:** Its ID starts with `chan_` instead of `claude_proj_`. Treat project IDs as opaque strings, and read `is_coordinated`, not the prefix, to tell the kinds apart. Every endpoint on this page that reads a project by ID accepts both forms.
* **Conversations:** It holds remote sessions instead of chats. Its `chats_count` counts those sessions, up to 5,000. To retrieve them, see [List a project’s sessions](https://platform.claude.com/docs/en/manage-claude/compliance-sessions#list-a-projects-sessions).
* **Files:** Each save of a file gives it a new ID, and the previous ID then returns 404. That 404 does not mean the file is gone. To get the current ID, call [List project attachments](https://platform.claude.com/docs/en/api/compliance/apps/projects/attachments/list) again.
* **Deleted projects:** When a user deletes a project in the new projects experience, the API stops returning the project and its files, and its sessions are deleted with it. See [Retention and deletion](https://platform.claude.com/docs/en/manage-claude/compliance-sessions#retention-and-deletion). A classic project that a user deletes stays listed, with `deleted_at` set.
* **Delete requests:** See [Delete a project or file in the new projects experience](https://platform.claude.com/docs/en/manage-claude/compliance-content-data#delete-a-project-or-file-in-the-new-projects-experience).

## Delete content

<Warning>
  Every successful delete is permanent. There is no recovery window. A delete does not always remove all related content. See [Content that remains after a delete](https://platform.claude.com/docs/en/manage-claude/compliance-content-data#content-that-remains-after-a-delete).
</Warning>

The Compliance API has delete endpoints for chats, files, project documents, and entire projects. A chat deleted with Delete chat cannot be restored, and it stops appearing in list responses afterward.

* [Delete chat](https://platform.claude.com/docs/en/api/compliance/apps/chats/delete): also deletes the chat’s messages and any files attached to those messages.
* [Delete file](https://platform.claude.com/docs/en/api/compliance/apps/chats/files/delete): handles both chat files and project files.
* [Delete project document](https://platform.claude.com/docs/en/api/compliance/apps/projects/documents/delete): deletes a single project document by ID.
* [Delete project](https://platform.claude.com/docs/en/api/compliance/apps/projects/delete): for a classic project, see [Detach chats before deleting a project](https://platform.claude.com/docs/en/manage-claude/compliance-content-data#detach-chats-before-deleting-a-project). For a project in the new projects experience, see [Delete a project or file in the new projects experience](https://platform.claude.com/docs/en/manage-claude/compliance-content-data#delete-a-project-or-file-in-the-new-projects-experience).

For a chat in the unified Claude experience, [Delete chat](https://platform.claude.com/docs/en/api/compliance/apps/chats/delete) also deletes the sessions in the cloud that were started for the chat. It does not delete sessions that those sessions started.

All four endpoints require the `delete:compliance_user_data` scope, which is granted separately from the read scope when the Compliance Access Key is created.

The following request deletes one chat. The same pattern applies to the other delete endpoints; only the URL changes.

```bash cURL
# WARNING: This operation PERMANENTLY deletes the chat, all of its messages,
# and any attached files. Deletion cannot be undone. It requires the
# `delete:compliance_user_data` scope, which is granted separately
# from `read:compliance_user_data` when the Compliance Access Key is created.
# Ensure you have explicit authorization before running this.

curl --fail-with-body -sS -X DELETE \
  "https://api.anthropic.com/v1/compliance/apps/chats/claude_chat_01H5CWunD7RpVJ5bHa8RCkja" \
  -H "x-api-key: $ANTHROPIC_COMPLIANCE_ACCESS_KEY" \
  -H "anthropic-version: 2026-10-21"
```

```json Response
{
  "id": "claude_chat_01H5CWunD7RpVJ5bHa8RCkja",
  "type": "claude_chat_deleted"
}
```

Each successful delete returns a small confirmation envelope with an `id` and a `type` discriminator. The chat endpoint returns `claude_chat_deleted`; check the `type` field before treating the delete as confirmed. See the response schema on each delete endpoint’s [API reference](https://platform.claude.com/docs/en/api/compliance/apps) page for the exact `type` value the other endpoints return.

### Content that remains after a delete

Some content can remain after a delete:

* **Files that Claude gives a user:** In the unified Claude experience, almost all files that Claude gives a user are deleted with the chat, unless another chat or project in your organization uses them. Files that Claude gave before October 8, 2026, can remain, no matter how the chat is deleted.
* **Code artifacts:** Deleting a chat does not delete the code artifacts that Claude created in it or the ones that a user created by sharing content from it. Delete them with [Delete code artifact](https://platform.claude.com/docs/en/api/compliance/apps/code/artifacts/delete).
* **File copies in the cloud:** [Delete file](https://platform.claude.com/docs/en/api/compliance/apps/chats/files/delete) does not delete a copy of the file in a chat’s session in the cloud. Deleting the chat deletes the sessions that were started for it, but not sessions that those sessions started.
* **File copies for code execution:** For a file uploaded to a chat with code execution on, [Delete file](https://platform.claude.com/docs/en/api/compliance/apps/chats/files/delete) does not delete the copy that the chat keeps for running code. To delete that copy, delete each chat that uses the file.
* **Scheduled tasks:** [Delete project](https://platform.claude.com/docs/en/api/compliance/apps/projects/delete) does not delete the Cowork scheduled tasks in a classic project, and no Compliance API endpoint deletes them. The user who owns a task can delete it in claude.ai.
* **Projects in the new projects experience:** Deleting one of these projects or its files can leave some content. See [Content the delete can leave](https://platform.claude.com/docs/en/manage-claude/compliance-content-data#content-the-delete-can-leave).

After a chat is deleted, no endpoint lists the remaining files by chat. To delete files that Claude gave a user:

1. Before the chat is deleted, call [Get chat messages](https://platform.claude.com/docs/en/api/compliance/apps/chats/messages/list) and collect each `claude_file_` ID in `generated_files`, and in `files` on assistant messages. The endpoint does not return these IDs after the chat is deleted, and it might not list every file that remains.
2. Before or after the chat is deleted, pass each ID to [Delete file](https://platform.claude.com/docs/en/api/compliance/apps/chats/files/delete). It deletes the file even if another chat or project uses it. It returns 404 for a file that is already deleted.

### Detach chats before deleting a project

A classic project cannot be deleted while any chats remain attached to it. The API returns 409 with this body:

```json
{
  "error": {
    "type": "invalid_request_error",
    "message": "The \"claude_proj_01KGp4eZNug9ri4kE35RSppq\" project cannot be deleted as it has chats attached to it. Delete or detach all chats, and try deleting the project again."
  }
}
```

To resolve, list the project’s chats with `GET /v1/compliance/apps/chats?user_ids[]={user_id}&project_ids[]={project_id}` (the `project_ids[]` filter requires at least one `user_ids[]` value; enumerate IDs through [List organization users](https://platform.claude.com/docs/en/manage-claude/compliance-org-data#list-organization-users)), delete each one with `DELETE /v1/compliance/apps/chats/{claude_chat_id}` (or move it out of the project from claude.ai), and then retry the project delete.

### Delete a project or file in the new projects experience

These endpoints delete a project in the new projects experience or one of its attachments:

* [Delete project](https://platform.claude.com/docs/en/api/compliance/apps/projects/delete) deletes a project together with its remote sessions, its attachments, and the memory that Claude keeps for it. A session that is running stops.
* [Delete file](https://platform.claude.com/docs/en/api/compliance/apps/chats/files/delete) deletes one of the project’s attachments, given the file’s current ID. Export the file first if you must keep it.

Once either call succeeds, the Compliance API no longer returns what it deleted. The stored content is then erased. For what can remain, see [Content the delete can leave](https://platform.claude.com/docs/en/manage-claude/compliance-content-data#content-the-delete-can-leave).

To delete a project:

<Steps>
  <Step title="Export what you must keep">
    Export from these sources:

    * The [project’s sessions](https://platform.claude.com/docs/en/manage-claude/compliance-sessions#list-a-projects-sessions). The session list can leave out some older sessions, and the delete can still remove them.
    * The [project’s attachments](https://platform.claude.com/docs/en/manage-claude/compliance-content-data#retrieve-projects-and-attachments).
    * The chats of the project’s owner. To find them, call [List chats](https://platform.claude.com/docs/en/api/compliance/apps/chats/list) with the owner’s ID in `user_ids[]` and no `project_ids[]`. See [Chats the delete can affect](https://platform.claude.com/docs/en/manage-claude/compliance-content-data#chats-the-delete-can-affect).
  </Step>

  <Step title="Delete the project">
    Call Delete project. If the call fails, see the section for its response:

    * **403:** [Delete refused by organization settings](https://platform.claude.com/docs/en/manage-claude/compliance-errors#delete-refused-by-organization-settings)
    * **409:** [Sessions that block the delete](https://platform.claude.com/docs/en/manage-claude/compliance-content-data#sessions-that-block-the-delete)
    * **Timeout, 429, or 5xx:** [Partial deletes and retries](https://platform.claude.com/docs/en/manage-claude/compliance-content-data#partial-deletes-and-retries)
  </Step>

  <Step title="Confirm the delete">
    A 200 from the delete means the project is gone. If your last delete call didn’t return 200, call [Get project details](https://platform.claude.com/docs/en/api/compliance/apps/projects/retrieve). Use a key that has the read scope and covers the project’s organization.

    | Get project details returns | Meaning |
    | ----- | ----- |
    | The project | The project is not deleted yet. |
    | 404, if a read such as [List projects](https://platform.claude.com/docs/en/api/compliance/apps/projects/list) returned the project just before the delete | The project is usually gone. |
    | 403 or any other 404 | The response doesn’t show whether the project is gone. |
  </Step>
</Steps>

#### Chats the delete can affect

Delete project can affect two kinds of chats. They can be in any project or none, and the delete response does not name them.

* **Chats of an upgraded classic project:** These chats can continue in sessions in the cloud. [Upgrading a classic project](https://code.claude.com/docs/en/claude-projects#members-keep-classic-projects) moves most of the owner’s sessions in it to the new project. Delete project can delete some of those sessions.

  A chat whose session is deleted stays, and [Get chat messages](https://platform.claude.com/docs/en/api/compliance/apps/chats/messages/list) still returns its messages. It can stop taking new messages and lose [content that only its session held](https://platform.claude.com/docs/en/manage-claude/compliance-content-data#what-chat-messages-do-not-return). To delete it, use [Delete chat](https://platform.claude.com/docs/en/api/compliance/apps/chats/delete).

* **Chats opened from a Cowork session:** If the project’s owner opened a chat from a Cowork session that the delete removes, the chat can stop taking messages. Don’t rely on such a chat remaining after the call.

#### Content the delete can leave

Delete project can leave the following content:

* **Remote sessions:** Some of the project’s remote sessions can remain.
* **Sessions from before an upgrade:** Sessions from before [an upgrade from a classic project](https://code.claude.com/docs/en/claude-projects#members-keep-classic-projects) can remain. Until the delete, the API lists these sessions under the new project.
* **Scheduled tasks:** The delete ends some of the project’s scheduled tasks, and others can keep running. The user who owns a task can delete it in claude.ai.
* **Published artifacts and local files:** Artifacts that the sessions published remain. So do files that the sessions left on users’ computers or on self-hosted runners.
* **Uploads:** When a user attaches a file to a message in a project, the project holds its own copy. Deleting the project or that copy can leave the file that the user uploaded.
* **Chats:** Some chats can remain. See [Chats the delete can affect](https://platform.claude.com/docs/en/manage-claude/compliance-content-data#chats-the-delete-can-affect).

#### Partial deletes and retries

Deleting a project with many sessions can take several calls. A 503 with no error code or a 429 can come after some of its sessions are deleted. Those sessions stay deleted.

After a call that doesn’t return 200, use the first row that matches:

| Result | What to do |
| ----- | ----- |
| `x-should-retry: false` header | Don’t repeat the call. |
| A timeout or a 5xx response | Repeat the call with backoff. |
| 429 | Wait at least `retry-after` seconds, then repeat the call. Back off if the 429 repeats. |

#### Sessions that block the delete

Delete project returns 409 Conflict and deletes nothing when the project has a session that blocks the delete. One example is the session of a thread connected to the owner’s computer. A project with more than 5,000 sessions can also be refused this way. See [Project has sessions this API cannot delete](https://platform.claude.com/docs/en/manage-claude/compliance-errors#project-has-sessions-this-api-cannot-delete).

## Next steps

<CardGroup cols={2}>
  <Card title="API reference" href="https://platform.claude.com/docs/en/api/compliance/apps">
    The full request and response schema for every chat, file, project, and artifact endpoint.
  </Card>

  <Card title="Retrieve session transcripts" href="https://platform.claude.com/docs/en/manage-claude/compliance-sessions">
    List the sessions your users run in Claude apps and agents, such as Cowork and Claude Code, and retrieve their transcripts.
  </Card>

  <Card title="List organizations, users, roles, groups, and settings" href="https://platform.claude.com/docs/en/manage-claude/compliance-org-data">
    Enumerate the people and teams associated with the chats and projects on this page.
  </Card>
</CardGroup>