---
title: Retrieve session transcripts
url: https://platform.claude.com/docs/en/manage-claude/compliance-sessions
description: List the sessions your users run in Claude apps and agents, such as Claude Cowork and Claude Code, and retrieve their transcripts through the Compliance API.
---

<Note>
  The endpoints on this page are available only to Claude Enterprise organizations, and coverage of some products is in beta. See [Endpoint families and coverage](https://platform.claude.com/docs/en/manage-claude/compliance-sessions#endpoint-families-and-coverage).
</Note>

<Check>
  **Required scope:** `read:compliance_user_data` on the Compliance Access Key. The [chat, file, and project endpoints](https://platform.claude.com/docs/en/manage-claude/compliance-content-data) use the same key and scope, so you need no new key, scope, setting, or client update. See [Set up the Compliance API](https://platform.claude.com/docs/en/manage-claude/compliance-api-access).

  **Prerequisite:** None for listing sessions organization-wide. To filter the remote session list (sessions in the cloud) to specific users, you need user IDs from [List organization users](https://platform.claude.com/docs/en/manage-claude/compliance-org-data#list-organization-users); the local session list has no user filter.
</Check>

The endpoints on this page expose session transcripts from your Claude Enterprise organizations to compliance reviewers. The transcripts cover the sessions your users run in Claude apps and agents (Cowork, Claude Code, Claude Science, Claude for Microsoft 365, the Claude add-ins for Google Docs, Google Sheets, and Google Slides, Claude in Chrome, Claude Tag, and the new projects experience). Each session is a single conversation with Claude; its transcript is the sequence of user prompts, assistant responses, and tool calls and results in that conversation. The endpoints support eDiscovery (electronic discovery) exports and data loss prevention (DLP) enforcement.

## Endpoint families and coverage

The Compliance API groups sessions into two endpoint families:

* **Local session endpoints** return sessions that run on users’ machines.
* **Remote session endpoints** return sessions that run in the cloud in Anthropic-managed environments. They also return Claude Tag sessions that run on a self-hosted runner pool and sessions in the new projects experience, wherever they run.

Both families are read-only. Neither is available to Admin API keys (`sk-ant-admin01-...`): a call authenticated with one returns [403 Forbidden](https://platform.claude.com/docs/en/manage-claude/compliance-errors#403-forbidden).

The following table maps each product, and where it runs, to the endpoint family that returns its sessions and the `product_surface` value that identifies them in responses.

| Product and where it runs | Endpoint family | `product_surface` |
| ----- | ----- | ----- |
| Cowork in Claude Desktop, running on the user’s machine | Local session endpoints (`/v1/compliance/apps/sessions/local`) | `cowork` |
| Claude Code in the terminal, in Claude Desktop, or in an IDE extension, running on the user’s machine | Local session endpoints | `claude_code` |
| Claude Science desktop app, running on the user’s machine | Local session endpoints | `claude_science` |
| Claude for Microsoft 365 (the Claude add-ins for Excel, PowerPoint, Word, and Outlook), running in the Microsoft 365 desktop or web apps | Local session endpoints | `office_agents/excel`, `office_agents/powerpoint`, `office_agents/word`, or `office_agents/outlook` |
| The Claude add-ins for Google Docs, Google Sheets, and Google Slides, running in those Google apps | Local session endpoints | `office_agents/google_docs`, `office_agents/google_sheets`, or `office_agents/google_slides` |
| Claude in Chrome’s [classic side panel and scheduled shortcuts](https://platform.claude.com/docs/en/manage-claude/compliance-sessions#claude-in-chrome-conversations), running on the user’s machine | Local session endpoints | `claude_in_chrome` |
| Cowork sessions running in the cloud in Anthropic-managed environments, including sessions started on claude.ai web or mobile and cloud runs of Cowork scheduled tasks | Remote session endpoints (`/v1/compliance/apps/sessions/remote`) | `cowork_remote` |
| [Claude Tag](https://claude.com/docs/claude-tag/overview) sessions started in Slack, running in the cloud in Anthropic-managed environments or on a self-hosted runner pool | Remote session endpoints | `claude_tag` |
| Sessions in the [new projects experience](https://platform.claude.com/docs/en/manage-claude/compliance-content-data#the-new-projects-experience) (a project’s conversation and its threads) | Remote session endpoints | `claude_projects` |

A Claude in Chrome conversation can be a local session, a remote session, or a chat. See [Claude in Chrome conversations](https://platform.claude.com/docs/en/manage-claude/compliance-sessions#claude-in-chrome-conversations).

Coverage is stable for Cowork sessions (local and remote), Claude Code sessions, and Claude for Microsoft 365 sessions. It is in beta for every other product in the table.

`office_agents` alone does not say which app the session came from, and it can come from Claude for Microsoft 365 or the Google add-ins. See the `product_surface` description under [Sessions on users’ machines](https://platform.claude.com/docs/en/manage-claude/compliance-sessions#retrieve-local-sessions).

Capture of local sessions is tied to the Compliance API being enabled for your organization and applies while users are signed in with their Claude Enterprise account. The session endpoints do not return the following:

* Claude Code sessions authenticated with a Claude Console Developer API key, or run through a third-party cloud platform such as Amazon Bedrock, Claude Models on Google Cloud (Google managed), or Microsoft Foundry.
* [Claude Code cloud sessions](https://code.claude.com/docs/en/claude-code-on-the-web) (including [Claude Code cloud scheduled tasks](https://code.claude.com/docs/en/routines)), which run on cloud infrastructure instead of the user’s machine. These cloud sessions are not remote sessions, even though both run in the cloud, unless they belong to a project in the [new projects experience](https://platform.claude.com/docs/en/manage-claude/compliance-content-data#the-new-projects-experience). The remote session endpoints return sessions from Cowork, Claude Tag, [Claude Duet](https://platform.claude.com/docs/en/manage-claude/compliance-sessions#claude-duet-sessions), and the new projects experience only.
* Local sessions from products other than Cowork and Claude Code in organizations with [HIPAA readiness](https://platform.claude.com/docs/en/manage-claude/api-and-data-retention#hipaa-readiness) enabled. In those organizations, the local session endpoints return Cowork and Claude Code sessions only, and captured session content is stored for 30 days.
* Local sessions for which [zero data retention (ZDR)](https://platform.claude.com/docs/en/manage-claude/api-and-data-retention#zero-data-retention-zdr-scope) is in effect. These sessions are excluded from list results, and the retrieve and messages endpoints return 404 for them.

Anthropic recommends the Compliance API for retrieving session content. The following table compares [local sessions](https://platform.claude.com/docs/en/manage-claude/compliance-sessions#retrieve-local-sessions) and [remote sessions](https://platform.claude.com/docs/en/manage-claude/compliance-sessions#retrieve-remote-sessions) with the OpenTelemetry-based alternatives available for Cowork and Claude Code, [Cowork’s OpenTelemetry logging](https://support.claude.com/en/articles/14477985-monitor-claude-cowork-activity-with-opentelemetry) and [Claude Code monitoring](https://code.claude.com/docs/en/monitoring-usage).

|  | Local sessions (on users’ machines) | Remote sessions (in the cloud) | OpenTelemetry logging |
| ----- | ----- | ----- | ----- |
| Delivery | Pull: query and export over HTTPS | Pull: query and export over HTTPS | Push: streamed to your OTLP collector |
| Setup | Works with your existing Compliance Access Key | Works with your existing Compliance Access Key | Admin configures an OTLP endpoint and content-capture settings |
| Infrastructure | Anthropic-hosted | Anthropic-hosted | You run the collector and storage |
| ID prefix | `clls_` | `cse_` | N/A |
| `product_surface` values | `cowork`, `claude_code`, `claude_science`, `claude_in_chrome`, and values starting with `office_agents` | `cowork_remote`, `claude_tag`, `claude_projects` | N/A |
| Retention | 6 years by default, or your organization’s custom conversation retention period when a finite one is set; 30 days in organizations with HIPAA readiness enabled; held by Anthropic | No default period; see [Retention and deletion](https://platform.claude.com/docs/en/manage-claude/compliance-sessions#retention-and-deletion); held by Anthropic | Your infrastructure, your policies |
| User prompts and assistant responses | Yes | Yes | Yes, subject to content-capture settings |
| Tool inputs | Truncated to 10,000 bytes for each input by default; up to about 1 MiB on request | Truncated to 10,000 bytes for each input by default; up to about 1 MiB on request | Truncated summaries |
| Tool result content | Each text entry truncated to 10,000 bytes by default; up to about 1 MiB on request | Each text entry truncated to 10,000 bytes by default; up to about 1 MiB on request | Metadata such as size and success; Claude Code can also capture content with an optional, size-capped setting |
| File contents | Yes, through transcript tool calls (text only; other content appears as a placeholder) | Yes, through transcript tool calls (text only; other content is omitted) | File paths; Claude Code can also capture contents with an optional, size-capped setting |
| Host and device metadata (terminal type, workspace paths) | No | No | Yes |
| Token usage and cost | No; available through the [Claude Enterprise Analytics API](https://platform.claude.com/docs/en/manage-claude/analytics-api#get-access-to-the-claude-enterprise-analytics-api) | No; available through the [Claude Enterprise Analytics API](https://platform.claude.com/docs/en/manage-claude/analytics-api#get-access-to-the-claude-enterprise-analytics-api) | Yes |

## Sessions on users’ machines (local sessions)

Local sessions run on users’ machines while they are signed in with their Claude Enterprise account, in the following products:

* Cowork in Claude Desktop
* Claude Code (in the terminal, in Claude Desktop, or in an IDE extension)
* The Claude Science desktop app
* Claude for Microsoft 365 (in Excel, PowerPoint, Word, and Outlook)
* The Claude add-ins for Google Docs, Google Sheets, and Google Slides
* The Claude in Chrome browser extension, for its [classic side panel and scheduled shortcuts](https://platform.claude.com/docs/en/manage-claude/compliance-sessions#claude-in-chrome-conversations)

The Compliance API exposes local sessions through three endpoints: `GET /v1/compliance/apps/sessions/local` lists session metadata, `GET /v1/compliance/apps/sessions/local/{session_id}` retrieves one session’s metadata, and `GET /v1/compliance/apps/sessions/local/{session_id}/messages` returns one session’s transcript. All three require the `read:compliance_user_data` scope and count only against the shared Compliance API rate limit; they are not subject to the second request budget that applies to the remote session endpoints. See [429 Too Many Requests](https://platform.claude.com/docs/en/manage-claude/compliance-errors#429-too-many-requests). If local sessions are not available to your parent organization, all three endpoints return 404 with the message `Local sessions are not available.` (see [Local session not found](https://platform.claude.com/docs/en/manage-claude/compliance-errors#local-session-not-found)); while session listings or captured content are temporarily unavailable, they return 503 (see [Local sessions temporarily unavailable](https://platform.claude.com/docs/en/manage-claude/compliance-errors#local-sessions-temporarily-unavailable)).

For local sessions, Anthropic records each conversation server-side as its requests reach the Claude API; nothing is installed on the device, and nothing is collected beyond the requests the client already sends to the Claude API. Local session transcripts show what Claude was asked to do and what it returned, not what occurred on the device. File and network activity is visible only through the tool calls and tool results in the transcript, so activity that never reaches the API (for example, local files the session never sent) is not captured.

In organizations that use [customer-managed encryption keys](https://platform.claude.com/docs/en/manage-claude/cmek), local session transcripts are encrypted under your customer-managed key and returned as usual. While that key cannot be used (for example, because you disabled or revoked it, or because it cannot be reached), the messages endpoint returns [503 Service Unavailable](https://platform.claude.com/docs/en/manage-claude/compliance-errors#local-sessions-temporarily-unavailable) for the affected pages instead of transcript content. Those messages are never reported as `not_captured` (see [Retrieve a local session transcript](https://platform.claude.com/docs/en/manage-claude/compliance-sessions#retrieve-a-local-session-transcript)). Listing sessions and retrieving session metadata are not affected.

The list endpoint returns session metadata, with no transcript content, for every linked organization your key can read. Unlike the remote session list, it has no organization or user filters: bound the results in time with `created_at.gte`, `created_at.gt`, `created_at.lt`, and `created_at.lte`. Each takes an RFC 3339 timestamp with a required UTC offset. When you supply both a lower and an upper bound, the upper bound must be after the lower bound (or equal to it, if you use `created_at.gte` with `created_at.lte`), or the request returns [400 Bad Request](https://platform.claude.com/docs/en/manage-claude/compliance-errors#400-bad-request). A separate time filter, `updated_at.gte`, bounds by last activity instead of first: it returns sessions whose last inference call is at or after the given time and combines with the `created_at` filters without changing the ordering or pagination. Use it to poll for sessions active since a previous pass, as described later in this section. New sessions and messages appear in results after a short processing delay, typically within minutes; a session that is missing immediately after it starts is not necessarily uncaptured. The following request lists sessions created since a given date.

```bash cURL
curl --fail-with-body -sS -G \
  "https://api.anthropic.com/v1/compliance/apps/sessions/local" \
  -H "x-api-key: $ANTHROPIC_COMPLIANCE_ACCESS_KEY" \
  -H "anthropic-version: 2026-10-21" \
  --data-urlencode "created_at.gte=2026-07-01T00:00:00Z" \
  --data-urlencode "limit=100"
```

```json Response
{
  "data": [
    {
      "type": "compliance_local_session",
      "id": "clls_01HxKpLmNoPqRsTuVwXyZaBc",
      "organization_uuid": "9a1e0000-0000-0000-0000-000000000000",
      "workspace_id": "wrkspc_01SvYKoWVRVHoEbwESNvzYdR",
      "user": {
        "id": "user_01GpKpLmNoPqRsTuVwXyZaBc",
        "email_address": "engineer@example.com"
      },
      "product_surface": "cowork",
      "created_at": "2026-07-09T14:02:11Z",
      "updated_at": "2026-07-09T14:02:38Z",
      "tags": {
        "cost_code": "CC-4410"
      }
    },
    {
      "type": "compliance_local_session",
      "id": "clls_01HyLqMnOpQrStUvWxYzAbCd",
      "organization_uuid": "9a1e0000-0000-0000-0000-000000000000",
      "workspace_id": null,
      "user": {
        "id": "user_01HqRsTuVwXyZaBcDeFgHiJk",
        "email_address": null
      },
      "product_surface": "claude_code",
      "created_at": "2026-07-08T09:15:43Z",
      "updated_at": "2026-07-08T09:52:10Z",
      "tags": {}
    }
  ],
  "next_page": "page_AAEfQx7mPdLkq9Rt2VwHbZk"
}
```

Results are sorted in reverse chronological order (newest first) by `created_at`, with ties broken in a fixed server-side order, and capped at `limit` results for each response (default 100, max 500). The endpoint paginates forward only with `page` and `next_page` tokens (see [Paginate results](https://platform.claude.com/docs/en/manage-claude/compliance-activity-feed#paginate-results)): pass the response’s `next_page` value back as the `page` query parameter on the next request, and stop when `next_page` is `null`. The response has no `has_more` field. Complete a list walk within 24 hours of starting it; an older list cursor is still accepted but is re-evaluated against the current retention boundary, so sessions whose oldest retained activity is about to age out of the retention period can be skipped.

In each session object, `user.id` is always set and survives account deletion. `user.email_address` is `null` when the user’s account has been deleted or the user is no longer a member of an organization your key can read. `workspace_id` is `null` when the session was not associated with a workspace. A local session corresponds to one client session ID: opening a new conversation in the client, or clearing its context, starts a new session record. For Claude Science, the list can also include separate sessions for the app’s own background work, such as naming the conversation. On newer app versions, that work includes the reviewer and delegation tracks. On older app versions, some of that work appears as extra messages inside the conversation’s own transcript. A Claude Science conversation that continues across some app updates appears as two sessions. These behaviors are expected. Treat `id` values as opaque strings; the format might change without notice.

For Claude for Microsoft 365 and the Claude add-ins for Google Docs, Google Sheets, and Google Slides, deleting a conversation in the add-in occurs only on the client, so it is not reflected in the API: local sessions have no `deleted_at` field, and the session stays listed until retention removes it.

Local sessions carry an `updated_at` but no `status`: a local session has no server-side lifecycle status, and its visibility is governed by retention instead. A local session is captured as the series of Claude API calls (inference calls) that the client makes during the session, and retention applies to each captured call individually. `created_at` is the timestamp of the session’s earliest retained call and `updated_at` the timestamp of its last, both UTC. As older calls age past the retention period, `created_at` advances accordingly, and once every call in a session has aged out, the session is not returned; `updated_at` tracks the most recent call and is unaffected until then. Because `created_at` can shift between runs, deduplicate on `id` when you re-walk the list over time. To keep transcripts current as sessions gain messages, poll with the `updated_at.gte` filter, overlapping consecutive windows. On the list endpoint `updated_at` is a lower bound: for a session still active at a page boundary or the upper end of a `created_at` window, it can momentarily lag the session’s true last activity, and a new call only becomes queryable after the short processing delay noted earlier. Because of that lag, set each run’s `updated_at.gte` a few minutes before your previous run’s start time, not to the previous run’s time exactly. A bound set to the exact previous time silently and permanently drops a session whose final call was still indexing at that moment, because once the bound advances past that call no later run returns it. Deduplicate the returned sessions on `id`, re-fetch their transcripts, and deduplicate messages on `id`. Retrieving a session, or its messages, always reflects the exact latest retained call, so a periodic reconciliation pass over an older window is a more thorough alternative to widening the overlap.

The list includes only sessions with at least one captured call. A session that ended before capture started for your organization is not listed. For a session already running at that point, `created_at` is the time of its first captured call. Some messages in a listed session can still be marked as unavailable, for example because Anthropic’s data-handling policies withhold their content (see [Retrieve a local session transcript](https://platform.claude.com/docs/en/manage-claude/compliance-sessions#retrieve-a-local-session-transcript)).

Captured local session content is stored for 6 years from capture by default. An organization can set a finite custom conversation retention period on the [Data and privacy](https://claude.ai/admin-settings/data-privacy-controls) page under **Organization settings** in claude.ai. If the organization that ran the session has set one, that period applies instead, whether it is shorter or longer than the default. Only a period set for chats or for all data applies; periods set for projects or artifacts do not affect local sessions. A change to that period takes effect in two ways. As soon as the setting changes, the endpoints stop returning activity older than the organization’s current period. Each captured message, however, is stored for the period that was in effect when it was captured. Lengthening the period later therefore does not restore content that has already expired. In organizations with [HIPAA readiness](https://platform.claude.com/docs/en/manage-claude/api-and-data-retention#hipaa-readiness) enabled, captured local session content is stored for 30 days from capture. If the organization’s custom conversation retention period is shorter, that period applies instead. In these organizations, the 6-year default does not apply.

To fetch one session’s metadata directly, pass its ID to `GET /v1/compliance/apps/sessions/local/{session_id}`. The response is the same session object the list endpoint returns, with no envelope and no transcript content. A malformed session ID returns [400 Bad Request](https://platform.claude.com/docs/en/manage-claude/compliance-errors#400-bad-request). A single [404 Not Found](https://platform.claude.com/docs/en/manage-claude/compliance-errors#404-not-found) covers four cases that the response does not distinguish:

* The session is not in an organization your key can read (including sessions under another parent organization).
* The session does not exist.
* Zero data retention is in effect for the session.
* Every call in the session has aged past retention.

`product_surface` (string or `null`) tells you which product the session came from. It is `null` if the product was not recorded. Otherwise, it is one of these values:

* `cowork`: Cowork in Claude Desktop on the user’s machine
* `claude_code`: Claude Code
* `claude_science`: Claude Science
* `claude_in_chrome`: the built-in chat in the Claude in Chrome browser extension
* `office_agents/excel`, `office_agents/powerpoint`, `office_agents/word`, or `office_agents/outlook`: Claude for Microsoft 365 in Excel, PowerPoint, Word, or Outlook
* `office_agents/google_docs`, `office_agents/google_sheets`, or `office_agents/google_slides`: the Claude add-in for Google Docs, Google Sheets, or Google Slides
* `office_agents`: Claude for Microsoft 365 or one of the Google add-ins, when the app was not recorded

If a session shows `office_agents` on its own, nothing else in the response tells you which of these products it came from. Do not assume it is Claude for Microsoft 365.

The value comes from the session’s most recent activity, so it can change over time. The API started recording the Google values on October 5, 2026. A Google add-in session whose most recent activity occurred on or before that date can show `office_agents`. If the user works in that session again, it switches to the matching Google value.

<Note>
  **Build forward-compatible handlers.** Pass through unrecognized `product_surface` values, and ignore fields your handler does not expect, so your integration keeps working as new product surfaces ship.
</Note>

### Tags on a local session

Users can set tags, such as a cost code, on a local Claude Code or Cowork session that isn’t in a claude.ai project. Tags are available to [eligible Claude Enterprise organizations](https://support.claude.com/en/articles/18251257-track-spend-by-cost-code-with-project-tags).

All three local session endpoints return the session’s tags in a `tags` object. The object has the same format as a [chat’s `tags` object](https://platform.claude.com/docs/en/manage-claude/compliance-content-data#tags-on-a-chat). If the API can’t read one session’s tags, the whole request returns a 503 error. Retry it with backoff, as [Local sessions temporarily unavailable](https://platform.claude.com/docs/en/manage-claude/compliance-errors#local-sessions-temporarily-unavailable) describes.

`tags` holds the tags sent with the session’s latest retained Claude API call, so a tag change appears only after the session’s next call. `tags` is `{}` in cases such as these:

* The latest call had no tags or was made in a claude.ai project.
* The session’s organization isn’t eligible for tags.
* The session’s organization uses a [customer-managed encryption key](https://platform.claude.com/docs/en/manage-claude/cmek).

The [Activity Feed](https://platform.claude.com/docs/en/manage-claude/compliance-activity-feed) doesn’t record tag changes on local sessions. To keep tags current, poll with overlapping `updated_at.gte` windows, as [Sessions on users’ machines (local sessions)](https://platform.claude.com/docs/en/manage-claude/compliance-sessions#retrieve-local-sessions) describes.

### Retrieve a local session transcript

The messages endpoint returns the session’s transcript, reconstructed from the captured Claude API calls: user prompts, assistant text, tool calls, and the text portions of tool results, all returned as they were sent apart from size truncation. Nothing masks URLs, credentials, or personal data in that content, so treat transcripts as sensitive. The transcript omits or replaces the following:

* Thinking blocks are never included.
* The request’s system prompt is never returned. A marker message reading `[system prompt content not shown]` stands in for it (normally once for each session; a session with no available content carries no marker).
* Tool definitions and MCP server configuration are not part of the transcript.
* Images, PDFs, and other binary or structured blocks are not returned. Each appears as a `text` block reading `[<block type> content not shown]` (for example, `[image content not shown]`) with `truncated` set to `true`. Non-text items inside a tool result, such as [web search](https://platform.claude.com/docs/en/agents-and-tools/tool-use/web-search-tool) results or the output of the [code execution tool](https://platform.claude.com/docs/en/agents-and-tools/tool-use/code-execution-tool), are replaced by one `[N non-text item(s) not shown]` entry, and the tool result block’s `truncated` is `true`. The matching tool call, with the search query or the code in its `input`, is still returned.
* Citation metadata on `text` blocks, such as the source citations on an answer that draws on web search results, is omitted. The text itself is returned, and the block carries `truncated` set to `true`.
* [Connector text kept in a file](https://platform.claude.com/docs/en/manage-claude/compliance-sessions#connector-text-in-files) is not returned with the connector call. The call’s `input` shows only a reference to the file, and a saved result shows only the file’s path and a short preview.

Project instruction files such as `CLAUDE.md` appear as ordinary user-role content. Skill content appears when the client sends it as message content and is not distinguished from other user text. For a coverage summary, see the [Compliance API FAQ](https://platform.claude.com/docs/en/manage-claude/compliance-faq#data-coverage-and-retention); for a table comparing local sessions with remote sessions and OpenTelemetry logging, see [Endpoint families and coverage](https://platform.claude.com/docs/en/manage-claude/compliance-sessions#endpoint-families-and-coverage).

```bash cURL
curl --fail-with-body -sS \
  "https://api.anthropic.com/v1/compliance/apps/sessions/local/clls_01HxKpLmNoPqRsTuVwXyZaBc/messages" \
  -H "x-api-key: $ANTHROPIC_COMPLIANCE_ACCESS_KEY" \
  -H "anthropic-version: 2026-10-21"
```

```json Response
{
  "session": {
    "type": "compliance_local_session",
    "id": "clls_01HxKpLmNoPqRsTuVwXyZaBc",
    "organization_uuid": "9a1e0000-0000-0000-0000-000000000000",
    "workspace_id": "wrkspc_01SvYKoWVRVHoEbwESNvzYdR",
    "user": {
      "id": "user_01GpKpLmNoPqRsTuVwXyZaBc",
      "email_address": null
    },
    "product_surface": "cowork",
    "created_at": "2026-07-09T14:02:11Z",
    "updated_at": "2026-07-09T14:02:38Z",
    "tags": {
      "cost_code": "CC-4410"
    }
  },
  "data": [
    {
      "type": "compliance_local_session_message",
      "id": "clsm_01J4KpLmNoPqRsTuVwXyZaBa",
      "role": "user",
      "model": null,
      "created_at": "2026-07-09T14:02:11Z",
      "provenance": {
        "type": "synthetic_marker"
      },
      "content": [
        {
          "type": "text",
          "text": "[system prompt content not shown]",
          "truncated": true
        }
      ]
    },
    {
      "type": "compliance_local_session_message",
      "id": "clsm_01J4KpLmNoPqRsTuVwXyZaBc",
      "role": "user",
      "model": null,
      "created_at": "2026-07-09T14:02:11Z",
      "provenance": null,
      "content": [
        {
          "type": "text",
          "text": "Fix the failing test in tests/auth_test.py",
          "truncated": false
        }
      ]
    },
    {
      "type": "compliance_local_session_message",
      "id": "clsm_01J4KpLmNoPqRsTuVwXyZaBd",
      "role": "assistant",
      "model": "claude-opus-5-6",
      "created_at": "2026-07-09T14:02:11Z",
      "provenance": null,
      "content": [
        {
          "type": "text",
          "text": "I'll read the test file first.",
          "truncated": false
        },
        {
          "type": "tool_use",
          "id": "toolu_01AbCdEfGhIjKlMnOpQrSt",
          "name": "Read",
          "input": "{\"file_path\":\"tests/auth_test.py\"}",
          "truncated": false
        }
      ]
    },
    {
      "type": "compliance_local_session_message",
      "id": "clsm_01J4KpLmNoPqRsTuVwXyZaBe",
      "role": "user",
      "model": null,
      "created_at": "2026-07-09T14:02:38Z",
      "provenance": null,
      "content": [
        {
          "type": "tool_result",
          "tool_use_id": "toolu_01AbCdEfGhIjKlMnOpQrSt",
          "name": "Read",
          "is_error": false,
          "content": [
            {
              "type": "text",
              "text": "def test_login_expiry():\n    ..."
            }
          ],
          "truncated": false
        }
      ]
    },
    {
      "type": "compliance_local_session_message",
      "id": "clsm_01J4KpLmNoPqRsTuVwXyZaBf",
      "role": "assistant",
      "model": "claude-opus-5-6",
      "created_at": "2026-07-09T14:02:38Z",
      "provenance": null,
      "content": [
        {
          "type": "text",
          "text": "The test was asserting on a stale expiry timestamp. I've updated it.",
          "truncated": false
        }
      ]
    }
  ],
  "next_page": null
}
```

The response embeds a `session` envelope alongside the paginated `data` array. The first record in this example is the marker that stands in for the request’s system prompt; its `provenance` is described later in this section. On this endpoint `user.email_address` is always `null`: the messages endpoint does not resolve email addresses, so a `null` here does not mean the user’s account was deleted. To attribute a session to an email address, join `user.id` against the [list endpoint](https://platform.claude.com/docs/en/manage-claude/compliance-sessions#retrieve-local-sessions) or the retrieve endpoint (`GET /v1/compliance/apps/sessions/local/{session_id}`).

Messages are returned oldest first by default; pass `order=desc` to reverse. Pagination uses the same `page`/`next_page` scheme as the list endpoint, with a `limit` default of 100 and a max of 1,000. A page can end early when the response reaches its size limit, so a page with fewer than `limit` messages does not mean you have reached the end; keep paginating until `next_page` is `null`. Page cursors are bound to the session and sort order they were issued under, and a walk’s cursors expire 24 hours after its first page: an expired cursor returns [400 Bad Request](https://platform.claude.com/docs/en/manage-claude/compliance-errors#400-bad-request) telling you to restart without the `page` parameter, and the restarted walk reflects the current retention boundary. A cursor issued for a different session or `order` also returns 400, as an invalid cursor.

On a very large session, the messages endpoint can return a 400 for a page, with a message saying that the page is too large to read; see [Transcript page too large](https://platform.claude.com/docs/en/manage-claude/compliance-errors#transcript-page-too-large). Do not retry that request. If it used `order=desc`, read that session oldest first from its first page instead, with no `order` and no `page`, and set your client’s request timeout to at least 5 minutes. If an oldest-first page returns the same error, that errors guide entry says what to do.

On a very large session, the messages endpoint might also return a 429 whose `error.details.error_code` is `transcript_read_server_busy`. It does not mean that your organization exceeded a rate limit. Unlike the 400, retry it: wait the number of seconds in the `retry-after` header, then send the same request again, unchanged (with the same `page` value, if it had one). See [Server busy reading large transcripts](https://platform.claude.com/docs/en/manage-claude/compliance-errors#server-busy-reading-large-transcripts).

Each message carries a `role` (`user` or `assistant`) and a `content` array of `text`, `tool_use`, and `tool_result` blocks. It also carries a `model`: on an assistant turn captured from the Claude API, this is the model that served the turn. The `model` is `null` on user messages and on any assistant message whose `provenance` is set, because client-asserted history and synthetic markers were not produced by a model and the serving model is unknown for unavailable content. A `text` block carries `text` and `truncated`. A `tool_use` block carries `id`, `name`, `input`, and `truncated`, where `input` is a JSON-encoded string rather than an object. A `tool_result` block carries `tool_use_id`, `name`, `is_error`, a `content` array of `text` entries, and `truncated`. MCP tool calls and results, and most server tool calls and results, are normalized into these same `tool_use` and `tool_result` shapes; any other block type appears as a `[<block type> content not shown]` placeholder. A message `id` is stable while the turn is retained. Every message reconstructed from the same inference call carries that call’s timestamp, so consecutive messages often share a `created_at` value; preserve the returned order rather than re-sorting by timestamp.

Each message also carries a `provenance` field describing how its content was captured. `provenance` is `null` for verified content captured by the Claude API, which is the common case. Otherwise it is an object whose `type` marks the exception:

* `content_unavailable` means the content cannot be returned. The `content` array is empty, and `provenance.reason` states why. `not_captured` means no content is available for the turn. It does not prove that no record was stored: content that Anthropic’s data-handling policies withhold from the Compliance API is reported with the same reason, and so are individual turns within an otherwise captured session that are unavailable for such reasons. An unusable customer-managed key is the one exception and returns [503 Service Unavailable](https://platform.claude.com/docs/en/manage-claude/compliance-errors#local-sessions-temporarily-unavailable) instead. `client_aborted` means the client closed the connection or canceled the request before the response completed, so the turn’s response was not captured; any partial output already streamed to the client is not included, and this reason applies to assistant-role turns only. `cmek_key_revoked` is reserved for content encrypted under your organization’s customer-managed key when that key is unavailable (for example, revoked). It is not currently returned, because an unusable key produces a 503 instead, but handle it for forward compatibility. `retention_elapsed` means the content aged past retention. `oversize` means a single message exceeded the per-message size bound; the message is still returned, with an empty `content` array.
* `client_asserted` marks assistant messages that the client supplied as conversation history and that could not be matched to a captured response; their authorship is not verified.
* `synthetic_marker` marks records generated by the endpoint itself, such as the marker that stands in for the system prompt. When the client rewrites or compacts its conversation history mid-session (for example, after context compaction), the transcript inserts a marker message at that point and continues with the new content the client sent. When your organization has a finite retention period and that new content includes assistant messages, the transcript withholds the new content up to and including its last assistant message (a second marker notes this) and shows only the user messages after that point, followed by the rest of the session.

Marker and client-asserted messages start with a bracketed explanatory `text` block flagged `truncated: true`, for example `[system prompt content not shown]`. Treat these records as present but unavailable or unverified rather than missing, and tolerate unrecognized `provenance` types and reasons.

Two parameters cap how many bytes of each tool block are returned: `tool_use_input_max_bytes` and `tool_result_max_bytes`, both defaulting to 10,000 bytes. Pass `-1` for the server maximum (about 1 MiB for each string); `0` returns [400 Bad Request](https://platform.claude.com/docs/en/manage-claude/compliance-errors#400-bad-request), and values above the maximum are clamped to it. A string cut off by either cap is cut on a character boundary and has an in-band suffix appended (for example, `…[truncated; pass tool_result_max_bytes=-1 for the server max]`), and its block carries `"truncated": true`. A truncated `tool_use` `input` is therefore not valid JSON, so parse tool inputs only from untruncated blocks (or raise the cap and refetch). Blocks of type `text` are always capped at the same server maximum of about 1 MiB; no parameter raises it, and a `text` block at the bound also carries `"truncated": true`.

Claude Science calls connectors (MCP servers) from code that it runs through its `repl` tool, not as separately named tools, so no block in a Claude Science transcript is named after a connector. Each connector call appears in the code inside a `repl` `tool_use` block’s `input` (for example, a `host.mcp("<server>", "<tool>", ...)` call), and connector output appears in the matching `tool_result` only where that code printed it. Cowork and Claude Code sessions differ: they call each connector tool under its own `mcp__<server>__<tool>` name, which is the `name` of the `tool_use` block. To monitor connector use in Claude Science sessions, parse the `input` string and match on the code it contains rather than on a tool name. Pass `tool_use_input_max_bytes=-1` for these sessions so that a long code input is returned up to the server maximum instead of being cut at the 10,000-byte default before the connector call appears.

Transcript content honors the retention period described under [Sessions on users’ machines](https://platform.claude.com/docs/en/manage-claude/compliance-sessions#retrieve-local-sessions). When a session’s earliest calls have aged past it, the transcript starts with a single `content_unavailable` placeholder with `reason` of `retention_elapsed`, and the retained messages follow. When every call in a session has aged out, the messages endpoint returns [404 Not Found](https://platform.claude.com/docs/en/manage-claude/compliance-errors#404-not-found), as it does for sessions in organizations your key cannot read, sessions that do not exist, and sessions for which zero data retention is in effect. A malformed session ID returns [400 Bad Request](https://platform.claude.com/docs/en/manage-claude/compliance-errors#400-bad-request).

## Sessions in the cloud (remote sessions)

Cowork sessions started on claude.ai web or mobile and Claude Tag sessions started in Slack run in the cloud in Anthropic-managed environments; Claude Tag sessions can also run on a self-hosted runner pool. The Compliance API exposes these remote sessions through two endpoints: `GET /v1/compliance/apps/sessions/remote` lists session metadata, and `GET /v1/compliance/apps/sessions/remote/{session_id}/messages` returns one session’s transcript. Both require the `read:compliance_user_data` scope, and both count against the shared Compliance API rate limit plus a second request budget specific to these endpoints; see [429 Too Many Requests](https://platform.claude.com/docs/en/manage-claude/compliance-errors#429-too-many-requests).

The list endpoint defaults to organization-wide scope: leave off `organization_ids[]` to include every claude.ai organization your key can read, or pass up to 500 values to narrow the scope. To scope the list to specific users instead, pass 1–10 `user_ids[]` values. Obtain the IDs from [List organization users](https://platform.claude.com/docs/en/manage-claude/compliance-org-data#list-organization-users). The filter matches the session’s owning user, so agent-owned sessions, including agent-owned Claude Tag sessions, are excluded whenever `user_ids[]` is set. Bound the results in time with `created_at` range parameters (`gte`, `gt`, `lt`, `lte`, in RFC 3339 format). There is no `scheduled_task_id` filter. To list sessions by their latest activity instead, see [Poll for sessions with new activity](https://platform.claude.com/docs/en/manage-claude/compliance-sessions#poll-for-sessions-with-new-activity). The following request lists sessions created since a given date.

```bash cURL
curl --fail-with-body -sS -G \
  "https://api.anthropic.com/v1/compliance/apps/sessions/remote" \
  -H "x-api-key: $ANTHROPIC_COMPLIANCE_ACCESS_KEY" \
  -H "anthropic-version: 2026-10-21" \
  --data-urlencode "created_at.gte=2026-06-01T00:00:00Z" \
  --data-urlencode "limit=100"
```

```json Response
{
  "data": [
    {
      "id": "cse_01WpQrStUvXyZaBcDeFgHjK6",
      "organization_uuid": "91012d09-e48b-438e-a489-1bebfd8fa6f9",
      "user": {
        "id": "user_01WxYzAbCdEfGhJkMnPqRsTu",
        "email_address": "user@example.com"
      },
      "agent_id": null,
      "started_by_user": null,
      "status": "active",
      "created_at": "2026-07-01T17:04:05Z",
      "updated_at": "2026-07-01T18:00:41Z",
      "product_surface": "cowork_remote",
      "claude_project_id": "claude_proj_01KGp4eZNug9ri4kE35RSppq",
      "scheduled_task_id": null,
      "tags": {}
    },
    {
      "id": "cse_01TkNpRsUvWxYzAbCdEfGhJ4",
      "organization_uuid": "91012d09-e48b-438e-a489-1bebfd8fa6f9",
      "user": {
        "id": "user_01WxYzAbCdEfGhJkMnPqRsTu",
        "email_address": "user@example.com"
      },
      "agent_id": null,
      "started_by_user": null,
      "status": "archived",
      "created_at": "2026-06-28T09:15:22Z",
      "updated_at": "2026-06-28T09:47:10Z",
      "product_surface": "cowork_remote",
      "claude_project_id": null,
      "scheduled_task_id": "trig_01HnRsTuVwXyZaBcDeFgHjK7",
      "tags": {
        "cost_code": "CC-4410"
      }
    }
  ],
  "next_page": "page_AAEfMk93cXpYdGxrZXk"
}
```

By default (`order_by=created_at`), results are sorted in reverse chronological order (newest first) by `created_at`. Each response holds at most `limit` results (default 100, max 500). The endpoint paginates with `page` and `next_page` tokens (see [Paginate results](https://platform.claude.com/docs/en/manage-claude/compliance-activity-feed#paginate-results)): pass the response’s `next_page` value back as the `page` query parameter on the next request, and stop when `next_page` is `null`.

A session is owned by either a user or an agent, never both. For user-owned sessions, `user` carries the owner’s ID and email address (`email_address` is `null` when the user is no longer a member of an organization your key can read) and `agent_id` is `null`. For agent-owned sessions (for example, a Claude Tag session started by a Slack mention), `user` is `null` and `agent_id` carries the agent’s ID (prefix `cagt_`). On those sessions, `started_by_user` identifies the human who started the session when one is recorded, so it can be `null` on a Claude Tag session. On user-owned sessions, `started_by_user` is `null`.

Each run of a Cowork scheduled task in the cloud takes place in a session that has the same owner as the task. When a user creates the task in Cowork, those sessions are user-owned: `user` identifies that user, and `agent_id` and `started_by_user` are `null`. A `user_ids[]` filter that names that user matches these sessions. A run can start a new session or continue an existing one. When a run continues an existing session, that session’s `created_at` is when the session began, not when the run took place.

`scheduled_task_id` (prefix `trig_`) is the ID of the task whose run started the session; the task might no longer exist. It is `null` when no task is recorded, even if a task started or ran in the session. A run that continues an existing session does not change the session’s `scheduled_task_id`. No session field carries the task’s name or schedule.

`claude_project_id` is the ID of the [claude.ai project](https://platform.claude.com/docs/en/manage-claude/compliance-content-data#retrieve-projects-and-attachments) the session belongs to (prefix `claude_proj_` or, in the new projects experience, `chan_`), or `null` when the session is not in a project. It can also be `null` for a session that remains after its project in the new projects experience is deleted. See [Content the delete can leave](https://platform.claude.com/docs/en/manage-claude/compliance-content-data#content-the-delete-can-leave).

`status` is one of `pending`, `active`, `paused`, `archived`, or `failed`. A session is `pending` while it is being provisioned; a `pending` session has no transcript yet, and the messages endpoint returns 404 for it until provisioning completes. Sessions that have been deleted are never returned.

`product_surface` (string or `null`) identifies the product that created the session. `claude_projects` is for sessions in the new projects experience. See [List a project’s sessions](https://platform.claude.com/docs/en/manage-claude/compliance-sessions#list-a-projects-sessions). `cowork_remote` is for Cowork sessions in the cloud, including sessions started on claude.ai web or mobile and cloud runs of Cowork scheduled tasks. `claude_tag` is for Claude Tag sessions started in Slack.

To retrieve a chat in the unified Claude experience, including the part that ran in the cloud, use the chat endpoints ([Get chat messages](https://platform.claude.com/docs/en/api/compliance/apps/chats/messages/list)). The remote session list also returns the sessions that such a chat continues in, as `cowork_remote`, so an export of both chats and remote sessions contains most of that work twice. Each can hold content that the other does not, so keep both records. For example, user messages in the remote session do not include attached files or long pasted text, and usually do not indicate that they exist. The chat lists them in `files`. For content that the chat does not include, see [What chat messages do not return](https://platform.claude.com/docs/en/manage-claude/compliance-content-data#what-chat-messages-do-not-return).

<Note>
  **Build forward-compatible handlers.** Pass through unrecognized `status` and `product_surface` values, and ignore fields your handler does not expect, so your integration keeps working as new statuses and product surfaces ship.
</Note>

### Tags on a remote session

Users can set tags, such as a cost code, on a session that they own and that isn’t in a project. Tags are available to [eligible Claude Enterprise organizations](https://support.claude.com/en/articles/18251257-track-spend-by-cost-code-with-project-tags).

Both remote session endpoints return the session’s tags in a `tags` object. The object has the same format as a [chat’s `tags` object](https://platform.claude.com/docs/en/manage-claude/compliance-content-data#tags-on-a-chat). If the API can’t read one session’s tags, the whole request returns a 503 error. Retry it with backoff, as [500 Internal Server Error](https://platform.claude.com/docs/en/manage-claude/compliance-errors#500-internal-server-error) describes.

A session with no tags has `{}`. A session can also have `{}` in cases such as these:

* The session is in a project.
* The session is stored under a [customer-managed encryption key](https://platform.claude.com/docs/en/manage-claude/cmek).
* The session’s organization isn’t eligible for tags.

To get one session’s current tags, read `session.tags` in its [transcript response](https://platform.claude.com/docs/en/manage-claude/compliance-sessions#retrieve-a-remote-session-transcript). In that response, `claude_project_id` is always `null`. If `tags` is `{}`, use the list endpoint to see whether the session is in a project.

Polling by `updated_at` can miss a tag change. To follow tag changes, read the `ccr_session_tags_updated` activity in the [Activity Feed](https://platform.claude.com/docs/en/manage-claude/compliance-activity-feed). This activity has the following limits:

* The activity lists the IDs of the tag keys that changed, never a tag key’s text or a value. To read a tag key’s text, see [Tags on a chat](https://platform.claude.com/docs/en/manage-claude/compliance-content-data#tags-on-a-chat).
* Moving the session into or out of a project doesn’t record the activity.
* When a chat continues in a session, a tag change on that session records `claude_chat_tags_updated` instead.

### List a project’s sessions

In the [new projects experience](https://platform.claude.com/docs/en/manage-claude/compliance-content-data#the-new-projects-experience), a project’s conversation and each of its threads run as one or more remote sessions. On each one, `product_surface` is `claude_projects` and `claude_project_id` is the project’s ID. `user` identifies the project’s owner, and `agent_id` is `null`. A thread that runs on a user’s machine can also be returned as a local session, and no field links the two.

The remote session list returns these sessions, but it can leave some out:

* With or without a project filter, the list can leave out sessions that started before November 13, 2026.
* Without the filter, the list also leaves out sessions that started before the Compliance API covered these projects for your organization. Use the filter to list those.
* Without the filter, the list also leaves out runs of the project’s Claude Code scheduled tasks that have a session of their own.

To list only the sessions of specific projects, pass 1–10 `project_ids[]` values. The filter takes only the IDs of projects in the new projects experience (`is_coordinated` is `true`), which you can get from [List projects](https://platform.claude.com/docs/en/api/compliance/apps/projects/list). The request must cover exactly one organization: if your key can read several, pass the project’s `organization_uuid` as the only `organization_ids[]` value. You cannot combine the filter with `user_ids[]`. The filter accepts projects that together hold up to 5,000 sessions. A request that breaks one of these rules returns a 400. See [Invalid project filter](https://platform.claude.com/docs/en/manage-claude/compliance-errors#invalid-project-filter). The following request lists one project’s sessions.

```bash cURL
curl --fail-with-body -sS -G \
  "https://api.anthropic.com/v1/compliance/apps/sessions/remote" \
  -H "x-api-key: $ANTHROPIC_COMPLIANCE_ACCESS_KEY" \
  -H "anthropic-version: 2026-10-21" \
  --data-urlencode "organization_ids[]=91012d09-e48b-438e-a489-1bebfd8fa6f9" \
  --data-urlencode "project_ids[]=chan_01Hq7ZkXw3Tn5vB8mRc2LdPy"
```

```json Response
{
  "data": [
    {
      "id": "cse_01RmTvWxYzAbCdEfGhJkMnP8",
      "organization_uuid": "91012d09-e48b-438e-a489-1bebfd8fa6f9",
      "user": {
        "id": "user_01WxYzAbCdEfGhJkMnPqRsTu",
        "email_address": "user@example.com"
      },
      "agent_id": null,
      "started_by_user": null,
      "status": "active",
      "created_at": "2026-12-01T16:20:11Z",
      "updated_at": "2026-12-01T16:42:57Z",
      "product_surface": "claude_projects",
      "claude_project_id": "chan_01Hq7ZkXw3Tn5vB8mRc2LdPy",
      "scheduled_task_id": null,
      "tags": {}
    }
  ],
  "next_page": null
}
```

The filter returns scheduled task runs that take place in the project conversation or a thread.

The filter can also return runs of the project’s scheduled tasks that have their own session, if they started on or after November 24, 2026. It returns most sessions that moved into the project from a classic project too. These sessions keep their own `product_surface`, such as `cowork_remote`, or `null` for a run of a Claude Code scheduled task.

Apart from threads on a user’s machine, the filter does not return sessions that one of the project’s sessions starts for a user. The project’s `chats_count` does not count them either.

### Poll for sessions with new activity

To keep an export current, list every session once in the default order. Then, poll with `order_by=updated_at` and `updated_at.gte` (or `updated_at.gt`) to list the sessions that were active since a given time, least recently active first. On this endpoint, `updated_at` is the time of a session’s latest transcript activity. The list can include sessions that were last active shortly before the time you pass. The following request lists sessions with activity since a given time.

```bash cURL
curl --fail-with-body -sS -G \
  "https://api.anthropic.com/v1/compliance/apps/sessions/remote" \
  -H "x-api-key: $ANTHROPIC_COMPLIANCE_ACCESS_KEY" \
  -H "anthropic-version: 2026-10-21" \
  --data-urlencode "order_by=updated_at" \
  --data-urlencode "updated_at.gte=2026-12-03T08:00:00Z" \
  --data-urlencode "limit=500"
```

Each entry has the same fields as in the default order. Do the following on each run:

* **Start about 2 hours before your last completed run started.** A run is complete when it reaches a `null` `next_page` and you have fetched its transcripts. Count the first listing in the default order as a run. Record when each run starts, and set the next run’s `updated_at.gte` to about 2 hours before the last completed run’s start. Don’t use the latest `updated_at` that you received: `updated_at` can trail the activity, in a long turn by 1 hour or more, and one session’s time can be stored after another session’s later time.
* **Follow `next_page` until it is `null`,** with the same parameters on every page. The list follows new activity and ends when it reaches the present.
* **Deduplicate on `id`.** Overlapping runs return a session more than once, and so can one run if the session is active during it. Keep the latest entry, fetch the session’s transcript again even if its `updated_at` has not changed, and deduplicate its messages on `id`.

On the first page, `updated_at.gte` or `updated_at.gt` must be within the last 30 days. After a longer break, list every session in the default order once, then poll again.

Also list every session in the default order from time to time. In rare cases, a session’s activity time is recorded late or not at all, and the poll misses that activity with no error. Fetching a session’s transcript does not depend on that time. A change of status and a deletion do not advance `updated_at`, so the poll does not report them either.

With `order_by=updated_at`, the only other filter that you can use is `organization_ids[]`, and `updated_at.*` filters work only with `order_by=updated_at`. A request that breaks one of these rules returns a 400. See [Invalid remote session order or filter](https://platform.claude.com/docs/en/manage-claude/compliance-errors#invalid-remote-session-order-or-filter). These requests also have a rate limit of their own. See [429 Too Many Requests](https://platform.claude.com/docs/en/manage-claude/compliance-errors#429-too-many-requests).

### Retrieve a remote session transcript

The messages endpoint returns the session’s transcript: user prompts, assistant responses, and tool calls and results. Thinking blocks and images are not included. For a coverage summary, see the [Compliance API FAQ](https://platform.claude.com/docs/en/manage-claude/compliance-faq#data-coverage-and-retention); for a table comparing remote sessions with local sessions and Cowork’s OpenTelemetry logging, see [Endpoint families and coverage](https://platform.claude.com/docs/en/manage-claude/compliance-sessions#endpoint-families-and-coverage).

A transcript does not include every message that Claude received, and not every `user` message is from a person. See [What remote session transcripts leave out](https://platform.claude.com/docs/en/manage-claude/compliance-sessions#remote-transcript-gaps).

```bash cURL
curl --fail-with-body -sS \
  "https://api.anthropic.com/v1/compliance/apps/sessions/remote/cse_01WpQrStUvXyZaBcDeFgHjK6/messages" \
  -H "x-api-key: $ANTHROPIC_COMPLIANCE_ACCESS_KEY" \
  -H "anthropic-version: 2026-10-21"
```

```json Response
{
  "session": {
    "id": "cse_01WpQrStUvXyZaBcDeFgHjK6",
    "organization_uuid": "91012d09-e48b-438e-a489-1bebfd8fa6f9",
    "user": {
      "id": "user_01WxYzAbCdEfGhJkMnPqRsTu",
      "email_address": null
    },
    "agent_id": null,
    "started_by_user": null,
    "status": "active",
    "created_at": "2026-07-01T17:04:05Z",
    "updated_at": "2026-07-01T18:00:41Z",
    "product_surface": "cowork_remote",
    "claude_project_id": null,
    "scheduled_task_id": null,
    "tags": {}
  },
  "data": [
    {
      "id": "csev_01HjKmNpQrStUvWxYzAbCdE2",
      "role": "user",
      "created_at": "2026-07-01T17:04:05Z",
      "content": [
        {
          "type": "text",
          "text": "Summarize the customer feedback in the attached spreadsheet.",
          "truncated": false
        }
      ],
      "sent_by_user_id": null,
      "content_unavailable": false
    },
    {
      "id": "csev_01BcDeFgHjKmNpQrStUvWxY4",
      "role": "assistant",
      "created_at": "2026-07-01T17:04:06Z",
      "content": [
        {
          "type": "text",
          "text": "I'll start by reading the spreadsheet...",
          "truncated": false
        }
      ],
      "sent_by_user_id": null,
      "content_unavailable": false
    }
  ],
  "next_page": null
}
```

The response embeds a `session` envelope alongside the paginated `data` array. On this endpoint, the envelope always has `user.email_address`, `started_by_user`, and `claude_project_id` set to `null`; get those values from the list endpoint instead. The envelope’s `scheduled_task_id` has the same value as on the list endpoint.

Messages are returned oldest first by default; pass `order=desc` to reverse. Pagination uses the same `page`/`next_page` scheme as the list endpoint, with a `limit` default of 100 and a max of 1,000. A page can end early when the response reaches its size limit, so a page with fewer than `limit` messages does not mean you have reached the end; keep paginating until `next_page` is `null`.

Each message carries a `role` (`user` or `assistant`) and a `content` array of `text`, `tool_use`, and `tool_result` blocks. Message `created_at` values are commit timestamps: consecutive messages can share a timestamp or slightly invert, so preserve the returned order rather than re-sorting by `created_at`. On agent-owned sessions, `sent_by_user_id` records the user who sent a given user message when one is attributable; it is `null` otherwise, including on all assistant messages. When a message’s content cannot be returned at all (for example, it exceeds size bounds), the message carries `content_unavailable` set to `true`.

Two parameters cap how many bytes of each tool block are returned: `tool_use_input_max_bytes` and `tool_result_max_bytes`, both defaulting to 10,000 bytes. Pass `-1` for the server maximum (about 1 MiB for each string); `0` returns [400 Bad Request](https://platform.claude.com/docs/en/manage-claude/compliance-errors#400-bad-request). A block cut off by either cap carries `"truncated": true`, and a truncated `tool_use` input is not valid JSON, so parse tool inputs only from untruncated blocks (or raise the cap and refetch).

The messages endpoint returns [404 Not Found](https://platform.claude.com/docs/en/manage-claude/compliance-errors#404-not-found) for `pending` sessions, sessions that do not exist or have been deleted, and sessions in organizations your key cannot read.

### Connector text kept in a file

In some organizations, Claude can pass connector text through a file instead of writing it in the conversation. When it does, the `tool_result` block normally ends with extra `text` entries that hold the text, so scan both tool inputs and tool results.

* **Text sent to a connector:** The `tool_use` block’s `input` holds `sha256:<hash>:<path>` in place of a long text argument. The result ends with one entry for each such reference: the line `[Text from file sha256:<hash>:<path>]`, then the text. The entry can be missing, for example when the call was denied or the user stopped Claude while it was running. It can also be missing when the text was edited before it was sent or the session ran on a self-hosted runner pool. File uploads and attachments use the same kind of reference but get no entry.
* **Connector result saved to a file:** The result holds the file’s path and a short preview. It ends with one or more entries, each with the line `[Text from file <path>]` and then saved text. These entries can be missing, for example when the result was too long to show in the conversation.

Each entry is truncated to 10,000 bytes by default. To get more, pass `tool_result_max_bytes=-1`. For [chat messages](https://platform.claude.com/docs/en/api/compliance/apps/chats/messages/list), the default is 10,000 characters, and the parameter is `tool_result_max_chars`.

A tool can return text that looks like an entry. To confirm sent text, take an untruncated entry and compare the SHA-256 hash of the UTF-8 text after its first line with the hash in `input`. Saved text has no hash to check.

Local session transcripts do not include these entries.

### What remote session transcripts leave out

In Claude Tag, messages from other Claude sessions and other bots’ Slack posts can reach a session outside a person’s turn. Most come back as `user` messages with a `delivery` object that says how each arrived and, where recorded, who sent it.

A transcript has these limits:

* In any remote session, a `user` message can include [text that Anthropic adds for Claude](https://platform.claude.com/docs/en/manage-claude/compliance-sessions#text-that-anthropic-adds). The transcript leaves out some of that text.
* Not every `user` message is from a person, even when it has no `delivery` object. Posts that an app makes through a person’s Slack account can appear as `user` messages. So can Claude’s answers from that person’s own session.
* Claude doesn’t receive every Slack post, so keep your Slack history if you need every post.

### Text that Anthropic adds to user messages

In any remote session, Anthropic’s servers can add text for Claude to a `user` message. The transcript leaves out some of that text and doesn’t always mark the rest. In Claude Tag and the [new projects experience](https://platform.claude.com/docs/en/manage-claude/compliance-content-data#the-new-projects-experience), some added text sits between XML-style tags inside a `text` block:

* **`<system-note>`** holds a note for Claude, such as how to handle the message or what changed in the session.
* **`<session-context nonce="...">`** holds instructions and context for the session, such as a project’s instructions and memory. It usually opens the first `user` message, and it can be the whole message. Its closing tag repeats the `nonce` attribute.

The transcript can leave out some or all of the text between tags that Anthropic added, and no field marks the omission. The tags stay, so a transcript can show an empty pair, such as `<system-note></system-note>`.

A person can also type these tags into a message, so the tags alone don’t prove who wrote the text. Nor does an empty pair prove that text was left out. When you scan or review a transcript, include the text between the tags.

## Claude Duet sessions

The [remote session endpoints](https://platform.claude.com/docs/en/manage-claude/compliance-sessions#retrieve-remote-sessions) return Claude Duet sessions, in beta, with `product_surface` set to `claude_duet`. Their transcripts leave out some content, including the following:

* Claude’s side of voice calls
* Memory, internal tools, and many other tools’ inputs and results
* Helpline and election information banners
* Claude’s earlier turns in a session that was moved from another product

A Claude Duet session can gain messages without its `updated_at` changing, so refetch its transcript periodically.

## Claude in Chrome conversations

[Claude in Chrome](https://support.claude.com/en/articles/12012173-get-started-with-claude-in-chrome) is a browser extension that lets users talk to Claude in a side panel. The panel has more than one version. The one that runs conversations on the user’s machine is called the classic side panel. The extension also has scheduled shortcuts: saved prompts that run on a schedule.

The following table lists the three kinds of conversation. Your organization can have more than one kind, so export all three.

| Kind | How the conversation ran | Endpoints that return it |
| ----- | ----- | ----- |
| Local session | On the user’s machine, in the classic side panel or from a scheduled shortcut | [Local session endpoints](https://platform.claude.com/docs/en/manage-claude/compliance-sessions#retrieve-local-sessions). The session’s `product_surface` is `claude_in_chrome`. |
| Remote session | In the side panel, as a Cowork session in the cloud | [Remote session endpoints](https://platform.claude.com/docs/en/manage-claude/compliance-sessions#retrieve-remote-sessions). The session’s `product_surface` is `cowork_remote`. |
| Chat | In the side panel, as a chat in the [unified Claude experience](https://support.claude.com/en/articles/17444462-set-up-and-manage-the-new-unified-claude-experience-for-your-enterprise-organization) | [Chat endpoints](https://platform.claude.com/docs/en/manage-claude/compliance-content-data#retrieve-chats-and-messages) |

When you set up your export:

* **Run it on a regular schedule.** Retention can remove conversations from the Compliance API before you export them. After a user deletes a remote session or a chat, the API no longer returns its message content (see [Retention and deletion](https://platform.claude.com/docs/en/manage-claude/compliance-sessions#retention-and-deletion)).
* **Retrieve all `cowork_remote` sessions and all chats.** No field on a remote session or a chat identifies it as a Claude in Chrome conversation.
* **Do not discard a remote session or a chat as a duplicate.** A chat can continue in a remote session, and each can hold content that the other does not.

Claude in Chrome’s local sessions are not captured while [HIPAA readiness](https://platform.claude.com/docs/en/manage-claude/api-and-data-retention#hipaa-readiness) is enabled for the organization or while [zero data retention (ZDR)](https://platform.claude.com/docs/en/manage-claude/api-and-data-retention#zero-data-retention-zdr-scope) is in effect for those sessions. Once captured, a local session is not removed when the user deletes the conversation or the scheduled shortcut that started it.

## Retention and deletion

The session endpoints are read-only; local and remote sessions cannot be deleted through them. Local session transcripts are retained for 6 years by default, or your organization’s custom conversation retention period when a finite one is set, or 30 days in organizations with HIPAA readiness enabled, as described under [Sessions on users’ machines](https://platform.claude.com/docs/en/manage-claude/compliance-sessions#retrieve-local-sessions).

Remote session transcripts (such as Cowork in the cloud) have no default retention period. Sessions in the cloud that Claude starts from a chat are deleted with the chat, including when your organization’s custom conversation retention period deletes it.

Deleting a scheduled task also deletes the sessions that its runs started. See [Limits for scheduled tasks](https://platform.claude.com/docs/en/manage-claude/compliance-sessions#limits-for-scheduled-tasks).

When a user deletes a project in the [new projects experience](https://platform.claude.com/docs/en/manage-claude/compliance-content-data#the-new-projects-experience), the sessions of its conversation and threads are deleted with it.

Deleting such a project through the Compliance API also deletes its remote sessions. See [Delete a project or file in the new projects experience](https://platform.claude.com/docs/en/manage-claude/compliance-content-data#delete-a-project-or-file-in-the-new-projects-experience).

Claude Tag session transcripts also have no default retention period. They are deleted in these cases:

* The channel is removed from Claude Tag, apart from [what a channel removal leaves](https://platform.claude.com/docs/en/manage-claude/claude-tag-api/remove-a-channel#after-removal).
* The channel is deleted in Slack.
* The Slack workspace or Enterprise Grid is disconnected.
* The Slack app is uninstalled from a workspace.

Removing the organization-wide installation from an Enterprise Grid does not delete them. Export any Claude Tag transcript you must keep before you remove a channel or disconnect a workspace.

The remote session endpoints do not return a session after it is deleted, and its transcript is not recoverable through the Compliance API. To learn how session retention sits alongside Anthropic’s other retention arrangements, see [API and data retention](https://platform.claude.com/docs/en/manage-claude/api-and-data-retention).

## Limits for scheduled tasks

The remote session list returns cloud runs of Cowork scheduled tasks, including tasks that users create in the unified Claude experience. These limits apply:

* **Claude Code tasks:** The list does not return most runs of [Claude Code cloud scheduled tasks](https://code.claude.com/docs/en/routines). It can return a run that belongs to a project in the new projects experience. See [List a project’s sessions](https://platform.claude.com/docs/en/manage-claude/compliance-sessions#list-a-projects-sessions). A user creates a Claude Code cloud scheduled task, for example, by adding a repository, a GitHub event trigger, or an API trigger in the scheduled task form.
* **Managing tasks:** No Compliance API endpoint lists, retrieves, or deletes scheduled tasks.
* **Changes to tasks:** The [Activity Feed](https://platform.claude.com/docs/en/manage-claude/compliance-activity-feed) does not record when a user creates, edits, or deletes a task.
* **Deleted tasks:** When a user deletes a task, the sessions that its runs started are deleted and cannot be recovered through the Compliance API. The Activity Feed does not record those deletions.

A user can delete a task at any time, so on a regular schedule, export the transcripts that you must keep.

## Next steps

<CardGroup cols={2}>
  <Card title="Retrieve and delete chats, files, and projects" href="https://platform.claude.com/docs/en/manage-claude/compliance-content-data">
    Access claude.ai chat content, file attachments, and projects with the same Compliance Access Key.
  </Card>

  <Card title="Compliance API FAQ" href="https://platform.claude.com/docs/en/manage-claude/compliance-faq#data-coverage-and-retention">
    A field-by-field summary of what session transcripts include, and other common questions.
  </Card>

  <Card title="Handle Compliance API errors" href="https://platform.claude.com/docs/en/manage-claude/compliance-errors">
    Verbatim error payloads and the fix for each.
  </Card>

  <Card title="API reference" href="https://platform.claude.com/docs/en/api/compliance/apps">
    Endpoint paths, parameters, and response schemas for the Compliance API.
  </Card>
</CardGroup>