---
title: Set up the Compliance API
url: https://platform.claude.com/docs/en/manage-claude/compliance-api-access
description: Enable the Compliance API for your organization, then create a Compliance Access Key (with scoped permissions) or an Admin API key, and learn which to use.
---

<Note>
  Claude Enterprise organizations and eligible standalone Claude Console organizations have self-service access to the Compliance API. This page describes how to enable the Compliance API for your organization and create API keys.
</Note>

<Check>
  **Required role:** organization admin (Claude Console), or primary owner or organization owner (claude.ai), or parent organization owner (admin.claude.com).
</Check>

The Compliance API uses two key types, and which one you create depends on which Claude product your organization uses:

* **Compliance Access Keys:** Primary owners and organization owners create these in claude.ai. A new key covers one organization unless you create it at admin.claude.com.
* **Console Admin API keys:** Organization admins create these in the Claude Console.

## Which key do you need?

| Key type | Created in | Used for | Works with the Compliance API? |
| ----- | ----- | ----- | ----- |
| **Compliance Access Key** (`sk-ant-api01-...`) | [API settings](https://claude.ai/admin-settings/api-access) page in claude.ai (**API** under **Organization settings**) | Activity Feed, chats, files, projects, sessions (in apps such as Cowork and Claude Code), users, organization metadata, and organization settings | Yes (all endpoints but parts of the Safety Cases API) |
| **Console Admin API key** (`sk-ant-admin01-...`) | [Admin keys](https://platform.claude.com/keys/admin-keys) page in the Claude Console | The [Admin API](https://platform.claude.com/docs/en/manage-claude/admin-api) and the Compliance API Activity Feed | The [Activity Feed](https://platform.claude.com/docs/en/manage-claude/compliance-activity-feed) and Safety Cases.<br />For Safety Cases, create the key while the [Safety Cases API](https://platform.claude.com/docs/en/manage-claude/enterprise-frontier-safeguards/safety-cases-api#get-access) is available. |
| **Analytics API key** | [API settings](https://claude.ai/admin-settings/api-access) page in claude.ai (**API** under **Organization settings**) | The Claude Enterprise Analytics API (see [Analytics APIs](https://platform.claude.com/docs/en/manage-claude/analytics-api)) | No |
| **Claude API key** (`sk-ant-api03-...`) | [API keys](https://platform.claude.com/keys/api-keys) page in the Claude Console | Calling Claude models through the [Claude API](https://platform.claude.com/docs/en/api/overview) | No |

To [read a flagged message](https://platform.claude.com/docs/en/manage-claude/enterprise-frontier-safeguards/safety-cases-api#read-a-message), use an access token instead of a key.

A Claude Enterprise tenant has one **parent organization** that centralizes identity, SSO, and SCIM for every workload organization beneath it. These workload organizations are the parent’s **linked organizations**.

<Warning>
  **Claude Enterprise parent organizations do not appear in Claude Console (`platform.claude.com`).** The parent carries no workloads, no Claude API keys, and no Admin API keys. Create Compliance Access Keys in claude.ai **Organization settings**, not in Claude Console.
</Warning>

## Set up the Compliance API

Setup starts with enabling the Compliance API. What comes next depends on your organization:

* **Claude Enterprise organizations:** Create a Compliance Access Key in claude.ai. The following steps cover this path from start to finish.
* **Standalone Claude Console organizations on the Claude API:** After the first step, [create a new Admin API key](https://platform.claude.com/docs/en/manage-claude/compliance-api-access#create-an-admin-api-key). Admin API keys reach the [Activity Feed](https://platform.claude.com/docs/en/manage-claude/compliance-activity-feed).
* **Claude Models on Google Cloud (Anthropic managed) and Claude Platform on AWS organizations:** Complete only the first step. You don’t create either key.
* **Linked Claude Console organizations that have accepted the Enterprise Frontier Safeguards and Enterprise Data Controls terms:** Skip these steps. See [Linked Claude Console organizations with Enterprise Frontier Safeguards](https://platform.claude.com/docs/en/manage-claude/compliance-api-access#linked-organizations-with-efs).

Accepting the Enterprise Frontier Safeguards (EFS) and Enterprise Data Controls terms turns on the Compliance API for your organization.

<Warning>
  A Compliance Access Key with `read:compliance_user_data` can read every chat, file, project, and session transcript in every organization that the key covers, including content the primary owner has not seen. A key with `delete:compliance_user_data` can permanently delete chats, files, projects, and code artifacts. Treat Compliance Access Keys like production database credentials: store them in a secrets manager, never in source control or SIEM forwarder configuration. Treat Console Admin API keys the same way.
</Warning>

<Steps>
  <Step title="Enable the Compliance API">
    Enabling the Compliance API starts activity recording and, for Claude Enterprise organizations, transcript capture for [local sessions](https://platform.claude.com/docs/en/manage-claude/compliance-sessions#retrieve-local-sessions) (sessions on users’ machines). Where you enable it depends on how your organization is set up:

    * **Claude Enterprise organizations:** The primary owner enables the Compliance API on the [API settings](https://claude.ai/admin-settings/api-access) page in claude.ai (**API** under **Organization settings**). If your parent organization is enrolled in [Centralized Management](https://support.claude.com/en/articles/18232924-get-started-with-centralized-management), a parent organization owner enables it on the [API keys page of admin.claude.com](https://admin.claude.com/api-keys) instead. Enablement occurs at the parent organization level and cascades to every linked organization, both claude.ai and Claude Console.
    * **Standalone Claude Console organizations:** An organization admin turns on the **Compliance API** toggle on the [Compliance](https://platform.claude.com/data-controls/compliance) page (`platform.claude.com/data-controls/compliance`) in the Claude Console. The change takes effect immediately.
    * **Claude Console organizations linked to a parent organization, without EFS:** There is nothing to turn on in Claude Console. Ask whoever manages your parent organization to enable the Compliance API, or contact your account team.
    * **Claude Platform on AWS organizations:** With the Admin role, [open the Claude Console](https://platform.claude.com/docs/en/build-with-claude/claude-platform-on-aws#using-the-claude-console). Then, turn on the **Compliance API** toggle on the [Compliance](https://platform.claude.com/data-controls/compliance) page. You can also call [Update Compliance Settings](https://platform.claude.com/docs/en/api/organization/compliance_settings/update) with AWS credentials. Either way, your IAM principal needs the `UpdateComplianceSettings` action on `Resource: "*"`.
    * **Claude Models on Google Cloud (Anthropic managed) organizations:** With the `roles/claude.admin` IAM role, [open the Claude Console from the Google Cloud console](https://platform.claude.com/docs/en/build-with-claude/claude-models-on-google-cloud/anthropic-managed#using-the-claude-console). Then, turn on the **Compliance API** toggle on the [Compliance](https://platform.claude.com/data-controls/compliance) page.

    For a Claude Console organization on the Claude API, the **Compliance** page can show a page-not-found error or lack the **Compliance API** section. If so, check that you have the admin role and that your organization has no parent organization. If both are true, your organization might not be eligible for self-service enablement. Contact your account team or [Anthropic support](https://support.claude.com).

    The remaining steps provision Compliance Access Keys, which are available only to organizations that are part of a Claude Enterprise tenant. The following organizations skip those steps after enablement:

    * **Standalone Claude Console organizations on the Claude API:** [Create a new Admin API key](https://platform.claude.com/docs/en/manage-claude/compliance-api-access#create-an-admin-api-key) instead.
    * **Claude Models on Google Cloud (Anthropic managed) organizations:** To read the Activity Feed, send requests to the [base URL without the workspace](https://platform.claude.com/docs/en/build-with-claude/claude-models-on-google-cloud/anthropic-managed#making-requests) with [Google Cloud credentials](https://platform.claude.com/docs/en/build-with-claude/claude-models-on-google-cloud/anthropic-managed#authentication). Append `/v1/compliance/activities` to that URL.
    * **Claude Platform on AWS organizations:** To read the Activity Feed, use [AWS credentials](https://platform.claude.com/docs/en/build-with-claude/claude-platform-on-aws#authentication). The calling principal needs the [`ListComplianceActivities` IAM action](https://platform.claude.com/docs/en/api/claude-platform-on-aws-iam-actions#compliance).
  </Step>

  <Step title="Decide the key’s scope">
    A key’s access is set when it is created. Decide which organizations the key covers:

    * A key for the **parent organization** can access every organization under the parent organization. To create one, follow [Keys under Centralized Management](https://platform.claude.com/docs/en/manage-claude/admin-api-keys#keys-under-centralized-management) instead of the next steps.
    * A key for a **single organization** can access that organization only.
  </Step>

  <Step title="Sign in with the matching role">
    Sign in to claude.ai. The organization’s primary owner or an organization owner can create the key.

    If the **API** page in the next step is not visible, or compliance scopes are unavailable when you create a key, two causes are possible. Either your role cannot create Compliance Access Keys, or the Compliance API has not been enabled for your organization (return to the first step).
  </Step>

  <Step title="Open API settings">
    Go to the [API settings](https://claude.ai/admin-settings/api-access) page in claude.ai (**API** under **Organization settings**) and find the **Keys** section.
  </Step>

  <Step title="Create the key">
    Click **Create key**, name the key, and select one or more scopes from the following table. Click **Create**.

    | Scope | Grants |
    | ----- | ----- |
    | `read:compliance_activities` | Read the Activity Feed. A key covering the parent organization reads events for the parent organization and all linked organizations. |
    | `read:compliance_user_data` | Read user chats, messages, files, projects, session metadata and transcripts, organization users, user preferences, and group members. Together with `read:compliance_org_data`, also read who made a [Security posture attestation](https://platform.claude.com/docs/en/manage-claude/compliance-security-posture/results-reference#who-attested-and-comments), where the endpoint returns it: a user ID. |
    | `delete:compliance_user_data` | Delete user chats, files, projects, and code artifacts. |
    | `read:compliance_org_data` | Read organization metadata (names, types, roles, and groups) and the effective settings in force for organizations under the parent organization. Also read an organization’s [Security posture](https://platform.claude.com/docs/en/manage-claude/compliance-security-posture/results-reference): the current results of most of its security controls, with the attestations that the response shows. User listings and group membership require `read:compliance_user_data`. |

    Through the Admin API, `read:compliance_org_data` also reads your organization’s plugins and plugin marketplaces, including members’ personal plugins and their files (see [Access to members’ plugin files](https://platform.claude.com/docs/en/manage-claude/plugins-api#access-to-members-plugin-files)). It also reads your organization’s connectors and members’ connector requests (in beta). These reads identify members: they carry user IDs, and some carry names and email addresses. See [Read plugins and plugin marketplaces](https://platform.claude.com/docs/en/manage-claude/compliance-org-data#read-plugins-and-plugin-marketplaces) and [Read connectors and connector requests](https://platform.claude.com/docs/en/manage-claude/compliance-org-data#read-connectors-and-connector-requests).

    Choose the smallest scope set that your integration needs:

    * An audit pipeline that reads the Activity Feed only needs `read:compliance_activities`.
    * An eDiscovery tool that reads chats and files but never deletes them does not need `delete:compliance_user_data`.
    * If your workflow both reads and deletes, use **two keys** with separate scopes so a leaked read key cannot delete data.

    Compliance Access Key scopes are immutable after creation. To change scopes, create a new key with the scopes you want, then delete the old one.
  </Step>

  <Step title="Copy and store the secret">
    Copy the displayed secret key (starting with `sk-ant-api01-`) and store it in your secrets manager. The full secret is displayed only once.
  </Step>

  <Step title="Export the key for the examples in this guide">
    Set the key as an environment variable so the shell samples in this guide can read it:

    ```bash
    export ANTHROPIC_COMPLIANCE_ACCESS_KEY=sk-ant-api01-...
    ```
  </Step>
</Steps>

## Create an Admin API key

<Note>
  The Compliance API must already be [enabled for your Claude Console organization](https://platform.claude.com/docs/en/manage-claude/compliance-api-access#set-up-the-compliance-api) before an Admin API key can call the Activity Feed.
</Note>

Follow the steps in [Create a key for a Claude Console organization](https://platform.claude.com/docs/en/manage-claude/admin-api-keys#create-a-key-for-a-claude-console-organization) on the Admin API keys and tokens page. Then, set the key as an environment variable:

```bash
export ANTHROPIC_ADMIN_KEY=sk-ant-admin01-...
```

The distinct variable name keeps the Admin API key from overwriting a Compliance Access Key if you provision both. The cURL examples in this guide read the key from `$ANTHROPIC_COMPLIANCE_ACCESS_KEY`; substitute `$ANTHROPIC_ADMIN_KEY` when calling the [Activity Feed](https://platform.claude.com/docs/en/manage-claude/compliance-activity-feed) with an Admin API key.

A Console Admin API key gets its Compliance API scopes when you create it and never gains more:

| What the key reaches | When you must create the key |
| ----- | ----- |
| The Activity Feed, with `read:compliance_activities` | While the [Compliance API is on](https://platform.claude.com/docs/en/manage-claude/compliance-api-access#set-up-the-compliance-api) for the organization |
| Safety Cases and Safety Notices | While the [Safety Cases API](https://platform.claude.com/docs/en/manage-claude/enterprise-frontier-safeguards/safety-cases-api#get-access) is available to the organization |

An endpoint that needs any other scope returns [403 Forbidden](https://platform.claude.com/docs/en/manage-claude/compliance-errors#403-forbidden).

For the same key’s role in managing your Claude Console organization, see [Admin API](https://platform.claude.com/docs/en/manage-claude/admin-api).

## Linked Claude Console organizations with Enterprise Frontier Safeguards

When a linked Claude Console organization accepts the [EFS and Enterprise Data Controls terms](https://platform.claude.com/docs/en/manage-claude/enterprise-frontier-safeguards/setup-console#get-access), the Compliance API turns on and starts recording its activity. It doesn’t spread to the parent organization or to the other organizations under it. You can’t [turn off the Compliance API](https://platform.claude.com/docs/en/manage-claude/compliance-api-access#turn-off-the-compliance-api) yourself.

To read your organization’s activity, [create a new Console Admin API key](https://platform.claude.com/docs/en/manage-claude/compliance-api-access#create-an-admin-api-key) after you accept the terms. The new key is restricted to your organization, so it can’t read the other organizations under the parent. An older key can fail with [Insufficient scope: Activity Feed](https://platform.claude.com/docs/en/manage-claude/compliance-errors#insufficient-scope-activity-feed) or [Key not restricted to the organization](https://platform.claude.com/docs/en/manage-claude/compliance-errors#key-not-restricted-to-the-organization).

To confirm that the Compliance API is on, open the [Compliance](https://platform.claude.com/data-controls/compliance) page in the Claude Console, where the **Compliance API** toggle is locked on. You can also call the Admin API’s [Get Compliance Settings](https://platform.claude.com/docs/en/api/organization/compliance_settings/retrieve) endpoint with the key. In the response, `state.type` is `enabled`.

### While the parent organization’s Compliance API is off

Only the following Compliance API endpoints work, and only with a credential restricted to your organization:

| Feature | Endpoints |
| ----- | ----- |
| [Activity Feed](https://platform.claude.com/docs/en/manage-claude/compliance-activity-feed), including [Access Transparency](https://platform.claude.com/docs/en/manage-claude/access-transparency) events | `GET /v1/compliance/activities` |
| [Transparency log](https://platform.claude.com/docs/en/manage-claude/access-transparency-log#transparency-log-endpoints) | The endpoints under `/v1/compliance/transparency_log/` |
| [Safety Cases and Safety Notices](https://platform.claude.com/docs/en/manage-claude/enterprise-frontier-safeguards/safety-cases-api#get-access) | The endpoints under `/v1/compliance/review/cases` and `/v1/compliance/review/notices` |
| [Flagged messages](https://platform.claude.com/docs/en/manage-claude/enterprise-frontier-safeguards/safety-cases-api#read-a-message) | `GET /v1/compliance/review/items/{item_id}` |

Every other endpoint, such as those for users, groups, roles, chats, files, and projects, returns an error. A Console Admin API key gets a [403 error](https://platform.claude.com/docs/en/manage-claude/compliance-errors#403-forbidden), because it can’t carry those endpoints’ scopes. A key with the right scopes gets the 400 error [Compliance API not enabled](https://platform.claude.com/docs/en/manage-claude/compliance-errors#compliance-api-not-enabled).

Activities that belong to the parent organization, such as your members’ sign-ins and group changes, aren’t recorded.

### If the parent organization turns on the Compliance API

Activity recording starts for every linked organization. A key for the parent organization can then read your organization’s activities, including earlier ones.

## Check your key’s scopes

To inspect the scopes on a key you already have, use one of the following signals.

* **Key prefix.** The prefix shows the key’s type:

  * `sk-ant-admin01-` is a Console Admin API key. Its scopes depend on [when you created the Admin API key](https://platform.claude.com/docs/en/manage-claude/compliance-api-access#create-an-admin-api-key).
  * `sk-ant-api01-` is an [Enterprise Admin API key](https://platform.claude.com/docs/en/manage-claude/admin-api-keys#create-a-key-for-a-claude-enterprise-organization), with the scopes you selected when you created it. One that holds only Compliance API scopes is also called a Compliance Access Key.

* **Settings UI.** For a Compliance Access Key, open the **Keys** section of the [API settings](https://claude.ai/admin-settings/api-access) page in claude.ai (**API** under **Organization settings**). The **Scopes** column lists each key’s scopes. Console Admin API keys, listed on the [Admin keys](https://platform.claude.com/keys/admin-keys) page (`platform.claude.com/keys/admin-keys`) in the Claude Console, have no selectable scopes.

* **Error responses.** A call that exceeds the key’s scopes returns a 403 with a message in the format `Missing required scopes. Got: [<scopes the key carries>] Needed one of: [<scopes the endpoint accepts>]` (`Needed: [...]` on the delete endpoints). See [Handle Compliance API errors](https://platform.claude.com/docs/en/manage-claude/compliance-errors#403-forbidden) for the full error catalog.

```json
{
  "error": {
    "type": "permission_error",
    "message": "Missing required scopes. Got: ['read:compliance_activities'] Needed one of: ['read:compliance_user_data', 'read:org_audit']"
  }
}
```

## Manage and rotate keys

Delete a Compliance Access Key in the **Keys** section of the [API settings](https://claude.ai/admin-settings/api-access) page in claude.ai (**API** under **Organization settings**). Delete a Console Admin API key from the [Admin keys](https://platform.claude.com/keys/admin-keys) page (`platform.claude.com/keys/admin-keys`) in the Claude Console.

Deleting a key takes effect on the next request: there is no grace period. Compliance Access Keys do not expire on their own.

To rotate a key without an outage:

1. Create a new key with the same scopes.

   * To replace a key that reads other organizations too, see [Keys under Centralized Management](https://platform.claude.com/docs/en/manage-claude/admin-api-keys#keys-under-centralized-management).
   * A Console Admin API key also gets the scopes for Safety Cases if you create it while the Safety Cases API is available.

2. Update your integration to use the new key.

3. Verify the integration succeeds with the new key.

4. Delete the old key.

Pagination cursors stored before a rotation remain valid: cursors are scoped to the organization, not the key.

If a Compliance Access Key or an Admin API key leaks, delete it immediately, audit the [Activity Feed](https://platform.claude.com/docs/en/manage-claude/compliance-activity-feed) for `compliance_api_accessed` activities by the compromised key, and rotate any downstream credentials that the leaked key could reach. Pass `activity_types[]=compliance_api_accessed` to scope the query, then in your client, keep the activities whose `actor.type` is `api_actor` and whose `actor.api_key_id` matches the compromised key; see [Understand the Activity object](https://platform.claude.com/docs/en/manage-claude/compliance-activity-feed#understand-the-activity-object) for the actor schema. An Admin API key’s calls to the Admin API appear under other activity types. To find them, query without that filter, and keep the activities whose `actor.type` is `admin_api_key_actor` and whose `actor.admin_api_key_id` matches the key. This ID has a different prefix from the key’s `api_key_id`.

Some calls to the Compliance API leave no activity in the Activity Feed, including calls that succeed. So finding no `compliance_api_accessed` activity for the key does not show that the key was unused.

## Turn off the Compliance API

<Warning>
  Activity and transcripts that aren’t captured while the Compliance API is off can’t be recovered later.
</Warning>

To turn off the Compliance API, use the same **Compliance API** toggle as in [Set up the Compliance API](https://platform.claude.com/docs/en/manage-claude/compliance-api-access#set-up-the-compliance-api). Turning it off affects each kind of data differently:

| Data | While the Compliance API is off | After it’s back on |
| ----- | ----- | ----- |
| [Activity Feed](https://platform.claude.com/docs/en/manage-claude/compliance-activity-feed) events | New activity isn’t recorded. Earlier events aren’t deleted. | Recording resumes from that point. |
| [Access Transparency](https://platform.claude.com/docs/en/manage-claude/access-transparency) events, if your organization is enrolled | Events are recorded, but you can’t read them. | The Activity Feed returns them. |
| [Local session](https://platform.claude.com/docs/en/manage-claude/compliance-sessions#retrieve-local-sessions) transcripts, for Claude Enterprise organizations | Transcript content isn’t captured. | Capture resumes from that point. |
| Plugins, connectors, and connector requests | Keys can’t use `read:compliance_org_data` to read them through the Admin API. | Keys can read them again. |

A Claude Console organization with [Enterprise Frontier Safeguards](https://platform.claude.com/docs/en/manage-claude/enterprise-frontier-safeguards/overview) can’t turn off the Compliance API itself, because Safety Cases and Access Transparency need it. Turning it off for a parent organization leaves it on for [linked Claude Console organizations with Enterprise Frontier Safeguards](https://platform.claude.com/docs/en/manage-claude/compliance-api-access#linked-organizations-with-efs).

If you can’t turn off the Compliance API, ask your Anthropic account team or [Anthropic support](https://support.claude.com).

## Next steps

<CardGroup cols={2}>
  <Card title="Query the Activity Feed" href="https://platform.claude.com/docs/en/manage-claude/compliance-activity-feed">
    Read organization-wide activity events with any key that has `read:compliance_activities`.
  </Card>

  <Card title="Retrieve and delete chats, files, and projects" href="https://platform.claude.com/docs/en/manage-claude/compliance-content-data">
    Use a Compliance Access Key with `read:compliance_user_data` to retrieve claude.ai chats, files, and projects, and `delete:compliance_user_data` to delete them.
  </Card>

  <Card title="Retrieve session transcripts" href="https://platform.claude.com/docs/en/manage-claude/compliance-sessions">
    Use a Compliance Access Key with `read:compliance_user_data` to list the sessions your users run in Claude apps and agents, such as Cowork and Claude Code, and retrieve their transcripts.
  </Card>
</CardGroup>
