---
title: Handle Compliance API errors
url: https://platform.claude.com/docs/en/manage-claude/compliance-errors
description: Compliance API error responses by HTTP status code, with the cause and fix for each.
---

<Note>
  To enable the Compliance API, see [Set up the Compliance API](https://platform.claude.com/docs/en/manage-claude/compliance-api-access).
</Note>

This page lists common Compliance API error responses by HTTP status code, with the cause and the fix for each.

The Compliance API returns errors in the standard format described in [Claude API errors](https://platform.claude.com/docs/en/api/errors): a non-2xx status code, a `request-id` response header, and a JSON body with an `error` object containing `type` and `message`. Include the `request-id` header value when you escalate to support.

```json
{
  "error": {
    "type": "permission_error",
    "message": "Missing required scopes. Got: ['read:compliance_activities'] Needed one of: ['read:compliance_user_data', 'read:org_audit']"
  }
}
```

On this page, local sessions run on users’ machines and remote sessions run in the cloud; see [Retrieve session transcripts](https://platform.claude.com/docs/en/manage-claude/compliance-sessions).

Match on the HTTP status code and `error.type`, not on the message string. Messages are stable enough to copy into runbooks but might be reworded over time; the status codes and type values are part of the API contract. A few responses that share a status code and type are told apart by an error code in `error.details.error_code` when the response carries one, and otherwise by their message; each is called out where it applies.

The following table tells you whether to retry. Each section that follows shows the verbatim error body and the fix.

| Status | Retry? | When |
| ----- | ----- | ----- |
| [400 Bad Request](https://platform.claude.com/docs/en/manage-claude/compliance-errors#400-bad-request) | No | Fix the request, or enable the Compliance API if the message says it is not enabled, then resend. If `error.details.error_code` is `transcript_page_read_limit_exceeded` (the message says a page of a session’s transcript is too large to read), do not resend the same request; [Transcript page too large](https://platform.claude.com/docs/en/manage-claude/compliance-errors#transcript-page-too-large) says what to do instead. If that code is `api_key_not_restricted_to_organization`, create a new key, as [Key not restricted to the organization](https://platform.claude.com/docs/en/manage-claude/compliance-errors#key-not-restricted-to-the-organization) says. |
| [401 Unauthorized](https://platform.claude.com/docs/en/manage-claude/compliance-errors#401-unauthorized) | No | The key is not recognized, has been deactivated, or has expired; re-enable or replace it, then resend. |
| [403 Forbidden](https://platform.claude.com/docs/en/manage-claude/compliance-errors#403-forbidden) | No | Create a key that carries the missing scope or use the right key type, then resend. For a 403 from a project or file delete, see also [Delete refused by organization settings](https://platform.claude.com/docs/en/manage-claude/compliance-errors#delete-refused-by-organization-settings). |
| [404 Not Found](https://platform.claude.com/docs/en/manage-claude/compliance-errors#404-not-found) | Usually no | A message that names a resource usually means it was deleted or never existed; remove it from your queue. For the exceptions, see [404s that mean something else](https://platform.claude.com/docs/en/manage-claude/compliance-errors#404-not-found). |
| [409 Conflict](https://platform.claude.com/docs/en/manage-claude/compliance-errors#409-conflict) | No | The request conflicts with the resource’s current state; resolve the conflict (such as detaching child resources), then retry. |
| [429 Too Many Requests](https://platform.claude.com/docs/en/manage-claude/compliance-errors#429-too-many-requests) | Yes, after `retry-after` | Wait the seconds in `retry-after`, then retry; do not advance your cursor. |
| [500 Internal Server Error](https://platform.claude.com/docs/en/manage-claude/compliance-errors#500-internal-server-error) | Depends on `x-should-retry` | Check the `x-should-retry` response header before retrying. |
| [502, 503, 504, 529](https://platform.claude.com/docs/en/manage-claude/compliance-errors#500-internal-server-error) | Yes, with backoff | These errors are transient. Retry with exponential backoff, but not when `x-should-retry` is `false`. For the exceptions, see [Local sessions temporarily unavailable](https://platform.claude.com/docs/en/manage-claude/compliance-errors#local-sessions-temporarily-unavailable), [Delete not run](https://platform.claude.com/docs/en/manage-claude/compliance-errors#delete-not-run), and [Security posture errors](https://platform.claude.com/docs/en/manage-claude/compliance-security-posture/results-reference#handle-errors). |

## 400 Bad Request

The request was syntactically valid, but the server rejected a parameter or a header, or the Compliance API is not enabled for the organization. Fix the cause named in the message and resend. One 400 is different: [Transcript page too large](https://platform.claude.com/docs/en/manage-claude/compliance-errors#transcript-page-too-large). The local session messages endpoint can return it for a page of a very large session, even when every parameter is valid. The entry for that error says what to do instead of resending.

### Compliance API not enabled

**Type:** `invalid_request_error`

```text wrap
Compliance API is not enabled for this organization
```

**Cause:** The key is valid, but the Compliance API is not enabled for the organization or parent organization the key belongs to. Every endpoint returns this response until the API is enabled, and again if an administrator turns the API off.

The exception is a [linked Claude Console organization with Enterprise Frontier Safeguards](https://platform.claude.com/docs/en/manage-claude/compliance-api-access#linked-organizations-with-efs). While its parent organization’s Compliance API is off, the endpoints listed there keep working for it.

**Fix:** Enable the Compliance API by following [Set up the Compliance API](https://platform.claude.com/docs/en/manage-claude/compliance-api-access#set-up-the-compliance-api), then resend the request.

### Key not restricted to the organization

**Type:** `invalid_request_error`

**Error code:** `api_key_not_restricted_to_organization`, returned in `error.details.error_code`

```text wrap
The Compliance API is on for this organization and off for its parent organization, and this key is not restricted to this organization. Create a new key restricted to this organization.
```

**Cause:** The key was created in a [linked Claude Console organization with Enterprise Frontier Safeguards](https://platform.claude.com/docs/en/manage-claude/compliance-api-access#linked-organizations-with-efs) before the Compliance API turned on for that organization alone. Such a key can cover every organization under the parent.

**Fix:** [Create a new Console Admin API key](https://platform.claude.com/docs/en/manage-claude/compliance-api-access#create-an-admin-api-key) in that organization, then resend the request. The new key is restricted to that organization.

### Missing or invalid version header

**Type:** `invalid_request_error`

```text wrap
anthropic-version: header is required
```

```text wrap
anthropic-version: "2026-10" is not a valid version
```

**Cause:** The first message means that the request omits the `anthropic-version` header. Only some endpoints return this message, such as the [Security posture endpoint](https://platform.claude.com/docs/en/manage-claude/compliance-security-posture/results-reference#request). For what the other endpoints do, see [Versioning](https://platform.claude.com/docs/en/manage-claude/compliance-api#versioning). The second message means that the value is empty or is not an available version. Every endpoint returns this message, which repeats the value sent.

**Fix:** On every request, set `anthropic-version` to a version listed in [API versions](https://platform.claude.com/docs/en/api/versioning).

### Unknown query parameter

**Type:** `invalid_request_error`

```text wrap
Unknown query parameter: 'created_at[gte]'. Did you mean 'created_at.gte'?
```

**Cause:** The request included a query parameter that the endpoint does not define; the Compliance API rejects unrecognized parameters rather than ignoring them. The message names the parameter and, for near misses such as bracket notation in place of a dot or a missing `[]` suffix, suggests the defined name.

**Fix:** Use the parameter names shown on the endpoint’s [Compliance API reference](https://platform.claude.com/docs/en/api/compliance) page. Range filters use dot notation (for example, `created_at.gte`), array filters take a `[]` suffix (for example, `activity_types[]`), and the pagination parameters are `after_id`, `before_id`, or `page`, depending on the endpoint. The [Safety Cases API](https://platform.claude.com/docs/en/manage-claude/enterprise-frontier-safeguards/safety-cases-api) is the exception: its range filters use brackets (for example, `updated_at[gte]`).

### Invalid parameter value

**Type:** `invalid_request_error`

```text wrap
limit: Input should be less than or equal to 1000
```

```text wrap
created_at.gte: Input should be a valid datetime or date, invalid character in year
```

```text wrap
activity_types[].0: Input is not one of the permitted values.
```

**Cause:** A query parameter’s value failed validation. The message starts with the parameter name (followed by the element’s position for an array parameter), then states the constraint that failed. Three common cases are shown: a `limit` above the endpoint’s maximum (the number in the message is that endpoint’s maximum), a `created_at.*` or `updated_at.*` value that cannot be parsed as a date or timestamp, and an `activity_types[]` value that is not a supported activity type.

**Fix:** Correct the parameter named in the message. Each list endpoint has its own `limit` range; see the parameter constraints on the corresponding [Compliance API reference](https://platform.claude.com/docs/en/api/compliance) page. Send timestamps in RFC 3339 format with an explicit UTC offset, for example, `2024-03-01T00:00:00Z` or `2024-03-01T00:00:00+00:00`; the local session list rejects a timestamp without an offset (`created_at.gte: Input should have timezone info`). For the supported `activity_types[]` values, see [Query compliance activities](https://platform.claude.com/docs/en/api/compliance/activities/list).

The local session list (`GET /v1/compliance/apps/sessions/local`) also returns a 400 `invalid_request_error` when you supply a lower bound (`created_at.gte` or `created_at.gt`) and an upper bound (`created_at.lt` or `created_at.lte`) and the upper bound is not after the lower bound. Equal bounds are allowed only for `created_at.gte` with `created_at.lte`. The message names the two parameters, for example:

```text wrap
created_at.lt must be strictly after created_at.gte.
```

```text wrap
created_at.lte must be at or after created_at.gte.
```

Send an upper bound later than the lower bound, or omit one of the bounds.

The session transcript endpoints (`GET /v1/compliance/apps/sessions/local/{session_id}/messages` and `GET /v1/compliance/apps/sessions/remote/{session_id}/messages`) validate their truncation parameters the same way: `tool_use_input_max_bytes` and `tool_result_max_bytes` each accept a positive byte count or `-1` (the server maximum), so a value such as `0` returns the same 400 `invalid_request_error`.

### Invalid pagination cursor

**Type:** `invalid_request_error`

```text wrap
Invalid activity_id format: 'activity_invalid123'
```

```text wrap
Invalid pagination cursor for 'after_id'
```

**Cause:** A pagination cursor could not be decoded. On the Activity Feed, an `after_id` or `before_id` value that is neither a cursor the API issued nor a well-formed activity ID returns the first body, which echoes the value sent. On the chat and chat message endpoints, an `after_id` or `before_id` value that cannot be decoded returns the second body, which names the parameter.

**Fix:** Treat pagination cursors as opaque strings. Always copy the `first_id` or `last_id` value returned by the previous page; stop when `has_more` is `false`. Do not construct cursors from object IDs.

The directory, project, and session endpoints (organizations, users, roles, role permissions, groups, group members, projects, project attachments, local and remote sessions, and session messages) paginate with an opaque `page` token rather than `after_id` and `before_id`. The same advice applies: pass the `next_page` value from the previous response unchanged, and stop when `has_more` is `false` (or, on the session endpoints, which return no `has_more`, when `next_page` is `null`). A malformed `page` token returns the same 400 `invalid_request_error` as a malformed `after_id` or `before_id`, with a message specific to the endpoint.

The two paginated local session endpoints (the list and the messages endpoint) return the following 400 `invalid_request_error` for any `page` value they cannot decode. Examples include a token truncated or altered after you stored it, and one issued by a different endpoint or under a different parent organization. On the local session messages endpoint (`GET /v1/compliance/apps/sessions/local/{session_id}/messages`), each `page` cursor is also bound to the session and `order` it was issued for, so a cursor issued for a different session or sort order returns the same body:

```text wrap
The page parameter is not a valid cursor for this request.
```

Cursors on the messages endpoint also expire 24 hours after the walk (one pass through the pages) began. An expired cursor returns:

```text wrap
The page cursor has expired. Restart the walk without a page parameter; results will reflect the current retention boundary.
```

For the first body, resend the unmodified `next_page` value from the previous response to the endpoint and session that issued it. For an expired cursor, restart without a `page` parameter; the new walk reflects the retention boundary in effect when it starts, so messages that aged out of the retention period in the meantime are no longer returned (see [Retrieve a local session transcript](https://platform.claude.com/docs/en/manage-claude/compliance-sessions#retrieve-a-local-session-transcript)).

### Invalid project filter

**Type:** `invalid_request_error`

```text wrap
project_ids[] holds a value that is not a valid project id.
```

```text wrap
project_ids[] does not take this kind of project yet. Each session names its project in claude_project_id.
```

```text wrap
project_ids[] cannot be combined with user_ids[].
```

```text wrap
project_ids[] requires exactly one organization_ids[] value.
```

```text wrap
The projects in project_ids[] have too many sessions to list by project. Send fewer projects, or list without project_ids[]: each session names its project in claude_project_id.
```

**Cause:** `GET /v1/compliance/apps/sessions/remote` was called with a `project_ids[]` filter that it cannot apply. The second body means that a value is the ID of a classic project. The filter takes only the IDs of projects in the new projects experience. The last body means that the named projects together hold more than 5,000 sessions. When the request names one project, the second sentence of that body starts with `List without project_ids[]`.

**Fix:** Follow the rules in [List a project’s sessions](https://platform.claude.com/docs/en/manage-claude/compliance-sessions#list-a-projects-sessions). Two of the bodies have their own fix:

* For the second body, list without the filter. Match on each session’s `claude_project_id`.
* For the last body, do the same, or send fewer projects.

The list without the filter leaves out some sessions, as that section explains.

### Invalid remote session order or filter

**Type:** `invalid_request_error`

```text wrap
order_by=updated_at requires updated_at.gte or updated_at.gt, and allows no other filter except organization_ids[].
```

```text wrap
With order_by=updated_at, updated_at.gte or updated_at.gt must be within the last 30 days. To read older sessions, use order_by=created_at.
```

```text wrap
updated_at filters require order_by=updated_at, which takes updated_at.gte and updated_at.gt.
```

**Cause:** `GET /v1/compliance/apps/sessions/remote` was called with a filter that its `order_by` value does not allow. Or it was called with `order_by=updated_at` and no `updated_at.gte` or `updated_at.gt`, or with a first-page bound more than 30 days ago.

**Fix:** Follow the rules in [Poll for sessions with new activity](https://platform.claude.com/docs/en/manage-claude/compliance-sessions#poll-for-sessions-with-new-activity). To read older sessions, list in the default order. Upper bounds (`updated_at.lt` and `updated_at.lte`) are not available.

### Invalid file ID

**Type:** `invalid_request_error`

```text wrap
Invalid claude_gen_file_id format: 'claude_chat_01H5CWunD7RpVJ5bHa8RCkja'
```

```text wrap
Invalid claude_file_id format: 'claude_gen_file_01TbR8wAcCeFhJkLnPqStUvX'
```

**Cause:** The ID in the path is not in the form the endpoint accepts:

* **Generated-file endpoints** (`/v1/compliance/apps/chats/generated-files/*`) return the first body. They accept every ID in a chat message’s `generated_files` array.
* **File endpoints** (`/v1/compliance/apps/chats/files/*`) return the second body. They accept the IDs in the `files` array and the IDs of project files, including `claude_proj_file_...` IDs. Of the two ID forms in `generated_files`, they accept `claude_file_...` and reject `claude_gen_file_...`.

**Fix:** Follow the step that matches your request:

* **Getting content or metadata:** Send every ID from `generated_files` to the generated-file endpoints. For other IDs, see [Retrieve files and artifacts](https://platform.claude.com/docs/en/manage-claude/compliance-content-data#retrieve-files-and-artifacts).
* **Deleting a generated file:** You can’t delete a file with a `claude_gen_file_...` ID on its own. For a file with a `claude_file_...` ID, follow the steps in [Content that remains after a delete](https://platform.claude.com/docs/en/manage-claude/compliance-content-data#content-that-remains-after-a-delete).
* **Already using the right endpoint:** The ID was truncated or altered. Copy it again from the response that returned it.

### Transcript page too large

**Type:** `invalid_request_error`

**Error code:** `transcript_page_read_limit_exceeded`, returned in `error.details.error_code`

```text wrap
This page of the session's transcript is too large to read, and retrying will not help. If you are reading newest first (order=desc), read this session oldest first instead: omit the order and page parameters, then follow next_page.
```

**Cause:** `GET /v1/compliance/apps/sessions/local/{session_id}/messages` can return this error for a page of a very large session. Only this endpoint returns this error. It shares the `invalid_request_error` type with the other 400s, so identify it by its error code, not by the message text, which might be reworded.

**Fix:** Do not retry the request. If it used `order=desc`, read that session oldest first instead:

* Restart the session’s walk (one pass through its pages; see [Retrieve a local session transcript](https://platform.claude.com/docs/en/manage-claude/compliance-sessions#retrieve-a-local-session-transcript)) without `order` (or with `order=asc`) and without `page`, and follow `next_page` until it is `null`. Messages you already stored from the newest-first read keep the same `id`, so deduplicate on `id`.
* Set your client’s request timeout to at least 5 minutes for this walk.
* Lowering `limit` is not a reliable way to avoid this error.

If an oldest-first request returns this error, do not retry it either. Keep the pages you have already read, record the session as incomplete, continue with the rest of your export, and contact your Anthropic representative with the `request-id` response header.

## 401 Unauthorized

The request carried a Compliance Access Key (`sk-ant-api01-...`) or Admin API key (`sk-ant-admin01-...`) that does not authenticate. A request that carries no key, or a key of another type, returns a 404 ([Request not authenticated](https://platform.claude.com/docs/en/manage-claude/compliance-errors#request-not-authenticated)) instead on every endpoint except organization settings and Security posture. A valid key with the wrong scopes returns [403 Forbidden](https://platform.claude.com/docs/en/manage-claude/compliance-errors#403-forbidden).

A flagged message read that sends an access token needs no key. It returns a 401 error when the token is invalid, expired, or revoked. For the fix, see [A message read returns a 401 error](https://platform.claude.com/docs/en/manage-claude/enterprise-frontier-safeguards/safety-cases-api-troubleshooting#read-401).

### Invalid, deactivated, or expired API key

**Type:** `authentication_error`

```text wrap
API key is invalid.
```

```text wrap
API key has been deactivated.
```

```text wrap
API key has expired.
```

**Cause:** `API key is invalid.` means the value sent does not match a usable key, for example because it was truncated or altered when it was stored. `API key has been deactivated.` means the key has been disabled or deleted. `API key has expired.` means a Console Admin API key’s expiration date has passed; Compliance Access Keys are not created with one.

**Fix:** Handle each message as follows:

* For `API key is invalid.`, compare the value your client sends with the secret you stored when you created the key. The full secret is shown only once, so if your stored copy is wrong, create a new key.
* For `API key has been deactivated.`, re-enable the key if it was only disabled. Re-enable a Compliance Access Key on the [API settings](https://claude.ai/admin-settings/api-access) page in claude.ai (**API** under **Organization settings**). Re-enable a Console Admin API key on the [Admin keys](https://platform.claude.com/keys/admin-keys) page (`platform.claude.com/keys/admin-keys`) in the Claude Console. If your parent organization is enrolled in [Centralized Management](https://support.claude.com/en/articles/18232924-get-started-with-centralized-management), a parent organization owner re-enables a key that works across all organizations. The owner does this on the [API keys page of admin.claude.com](https://admin.claude.com/api-keys). A deleted key cannot be restored, so create a new key.
* For `API key has expired.`, create a new key.

To switch your integration to a new key, see [Manage and rotate keys](https://platform.claude.com/docs/en/manage-claude/compliance-api-access#manage-and-rotate-keys).

## 403 Forbidden

The key in `x-api-key` is valid but does not carry a scope the endpoint accepts. The verbatim message shows the key’s scopes and the scopes the endpoint accepts, so you can check them without opening the Claude Console or claude.ai:

* **`Got:`** The key carries these scopes.
* **`Needed one of:`** A read endpoint accepts any one of these scopes.
* **`Needed:`** A delete endpoint requires this scope.

On a read endpoint, the `Needed one of:` list also includes `read:org_audit`. This read-only audit scope covers every Compliance API read endpoint (see [Enterprise Admin API key scopes](https://platform.claude.com/docs/en/manage-claude/enterprise-admin-api-key-scopes#across-several-apis)).

A Compliance Access Key’s scopes can’t change after it’s created. To add a scope, create a new key.

A standalone Claude Console organization is one with no parent organization. It cannot create a Compliance Access Key, so fixes that require one do not apply to it. With a Console Admin API key created while the Compliance API was enabled, it can query the Activity Feed.

On the Safety Cases API, the fix depends on what you requested:

* **Safety Cases:** Create a [Console Admin API key](https://platform.claude.com/docs/en/manage-claude/compliance-api-access#create-an-admin-api-key) while that API is available to your organization. An earlier key gets a 403 error.
* **A flagged message:** This error can have other causes and messages. See [A message read returns a 403 error](https://platform.claude.com/docs/en/manage-claude/enterprise-frontier-safeguards/safety-cases-api-troubleshooting#read-403).

On a project in the new projects experience, the project and file deletes can also return a 403 that is not about scope. It usually carries an error code. See [Delete refused by organization settings](https://platform.claude.com/docs/en/manage-claude/compliance-errors#delete-refused-by-organization-settings).

### Insufficient scope: Activity Feed

**Type:** `permission_error`

```text wrap
Missing required scopes. Got: ['read:compliance_user_data'] Needed one of: ['read:compliance_activities', 'read:org_audit']
```

**Cause:** A key without `read:compliance_activities` was used to call `GET /v1/compliance/activities`. There are two common paths to this error:

* A Compliance Access Key (`sk-ant-api01-...`) was created without the `read:compliance_activities` scope.
* A Claude Console Admin API key (`sk-ant-admin01-...`) was created while the Compliance API was not enabled for the organization. Keys created while the Compliance API was not enabled do not carry the scope; see [Set up the Compliance API](https://platform.claude.com/docs/en/manage-claude/compliance-api-access#set-up-the-compliance-api).

**Fix:** Compliance Access Key scopes are immutable after creation. Create a new key that includes `read:compliance_activities`, or use a Claude Console Admin API key. See [Which key do you need?](https://platform.claude.com/docs/en/manage-claude/compliance-api-access#which-key-do-you-need) for the conditions under which an Admin API key carries this scope.

### Insufficient scope: organization data

**Type:** `permission_error`

```text wrap
Missing required scopes. Got: ['read:compliance_user_data'] Needed one of: ['read:compliance_org_data', 'read:org_audit']
```

**Cause:** A key without `read:compliance_org_data` was used to call an organizations, roles, groups, or effective-settings endpoint, or the Security posture endpoint. There are two common paths to this error:

* A Compliance Access Key (`sk-ant-api01-...`) was created without the `read:compliance_org_data` scope.
* A Console Admin API key (`sk-ant-admin01-...`) was used. A key created on the [Admin keys](https://platform.claude.com/keys/admin-keys) page in the Claude Console can’t hold `read:compliance_org_data`, so it can’t read organization metadata.

**Fix:** [Create a new Compliance Access Key](https://platform.claude.com/docs/en/manage-claude/compliance-api-access#set-up-the-compliance-api) with `read:compliance_org_data` selected.

### Retired scope: organization settings

**Type:** `permission_error`

```text wrap
Missing required scopes. Got: ['read:compliance_org_settings'] Needed one of: ['read:compliance_org_data', 'read:org_audit']
```

**Cause:** The `read:compliance_org_settings` scope is retired and does not authorize any request. `GET /v1/compliance/organizations/{organization_id}/settings` requires `read:compliance_org_data`, the same scope as the other organization endpoints. A Compliance Access Key that carries only `read:compliance_org_settings` returns this error on every call to the settings endpoint. You cannot select or grant the retired scope when you create a key.

**Fix:** Compliance Access Key scopes are immutable after creation. [Create a new Compliance Access Key](https://platform.claude.com/docs/en/manage-claude/compliance-api-access#set-up-the-compliance-api) with `read:compliance_org_data` selected, update your integration to use it, then delete the old key. A key that already carries `read:compliance_org_data` is unaffected by the retirement.

### Insufficient scope: user data

**Type:** `permission_error`

```text wrap
Missing required scopes. Got: ['read:compliance_activities'] Needed one of: ['read:compliance_user_data', 'read:org_audit']
```

**Cause:** A key without `read:compliance_user_data` was used to call a chats, messages, files, artifacts, projects, sessions, organization users, user preferences, or group-members endpoint. There are two common paths to this error:

* A Compliance Access Key (`sk-ant-api01-...`) was created without the `read:compliance_user_data` scope.
* A Console Admin API key (`sk-ant-admin01-...`) was used. A key created on the [Admin keys](https://platform.claude.com/keys/admin-keys) page in the Claude Console can’t hold `read:compliance_user_data`.

**Fix:** Use a [Compliance Access Key](https://platform.claude.com/docs/en/manage-claude/compliance-api-access#set-up-the-compliance-api) created in claude.ai with `read:compliance_user_data` selected. If the request really should be Activity Feed only, point the Admin API key at `GET /v1/compliance/activities` instead.

### Insufficient scope: delete

**Type:** `permission_error`

```text wrap
Missing required scopes. Got: ['read:compliance_user_data'] Needed: ['delete:compliance_user_data']
```

**Cause:** A Compliance Access Key without `delete:compliance_user_data` was used to call a `DELETE` endpoint on chats, files, projects, or code artifacts.

**Fix:** [Create a new Compliance Access Key](https://platform.claude.com/docs/en/manage-claude/compliance-api-access#set-up-the-compliance-api) with `delete:compliance_user_data` selected. The delete scope is separate from `read:compliance_user_data` so that read-only audit keys cannot delete content.

### Delete refused by organization settings

**Type:** `permission_error`

**Error code:** `organization_requires_own_api_key` or `organization_compliance_restricted`, returned in `error.details.error_code`

```text wrap
The project's organization has compliance settings under which only an API key created in that organization can delete this kind of project. Nothing was deleted.
```

```text wrap
One of the organizations your API key reaches has compliance settings that do not allow this kind of project to be deleted through the Compliance API, so this request cannot tell whether the project exists. Nothing was deleted.
```

**Cause:** An organization’s compliance settings, not the key’s scopes, blocked the delete. This can happen with either of these calls:

* `DELETE /v1/compliance/apps/projects/{project_id}` on a project in the new projects experience
* `DELETE /v1/compliance/apps/chats/files/{claude_file_id}` on one of that project’s files

The bodies shown are the project delete’s. The file delete words them differently, so identify each response by its error code.

A 403 with no error code can have a message that begins `Your API key can delete this kind of`. It means that the key can delete only in its own organization, which does not hold the project.

Where a key can delete projects in the new projects experience depends on the key:

* A Compliance Access Key created in claude.ai after June 2026 deletes them only in the organization it was created in.
* Keys [created at admin.claude.com](https://platform.claude.com/docs/en/manage-claude/admin-api-keys#keys-under-centralized-management) and most older keys that work across all organizations can delete them in any organization under your parent organization.

**Fix:** Handle each response as follows:

* For `organization_requires_own_api_key`, send the request with a [Compliance Access Key](https://platform.claude.com/docs/en/manage-claude/compliance-api-access#set-up-the-compliance-api) that covers only the project’s organization.
* For `organization_compliance_restricted`, do not retry. If you need the content deleted, contact your Anthropic representative.
* For the 403 with no error code, send the request with a key that covers only the project’s organization.

The `organization_compliance_restricted` response and the 403 with no error code can also come after an earlier call deleted the project. To check whether it is gone, see [Delete a project or file in the new projects experience](https://platform.claude.com/docs/en/manage-claude/compliance-content-data#delete-a-project-or-file-in-the-new-projects-experience).

## 404 Not Found

A 404 whose message names a resource or a resource type means the ID in the path does not exist or was already deleted. Compliance API deletes are permanent, so a 404 on a previously known ID usually means the content is gone. A Compliance API delete call or a retention policy removed it. For a file or artifact, a user might instead have deleted its chat in claude.ai.

These 404s mean something else:

* **Bare `Not found`:** The request did not authenticate, or the path does not exist. Any endpoint can return it, list endpoints included. See [Request not authenticated](https://platform.claude.com/docs/en/manage-claude/compliance-errors#request-not-authenticated).
* **Bare `Not found` from the Security posture endpoint:** It does not mean that the request did not authenticate. The [Security posture results reference](https://platform.claude.com/docs/en/manage-claude/compliance-security-posture/results-reference#handle-errors) lists its causes.
* **`Local sessions are not available.`:** Every local session call returns it, the list included, while the endpoints are unavailable to your parent organization. It does not depend on the session ID and can be temporary. Keep your queued IDs, and see [Local session not found](https://platform.claude.com/docs/en/manage-claude/compliance-errors#local-session-not-found).
* **404 from a `pending` remote session’s messages endpoint:** A session still being provisioned has no transcript yet. Its messages endpoint returns 404 until the session starts. See [Remote session not found](https://platform.claude.com/docs/en/manage-claude/compliance-errors#remote-session-not-found).
* **A file in the new projects experience:** An ID from before the file’s last save usually returns 404 while the file remains. See [File not found](https://platform.claude.com/docs/en/manage-claude/compliance-errors#file-not-found).
* **A project in the new projects experience:** The API doesn’t return every such project, so a 404 doesn’t prove that the project or its files are gone. See [Delete a project or file in the new projects experience](https://platform.claude.com/docs/en/manage-claude/compliance-content-data#delete-a-project-or-file-in-the-new-projects-experience).

The activity-type strings cited in each Fix, such as `claude_chat_created`, are values you can pass to the Activity Feed `activity_types[]` filter. For every supported value, see [Query compliance activities](https://platform.claude.com/docs/en/api/compliance/activities/list).

### Request not authenticated

**Type:** `not_found_error`

```text wrap
Not found
```

**Cause:** The request did not carry a credential the Compliance API accepts. Either you sent no API key, or the key is not a Compliance Access Key (`sk-ant-api01-...`) or Console Admin API key (`sk-ant-admin01-...`). For example, a Developer API key (`sk-ant-api03-...`) does not work.

The status, type, and message are the same as for a path that does not exist. They do not depend on the endpoint or any resource ID. List endpoints such as `GET /v1/compliance/activities` return this body too. Two endpoints answer these requests with 401 `authentication_error`: `GET /v1/compliance/organizations/{organization_id}/settings` and the Security posture endpoint, `GET /v1/compliance/organizations/{organization_id}/security_posture`. On every endpoint, a Compliance Access Key or Console Admin API key that does not authenticate returns [401 Unauthorized](https://platform.claude.com/docs/en/manage-claude/compliance-errors#401-unauthorized) instead.

**Fix:** Follow the step for your case:

* **Missing or wrong key:** Send the key in the `x-api-key` header and check that it starts with `sk-ant-api01-` or `sk-ant-admin01-`. See [Which key do you need?](https://platform.claude.com/docs/en/manage-claude/compliance-api-access#which-key-do-you-need) for the key types.
* **Flagged message read:** Instead of a key, send an [access token for flagged messages](https://platform.claude.com/docs/en/manage-claude/enterprise-frontier-safeguards/safety-cases-api#read-a-message). For other causes, see [Every message read returns a 404 error](https://platform.claude.com/docs/en/manage-claude/enterprise-frontier-safeguards/safety-cases-api-troubleshooting#every-read-404).
* **`Not found` on one path while others succeed:** If the header and key are right, check that path against the [Compliance API reference](https://platform.claude.com/docs/en/api/compliance).
* **Security posture endpoint:** See [Errors in the Security posture results reference](https://platform.claude.com/docs/en/manage-claude/compliance-security-posture/results-reference#handle-errors) instead.
* **Transparency log endpoints:** With a valid key, a bare `Not found` can mean that there is no log this key can read. See [Errors in the transparency log guide](https://platform.claude.com/docs/en/manage-claude/access-transparency-log#errors).
* **[Claude Models on Google Cloud (Anthropic managed)](https://platform.claude.com/docs/en/build-with-claude/claude-models-on-google-cloud/anthropic-managed) and [Claude Platform on AWS](https://platform.claude.com/docs/en/build-with-claude/claude-platform-on-aws):** Use the platform’s credentials instead of a key. See [How the Compliance API works](https://platform.claude.com/docs/en/manage-claude/compliance-api#how-the-compliance-api-works).

### Chat not found

**Type:** `not_found_error`

```text wrap
Chat conversation not found: 'claude_chat_01H5CWunD7RpVJ5bHa8RCkja'
```

**Cause:** The chat ID in the path does not match a chat readable through the Compliance API. The chat might have been hard-deleted through a previous Compliance API call or removed by your organization’s retention policy, or it might belong to an organization the calling key cannot read. Chats that a user deleted in claude.ai do not return 404; they remain readable, with `deleted_at` populated, but without their message content.

**Fix:** Confirm the chat ID against a recent `claude_chat_created` or `claude_chat_viewed` activity. If the activity is recent and the read still fails, the chat has been hard-deleted (through this API or by retention-policy expiry) or belongs to an organization outside your key’s scope.

### File not found

**Type:** `not_found_error`

```text wrap
File not found: 0d3b8f72-6c1e-4a59-b2de-7f4c9a1e5b60
```

```text wrap
No file is found with the provided id.
```

**Cause:** The file ID does not exist in an organization your key can read, or the file has been deleted. Deleting a chat in claude.ai usually also deletes the files attached to it, although the chat itself remains listed. For exceptions, see [Content that remains after a delete](https://platform.claude.com/docs/en/manage-claude/compliance-content-data#content-that-remains-after-a-delete).

The body depends on the ID kind:

* **`claude_file_...` ID:** The first body, from both the file endpoints and the generated-file endpoints. It identifies the file by its underlying UUID rather than by the ID sent in the request.
* **`claude_proj_file_...` ID:** The second body. Each save gives the file a new ID, so an ID from before the last save usually returns this body even though the file remains.

**Fix:** Follow the first step that matches your ID:

* **ID from `generated_files`:** Follow the fix in [Generated file or artifact not found](https://platform.claude.com/docs/en/manage-claude/compliance-errors#generated-file-or-artifact-not-found).
* **`claude_proj_file_...` ID:** List the project’s attachments with `GET /v1/compliance/apps/projects/{project_id}/attachments` to find the file’s current ID.
* **`claude_file_...` ID:** Reconcile against recent `claude_file_uploaded` or `claude_file_deleted` activities.

When you reconcile, also check for the chat’s `claude_chat_deleted` activity, because files deleted along with a chat have no `claude_file_deleted` activity. When your organization’s retention policy deletes a chat, the Activity Feed records no `claude_chat_deleted` activity.

If the file was deleted, its content is gone. Its activity records remain in the feed for the 6-year retention window.

### Generated file or artifact not found

**Type:** `not_found_error`

```text wrap
Generated file not found: 'claude_gen_file_01TbR8wAcCeFhJkLnPqStUvX'
```

```text wrap
Generated file content not found: 'claude_gen_file_01TbR8wAcCeFhJkLnPqStUvX'
```

```text wrap
Artifact version not found: 'claude_artifact_version_01KmNpQrSt3UvWxYz5AbCdEfG'
```

**Cause:** The ID in the path does not match a tool-generated file or artifact version readable through the Compliance API. Generated files and artifacts are usually deleted with the chat they were created in, including when a user deletes the chat in claude.ai. For exceptions, see [Content that remains after a delete](https://platform.claude.com/docs/en/manage-claude/compliance-content-data#content-that-remains-after-a-delete).

The message depends on the endpoint, the ID’s form, and what is missing, but the fix is the same. The endpoints can return these messages:

* **Generated-file metadata endpoint:** `Generated file not found`
* **Generated-file content endpoint:** `Generated file content not found` or `File content not found`
* **Either generated-file endpoint:** [`File not found`](https://platform.claude.com/docs/en/manage-claude/compliance-errors#file-not-found) or [`Chat conversation not found`](https://platform.claude.com/docs/en/manage-claude/compliance-errors#chat-not-found)
* **Either artifact endpoint:** `Artifact version not found`

**Fix:** Use [Get chat messages](https://platform.claude.com/docs/en/api/compliance/apps/chats/messages/list) to look up the chat the ID came from. Then, follow the first step that matches:

* **The chat’s `deleted_at` is populated, or a `claude_chat_deleted` activity names the chat:** The content is gone. Remove the ID from your queue.
* **The lookup returns 404:** See [Chat not found](https://platform.claude.com/docs/en/manage-claude/compliance-errors#chat-not-found). When your organization’s retention policy deletes a chat, the Activity Feed records no `claude_chat_deleted` activity.
* **The chat isn’t deleted:** Confirm the ID against the `generated_files` and `artifacts` arrays on the chat’s messages. If a file is no longer listed, it might have been deleted on its own.

### Project not found

**Type:** `not_found_error`

```text wrap
No project is found with the provided id.
```

```text wrap
No project found with provided id, or it has already been deleted.
```

**Cause:** The project ID does not exist or has been deleted. The project detail, attachments, and collaborators endpoints return the first body; `DELETE /v1/compliance/apps/projects/{project_id}` returns the second.

The API doesn’t return every project in the new projects experience, so these errors can also appear for one that still exists.

**Fix:** Reconcile against recent `claude_project_created` or `claude_project_deleted` activities. The Activity Feed continues to expose the project’s lifecycle events even after the project itself is gone. When your organization’s retention policy deletes a project, the Activity Feed records no `claude_project_deleted` activity.

### Project document not found

**Type:** `not_found_error`

```text wrap
No project document found with the provided id.
```

```text wrap
No project document found with the provided id, or it has already been deleted.
```

**Cause:** The project document ID does not exist or has been deleted. The document content and metadata endpoints return the first body; `DELETE /v1/compliance/apps/projects/documents/{document_id}` returns the second. This error applies to text project documents (`claude_proj_doc_...`), not to project files.

**Fix:** Use `GET /v1/compliance/apps/projects/{project_id}/attachments` to list current attachments. If the document is missing, it was deleted; retrieve it through a `claude_project_document_uploaded` activity record if you only need the metadata. The activity record shows who uploaded the document, when, and to which project, but not its name.

### Local session not found

**Type:** `not_found_error`

```text wrap
Local session not found.
```

**Cause:** The session ID passed to `GET /v1/compliance/apps/sessions/local/{session_id}` or `GET /v1/compliance/apps/sessions/local/{session_id}/messages` does not match a local session readable through the Compliance API. Both endpoints return this one message, without distinguishing the cause, in any of the following cases:

* The ID is not a session in an organization your key can read (including IDs that belong to another parent organization).
* The session never existed.
* [Zero data retention](https://platform.claude.com/docs/en/manage-claude/api-and-data-retention#zero-data-retention-zdr-scope) is in effect for the session.
* All of the session’s activity has aged past the retention period that applies to the organization that ran it.

The `Local session not found.` response has no transient form, because local sessions have no provisioning (`pending`) state; compare [Remote session not found](https://platform.claude.com/docs/en/manage-claude/compliance-errors#remote-session-not-found), where a `pending` session 404s until it starts. A session ID that is not a well-formed `clls_` identifier returns [400 Bad Request](https://platform.claude.com/docs/en/manage-claude/compliance-errors#400-bad-request) instead.

The local session endpoints, including the list endpoint, return a different 404 message, `Local sessions are not available.`, while the endpoints themselves are unavailable to your parent organization. That response does not depend on the session ID; no customer-side key, scope, or setting changes it, and it can be temporary. Both responses carry the `not_found_error` type; the message text is what tells them apart.

**Fix:** Confirm the session ID against `GET /v1/compliance/apps/sessions/local`; see [Sessions on users’ machines](https://platform.claude.com/docs/en/manage-claude/compliance-sessions#retrieve-local-sessions). If the session no longer appears in the list, its content has aged past retention (or the session is otherwise no longer in an organization your key can read) and its transcript is not retrievable; remove the ID from your queue. If every call, including the list, returns `Local sessions are not available.`, keep your queued session IDs and retry on your next scheduled run; if the response persists, contact your Anthropic representative and include the `request-id` response header.

### Remote session not found

**Type:** `not_found_error`

```text wrap
Remote session not found.
```

**Cause:** The session ID passed to `GET /v1/compliance/apps/sessions/remote/{session_id}/messages` does not match a session transcript readable through the Compliance API. This occurs in any of the following cases:

* The session ID (`cse_...`) does not exist or the session has been deleted.
* The session belongs to an organization your key cannot read.
* The session’s `status` is still `pending`: a pending session has no transcript yet, so the messages endpoint returns 404 until the session starts.

A session ID that is not a well-formed `cse_` identifier returns [400 Bad Request](https://platform.claude.com/docs/en/manage-claude/compliance-errors#400-bad-request) instead.

**Fix:** Confirm the session ID and its `status` against `GET /v1/compliance/apps/sessions/remote`; see [Sessions in the cloud](https://platform.claude.com/docs/en/manage-claude/compliance-sessions#retrieve-remote-sessions). If the session is `pending`, retry after it leaves that status. If the session no longer appears in the list, it has been deleted and its transcript is not retrievable.

### Organization, role, or group not found

**Type:** `not_found_error`

```text wrap
The "ce86b5f3-7c16-48b3-a9f3-e1d2c4b8a0f1" organization does not exist or the requester is not authorized to access it.
```

The organization, role, and group endpoints return a 404 `not_found_error` in the standard error format. The organization message names the `org_uuid`; the role and group messages are generic (`Role not found.`, `Group not found.`). This occurs when a path ID (`org_uuid`, `role_id`, or `group_id`) does not exist or no longer belongs to a tree the calling key can read.

**Cause:** The ID in the path does not match a record readable through the Compliance API. Roles and groups can be deleted, and organizations can be unlinked from the parent tree.

**Fix:** Verify the ID against the corresponding list endpoint, and reconcile against recent organization, role, or group activities in the [Activity Feed](https://platform.claude.com/docs/en/manage-claude/compliance-activity-feed).

### Organization settings not available

**Type:** `not_found_error`

```text wrap
organization `91012d09-e48b-438e-a489-1bebfd8fa6f9` not found in this organization's hierarchy
```

**Cause:** `GET /v1/compliance/organizations/{organization_id}/settings` returns this 404 in three cases:

* The `organization_id` is not one of the organizations that your key covers.
* The `organization_id` is not a valid UUID.
* The settings endpoint is not enabled for your parent organization.

The endpoint intentionally returns the same body in all three cases, so a 404 does not reveal whether an organization exists.

**Fix:** Verify the ID against [List organizations](https://platform.claude.com/docs/en/api/compliance/organizations/list). If a known-good organization ID still returns 404, the settings endpoint is not enabled for your parent organization; contact your Anthropic representative.

## 409 Conflict

The request is well-formed and authorized but conflicts with the resource’s current state. The body carries the `invalid_request_error` type, which 400 responses also use, so distinguish a conflict by the 409 status code rather than by `error.type`.

### Project has attached chats

**Type:** `invalid_request_error`

```text wrap
The "claude_proj_01KGp4eZNug9ri4kE35RSppq" project cannot be deleted as it has chats attached to it. Delete or detach all chats, and try deleting the project again.
```

**Cause:** `DELETE /v1/compliance/apps/projects/{project_id}` was called on a classic project (`is_coordinated` is `false`) that still has chats attached.

**Fix:** List the project’s chats with `GET /v1/compliance/apps/chats?user_ids[]={user_id}&project_ids[]={project_id}` (the `project_ids[]` filter requires at least one `user_ids[]` value; enumerate IDs through [List organization users](https://platform.claude.com/docs/en/manage-claude/compliance-org-data#list-organization-users)), delete each one with `DELETE /v1/compliance/apps/chats/{claude_chat_id}`, and then retry the project delete.

### Project has sessions this API cannot delete

**Type:** `invalid_request_error`

```text wrap
The "chan_01Hq7ZkXw3Tn5vB8mRc2LdPy" project was not deleted as it has sessions attached to it that this API cannot delete.
```

**Cause:** `DELETE /v1/compliance/apps/projects/{project_id}` was called on a project in the new projects experience. Any of these can cause the error:

* The project holds a session that this endpoint cannot delete. Examples are a thread connected to the owner’s computer and a thread session that another user owns or started.
* A chat is connected to the owner’s computer.
* The project has more than 5,000 sessions.

This request deleted nothing. Sessions that an earlier request for the project deleted stay deleted.

**Fix:** A retry returns the same response until the cause is removed. For a thread connected to the owner’s computer, the owner can do one of these:

* Disconnect the computer from the thread in Claude.
* Resolve the thread.
* Delete the thread.

Then, send the delete again.

In most cases, the owner can delete the project in Claude instead. That delete can also leave some sessions.

If neither works, contact your Anthropic representative and include the `request-id` response header.

## 429 Too Many Requests

Requests to the Compliance API are limited to **600 requests per minute for each [parent organization](https://platform.claude.com/docs/en/manage-claude/compliance-api#how-the-compliance-api-works)**. The limit is one budget shared across every key under the parent (Compliance Access Keys and the Admin API keys of all linked organizations) and across every `/v1/compliance/*` endpoint. Some requests also count against another limit for each parent organization. The remote session endpoints carry a second request budget, and their list has a lower limit for requests with `order_by=updated_at`. The Security posture endpoint has a lower limit of its own. For a standalone Claude Console organization, which has no parent organization, the 600-request budget applies to the organization itself and is shared across its Admin API keys. Contact your Anthropic representative if your integration needs a higher limit.

One 429 is different: on a very large session, the local session messages endpoint might return [Server busy reading large transcripts](https://platform.claude.com/docs/en/manage-claude/compliance-errors#server-busy-reading-large-transcripts), which is not a rate limit and not a limit on your organization. Its entry, at the end of this section, says how to identify it and what to do.

Once your API key authenticates, Compliance API responses report the shared budget, so your client can throttle proactively instead of waiting for a 429. Responses from Security posture, and from the remote session list with `order_by=updated_at`, can report their own limit instead, as described later in this section. Each response uses the standard [rate-limit response headers](https://platform.claude.com/docs/en/api/rate-limits#response-headers):

* `anthropic-ratelimit-requests-limit` is the per-minute request budget.
* `anthropic-ratelimit-requests-remaining` is the budget left in the current window.
* `anthropic-ratelimit-requests-reset` is the RFC 3339 timestamp when the window resets and the full budget is restored.

A 429 response also carries a `retry-after` header with the number of seconds to wait before sending the next request. This value might include a small safety margin beyond `anthropic-ratelimit-requests-reset`; honor `retry-after`.

```http
HTTP/1.1 429 Too Many Requests
date: Tue, 21 Apr 2026 14:38:02 GMT
retry-after: 25
anthropic-ratelimit-requests-limit: 600
anthropic-ratelimit-requests-remaining: 0
anthropic-ratelimit-requests-reset: 2026-04-21T14:38:25Z
```

```json
{
  "error": {
    "type": "rate_limit_error",
    "message": "Compliance API rate limit of 600 requests per minute per parent organization has been exceeded. Retry after the time indicated by the retry-after header. Quote the request-id response header when contacting Anthropic support."
  }
}
```

**Cause:** Your requests exhausted one of these limits:

* The shared limit. Your parent organization (or standalone Claude Console organization) sent more than 600 requests to `/v1/compliance/*` in a 1-minute window. The count covers all keys that share its budget.
* The remote session endpoints’ second request budget.
* The remote session list’s limit for `order_by=updated_at`.
* The Security posture endpoint’s own limit.
* A separate delete budget for your parent organization. A project or file delete in the new projects experience can exhaust it.

The rest of this section describes the limits after the first.

**Fix:** Wait the number of seconds in the `retry-after` header, then retry. If the header is absent (for example, stripped by an intermediary), fall back to exponential backoff (start at 1 second, double up to 60 seconds). Do not advance your pagination cursor on a 429: the failed request returned no data, so the cursor from the last successful page is still correct.

Requests that fail authentication (a missing or unrecognized key, or a Claude API key rather than a Compliance Access Key or Admin API key) are rejected before the rate limiter and do not consume quota. A valid key that lacks the endpoint’s required scope consumes one quota unit before the 403 is returned. On Security posture, the scope is checked before the rate limit, so that 403 uses no quota. That endpoint also has a lower limit of its own, keyed to your parent organization like the shared limit. A request there that the shared limit lets through also counts against the endpoint’s own limit, so a request that the endpoint’s own limit refuses has still used one request of the shared limit. The endpoint’s `anthropic-ratelimit-requests-*` headers describe the limit that refused the request, or else the one with fewer requests left. A 404 counts against both limits when Security posture isn’t available to the requested organization, when the Security posture page has been turned off for that organization, or when the endpoint doesn’t serve that organization.

The [local session endpoints](https://platform.claude.com/docs/en/manage-claude/compliance-sessions#retrieve-local-sessions) count only against the shared limit. The [remote session endpoints](https://platform.claude.com/docs/en/manage-claude/compliance-sessions#retrieve-remote-sessions) also carry a second request budget, keyed to your parent organization like the shared limit, on top of it. A 429 from that budget carries a `retry-after` header that is always `1` (a minimum wait, not the actual reset time). Any `anthropic-ratelimit-*` headers on that response describe the shared limit rather than this budget, so back off exponentially if the 429 repeats. A remote session list request with `order_by=updated_at` that the shared limit lets through also counts against a lower limit for that order. Its `anthropic-ratelimit-requests-*` headers describe whichever of these two limits refused the request, or else the one of the two with fewer requests left. One 429 comes from no request budget: [Server busy reading large transcripts](https://platform.claude.com/docs/en/manage-claude/compliance-errors#server-busy-reading-large-transcripts), which only the local session messages endpoint returns.

These deletes in the new projects experience also count against a delete budget for your parent organization, on top of the shared limit:

* The project delete (`DELETE /v1/compliance/apps/projects/{project_id}`) on a project in the new projects experience
* The file delete (`DELETE /v1/compliance/apps/chats/files/{claude_file_id}`) on one of its files

A 429 from that budget carries a `retry-after` header of `1`. That is a minimum wait, so back off exponentially if the 429 repeats. For how a project delete proceeds over several calls, see [Delete a project or file in the new projects experience](https://platform.claude.com/docs/en/manage-claude/compliance-content-data#delete-a-project-or-file-in-the-new-projects-experience).

If you poll the [Activity Feed](https://platform.claude.com/docs/en/manage-claude/compliance-activity-feed) on a schedule, budget your aggregate request rate (across all keys, linked organizations, and concurrent workers) below the shared limit. Watch `anthropic-ratelimit-requests-remaining` to slow down before you reach it. See [Design your compliance integration](https://platform.claude.com/docs/en/manage-claude/compliance-integration-patterns#choose-a-feed-consumption-pattern) for choosing between window-polling and cursor-driven ingestion.

### Server busy reading large transcripts

**Type:** `rate_limit_error`

**Error code:** `transcript_read_server_busy`, returned in `error.details.error_code`

```text wrap
Too many large session transcripts are being read at once. This is not a limit on your organization. Retry this request after the number of seconds in the retry-after header.
```

**Cause:** `GET /v1/compliance/apps/sessions/local/{session_id}/messages` might return this 429 for a page of a very large session. Only this endpoint returns this error, and it might occur with either `order` value. It is not a rate limit and not a limit on your organization: it does not mean you exceeded the shared limit or any other request budget. This error shares the 429 status code and the `rate_limit_error` type with the rate-limit responses, so identify it by its error code, not by the message text, which might be reworded.

**Fix:** Wait the number of seconds in the `retry-after` header, then send the same request again, unchanged: keep the same `page` value, or none if the request had none. If the retry returns this error again, wait and retry in the same way. If the `retry-after` header is absent, fall back to exponential backoff (start at 1 second, double up to 60 seconds). If this error keeps recurring across runs, contact your Anthropic representative and include the `request-id` response header.

## 500 Internal Server Error

A 500 from the Compliance API carries an `x-should-retry: false` response header when the failure is deterministic. The Anthropic SDK honors this header automatically. If you use a generic HTTP retry library that retries on every 5xx, suppress retries when `x-should-retry` is `false`; retrying this error fails identically on every attempt.

A 500 without the `x-should-retry: false` header is transient. Retry it with exponential backoff (start at 1 second, double up to 60 seconds). The same applies to 502, 503, 504, and 529 responses, except for these 503s:

* A small set of [local session 503s](https://platform.claude.com/docs/en/manage-claude/compliance-errors#local-sessions-temporarily-unavailable). They depend on an organization’s settings or encryption key rather than on load.
* A 503 whose `error.details.error_code` is `deletion_not_run` and that carries `x-should-retry: false`. See [Delete not run](https://platform.claude.com/docs/en/manage-claude/compliance-errors#delete-not-run).
* A 503 whose code is `organization_data_location_unknown`. See [Delete not run](https://platform.claude.com/docs/en/manage-claude/compliance-errors#delete-not-run).
* A Security posture 503, which can keep recurring for one organization. See [Security posture errors](https://platform.claude.com/docs/en/manage-claude/compliance-security-posture/results-reference#handle-errors).

On the project and file deletes for the new projects experience, a 503 with no error code means that the delete might have run in part or in full. Retry it as you would after a timeout. See [Delete a project or file in the new projects experience](https://platform.claude.com/docs/en/manage-claude/compliance-content-data#delete-a-project-or-file-in-the-new-projects-experience).

See [Claude API errors](https://platform.claude.com/docs/en/api/errors) for the platform-wide retry semantics.

### Local sessions temporarily unavailable

**Type:** `overloaded_error`

```text wrap
The local-sessions index is temporarily unavailable. Try again shortly.
```

```text wrap
Captured content is temporarily unavailable. Try again shortly.
```

```text wrap
The local-sessions index cannot currently evaluate retention overrides for this page. Try again later.
```

```text wrap
The tags of one or more sessions can't be read right now. Try again after the number of seconds in the `Retry-After` header.
```

**Cause:** The [local session endpoints](https://platform.claude.com/docs/en/manage-claude/compliance-sessions#retrieve-local-sessions) return 503 with one of these bodies. All four share the `overloaded_error` type, so this is one of the few errors on this page where you need the message text, not `error.type`, to tell the conditions apart:

* The `index is temporarily unavailable` body means session listings are briefly unavailable because of load or a backend condition. This is transient.
* The `Captured content` body means a session’s transcript content cannot be returned right now. This is usually transient too. In organizations that use [customer-managed encryption keys](https://platform.claude.com/docs/en/manage-claude/cmek), the messages endpoint also returns this body for every page that contains content your customer-managed key cannot decrypt, for example because you disabled, revoked, or destroyed the key, or because the key cannot be reached. In that case the error persists for as long as the key cannot be used. The message text is the same either way, so the only signal that the key is the cause is that the error keeps recurring for that organization. An unusable key is never reported as `not_captured`.
* The `retention overrides` body means a retention or data-handling setting that applies to one or more sessions in the requested range could not be evaluated yet. On the retrieve and messages endpoints it reads `for this session` instead of `for this page`. It depends on the data and settings of the organization that ran the session rather than on load, and it can persist for an extended period.
* The `tags of one or more sessions` body means the API cannot read a [session’s tags](https://platform.claude.com/docs/en/manage-claude/compliance-sessions#tags-on-a-local-session).

**Fix:** Handle each body as follows:

* For the two `Try again shortly.` bodies, retry with exponential backoff and do not advance your `page` cursor, because the failed request returned no data.
* If the `Captured content` body keeps recurring on the messages endpoint for an organization that uses a customer-managed key, treat it as persistent: stop walking that organization’s transcripts and check the key’s status in your key management service. Transcripts in other linked organizations, and session metadata everywhere, are unaffected. If you retry on a later run, restart each session’s walk without `page`, because messages page cursors expire 24 hours after the walk’s first page.
* For the `Try again later.` body, do not hold a walk open waiting for it to clear. On the list endpoint, either retry later by restarting without the `page` parameter (a list page token older than 24 hours is still accepted but is re-evaluated against the current retention boundary, so a parked walk can skip sessions), or narrow the `created_at` window until the request succeeds and export the skipped range separately on a later run. On the retrieve and messages endpoints, skip that session ID, continue with the rest of your export, and retry the session on a later run. Messages page cursors expire 24 hours after the walk’s first page, so restart that session’s walk without `page` when you return to it.
* For the `tags of one or more sessions` body, retry with exponential backoff, waiting at least the number of seconds in the `retry-after` header. Do not advance your `page` cursor.

If any of these conditions recurs across runs, contact your Anthropic representative and include the `request-id` response header. For the customer-managed key case, do this only if the error continues while that key is usable.

For service-wide incidents, check [status.anthropic.com](https://status.anthropic.com).

### Delete not run

**Type:** `overloaded_error`

**Error code:** `deletion_not_run`, returned in `error.details.error_code`

```text wrap
The delete was not run, and nothing was deleted.
```

**Cause:** One of these deletes could not run:

* `DELETE /v1/compliance/apps/projects/{project_id}` on a project in the [new projects experience](https://platform.claude.com/docs/en/manage-claude/compliance-content-data#the-new-projects-experience)
* `DELETE /v1/compliance/apps/chats/files/{claude_file_id}` on one of its files

This request deleted nothing. But an earlier request for the same project might have deleted some of its sessions.

These endpoints can also return a 503 with the error code `organization_data_location_unknown` and this body:

```text wrap
Anthropic cannot establish where an organization's data is stored, so nothing was deleted.
```

**Fix:** Check the `x-should-retry` response header:

* If it is `true`, retry with exponential backoff. The condition can last for a while.
* If it is `false`, do not retry, because a retry returns the same response. The header is always `false` for `organization_data_location_unknown`.

An earlier call might already have deleted the project. To check, see [Delete a project or file in the new projects experience](https://platform.claude.com/docs/en/manage-claude/compliance-content-data#delete-a-project-or-file-in-the-new-projects-experience). If you still need the content deleted, contact your Anthropic representative and include the `request-id` response header.

## Next steps

<CardGroup cols={2}>
  <Card title="Compliance API FAQ" href="https://platform.claude.com/docs/en/manage-claude/compliance-faq">
    Common questions about access, scopes, retention, and integration.
  </Card>

  <Card title="Claude API errors" href="https://platform.claude.com/docs/en/api/errors">
    The platform-wide error catalog and retry semantics.
  </Card>
</CardGroup>
