---
title: Compliance API FAQ
url: https://platform.claude.com/docs/en/manage-claude/compliance-faq
description: Answers to common questions about Compliance API access, scopes, retention, and integration.
---

<Note>
  To enable the Compliance API, see [Set up the Compliance API](https://platform.claude.com/docs/en/manage-claude/compliance-api-access).
</Note>

## Access and scopes

<AccordionGroup>
  <Accordion title="Who can enable the Compliance API?">
    For Claude Enterprise, the primary owner enables it for every linked organization at once. Under [Centralized Management](https://support.claude.com/en/articles/18232924-get-started-with-centralized-management), a parent organization owner does. For an eligible standalone Claude Console organization, an organization admin enables it. For other organizations, including those with Enterprise Frontier Safeguards, see [Set up the Compliance API](https://platform.claude.com/docs/en/manage-claude/compliance-api-access#set-up-the-compliance-api).
  </Accordion>

  <Accordion title="Can I turn the Compliance API off after enabling it in Claude Console?">
    In a standalone Claude Console organization without [Enterprise Frontier Safeguards](https://platform.claude.com/docs/en/manage-claude/enterprise-frontier-safeguards/overview), an organization admin can turn off the **Compliance API** toggle. Activity that isn’t recorded while the Compliance API is off can’t be recovered later. See [Turn off the Compliance API](https://platform.claude.com/docs/en/manage-claude/compliance-api-access#turn-off-the-compliance-api).
  </Accordion>

  <Accordion title="Does turning the Compliance API off delete events that were already captured?">
    No. Events that were already recorded aren’t deleted, and recording resumes when the Compliance API is turned back on. See [Turn off the Compliance API](https://platform.claude.com/docs/en/manage-claude/compliance-api-access#turn-off-the-compliance-api).
  </Accordion>

  <Accordion title="Is turning the Compliance API off in Claude Console recorded anywhere?">
    Yes. When the Compliance API is turned off (or back on) in Claude Console, the change is recorded as an `org_compliance_api_settings_updated` activity in the [Activity Feed](https://platform.claude.com/docs/en/manage-claude/compliance-activity-feed), so your audit trail shows who changed the setting and when. This activity is an exception: the disable is recorded even though other activity is not recorded while the Compliance API is off. Access Transparency events are also an exception.
  </Accordion>

  <Accordion title="Why doesn’t my parent organization appear in Claude Console when creating an Admin API key?">
    This is expected. A Claude Enterprise parent organization centralizes identity across all linked organizations; it does not carry workloads, and it does not appear in Claude Console at all. Claude Console only ever shows the Claude Console organizations linked beneath the parent.

    To call the Compliance API, you create one of two key types instead:

    * **For full Compliance API access ([Activity Feed](https://platform.claude.com/docs/en/manage-claude/compliance-activity-feed) plus chats, files, projects, sessions, users, organization metadata, and organization settings),** the primary owner or an organization owner creates a [Compliance Access Key](https://platform.claude.com/docs/en/manage-claude/compliance-api-access#set-up-the-compliance-api) in claude.ai.
    * **For Activity Feed access,** an organization admin creates a [Console Admin API key](https://platform.claude.com/docs/en/manage-claude/compliance-api-access#create-an-admin-api-key) in Claude Console. The key carries the `read:compliance_activities` scope only if the admin creates it while the Compliance API is enabled for the organization. For what else the key reaches, see [Which key do you need?](https://platform.claude.com/docs/en/manage-claude/compliance-api-access#which-key-do-you-need) on the Compliance API setup page.
  </Accordion>

  <Accordion title="Can I use my regular Claude API key with the Compliance API?">
    No. A Claude API key (`sk-ant-api03-...`) authenticates calls to Claude models on the Claude API, not calls to `/v1/compliance/*`. Instead, use a Compliance Access Key (`sk-ant-api01-...`) or an Admin API key (`sk-ant-admin01-...`). See [Which key do you need?](https://platform.claude.com/docs/en/manage-claude/compliance-api-access#which-key-do-you-need) for the full mapping.

    On [Claude Models on Google Cloud (Anthropic managed)](https://platform.claude.com/docs/en/build-with-claude/claude-models-on-google-cloud/anthropic-managed) and [Claude Platform on AWS](https://platform.claude.com/docs/en/build-with-claude/claude-platform-on-aws), use the platform’s credentials instead of a key. See [How the Compliance API works](https://platform.claude.com/docs/en/manage-claude/compliance-api#how-the-compliance-api-works).
  </Accordion>

  <Accordion title="Why does my Admin API key return 403 on chat or file endpoints?">
    These endpoints require a scope that only a Compliance Access Key created in claude.ai can carry. Calling a content or directory endpoint with a Console Admin API key returns a 403 naming the scope that endpoint family requires:

    | Scope | Endpoint families |
    | ----- | ----- |
    | `read:compliance_user_data` | Chats, files, projects, project attachments, sessions, users, and group members |
    | `read:compliance_org_data` | Organizations, roles, groups, and effective organization settings |

    For example, listing chats returns the following response.

    ```json Response
    {
      "error": {
        "type": "permission_error",
        "message": "Missing required scopes. Got: ['api:admin', 'read:compliance_activities'] Needed one of: ['read:compliance_user_data', 'read:org_audit']"
      }
    }
    ```

    To access content endpoints, [create a Compliance Access Key](https://platform.claude.com/docs/en/manage-claude/compliance-api-access#set-up-the-compliance-api) with `read:compliance_user_data` (and `delete:compliance_user_data` for deletes), or `read:compliance_org_data` for organization, role, group, and effective-settings endpoints. A standalone Claude Console organization (one with no parent organization) cannot create a Compliance Access Key, so the content endpoints are not available to it. See [Handle Compliance API errors](https://platform.claude.com/docs/en/manage-claude/compliance-errors#403-forbidden) for the full per-endpoint catalog.
  </Accordion>
</AccordionGroup>

## Data coverage and retention

<AccordionGroup>
  <Accordion title="How far back does the Activity Feed go?">
    The Activity Feed retains 6 years of organization activity, and new events are queryable within 1 minute of occurring. The feed reaches back at most to the point the Compliance API was first enabled for your organization: recording is not retroactive, and activity from before enablement is not backfilled. Access Transparency events are an exception. If your organization is enrolled in [Access Transparency](https://platform.claude.com/docs/en/manage-claude/access-transparency), these events are recorded even while the Compliance API is off. The feed can therefore include some from before the Compliance API was first enabled. Activity Feed retention is independent of your organization’s content retention policy: chat, file, and project content follows the retention rules configured for your organization (indefinite by default), unless a user deletes it sooner.
  </Accordion>

  <Accordion title="Does the Activity Feed include prompt or message content?">
    No. The Activity Feed records who did what and when (authentication, chat creation, file uploads, project changes, administrative actions, and similar resource events), but it does not capture the prompt text or model responses inside chats or messages.

    To retrieve message bodies and file contents, use the chat, message, and file endpoints with a Compliance Access Key carrying `read:compliance_user_data`. The same key and scope retrieve transcripts of sessions on users’ machines (such as Cowork and Claude Code sessions) through the [local session endpoints](https://platform.claude.com/docs/en/manage-claude/compliance-sessions#retrieve-local-sessions), and transcripts of Cowork and Claude Tag sessions in the cloud, and of sessions in the new projects experience, through the [remote session endpoints](https://platform.claude.com/docs/en/manage-claude/compliance-sessions#retrieve-remote-sessions). These endpoints serve Claude Enterprise content only; Claude Console workloads, and Claude API workloads authenticated with an API key, expose administrative and resource events through the Activity Feed but do not expose prompt text or model responses through the Compliance API. The exception is a [flagged message](https://platform.claude.com/docs/en/manage-claude/enterprise-frontier-safeguards/safety-cases-api#read-a-message) that the Safety Cases API returns.
  </Accordion>

  <Accordion title="Do sessions in Cowork, Claude Code, and other Claude apps and add-ins appear in the Compliance API?">
    Yes, with some exceptions. Two endpoint families return them:

    * **Local sessions:** The [local session endpoints](https://platform.claude.com/docs/en/manage-claude/compliance-sessions#retrieve-local-sessions) return Cowork, Claude Code, and other sessions that users run on their machines or in Claude add-ins while signed in with their Claude Enterprise account.
    * **Remote sessions:** The [remote session endpoints](https://platform.claude.com/docs/en/manage-claude/compliance-sessions#retrieve-remote-sessions) return Cowork sessions that run in the cloud and Claude Tag sessions started in Slack. They also return sessions in the [new projects experience](https://platform.claude.com/docs/en/manage-claude/compliance-content-data#the-new-projects-experience).

    Both families use your existing Compliance Access Key with `read:compliance_user_data`.

    Neither family returns [Claude Code cloud sessions](https://code.claude.com/docs/en/claude-code-on-the-web), unless they belong to a project in the new projects experience. For the products that each family covers and the other sessions that neither returns, see [Endpoint families and coverage](https://platform.claude.com/docs/en/manage-claude/compliance-sessions#endpoint-families-and-coverage).

    The local and remote session endpoints are stable for Cowork, Claude Code, and Claude for Microsoft 365 sessions. Coverage of sessions in Claude Science, the Claude add-ins for Google Docs, Google Sheets, and Google Slides, Claude in Chrome, Claude Tag, and the new projects experience is in beta.
  </Accordion>

  <Accordion title="Do scheduled tasks that run in the cloud appear in the Compliance API?">
    It depends on the product:

    * **Cowork:** Runs appear as [remote sessions](https://platform.claude.com/docs/en/manage-claude/compliance-sessions#retrieve-remote-sessions) with the same owner as the task. A session’s `scheduled_task_id` field identifies the task whose run started the session.
    * **Claude Code:** Each run of a [cloud scheduled task](https://code.claude.com/docs/en/routines) is a Claude Code cloud session, so the session endpoints usually don’t return it. They can return a run that belongs to a project in the [new projects experience](https://platform.claude.com/docs/en/manage-claude/compliance-content-data#the-new-projects-experience) (see the [`project_ids[]` filter](https://platform.claude.com/docs/en/manage-claude/compliance-sessions#list-a-projects-sessions)).

    See [Limits for scheduled tasks](https://platform.claude.com/docs/en/manage-claude/compliance-sessions#limits-for-scheduled-tasks).
  </Accordion>

  <Accordion title="What do session transcripts include?">
    Local and remote session transcripts both carry user prompts, assistant responses, and tool calls and results. For local sessions (on users’ machines), that is what Claude was asked to do and what it returned, not what occurred on the device.

    | Data | Local sessions (on users’ machines) | Remote sessions (in the cloud) |
    | ----- | ----- | ----- |
    | User prompts | Yes; returned as `text` blocks. | Yes; returned as `text` blocks. |
    | Assistant responses | Yes; text output only. | Yes; text output only. |
    | Tool calls and results | Yes; each `tool_use` input and each `text` entry in a `tool_result` is truncated to 10,000 bytes by default (up to about 1 MiB each on request). | Yes; each `tool_use` input and each `text` entry in a `tool_result` is truncated to 10,000 bytes by default (up to about 1 MiB each on request). |
    | File contents and file names | Yes; text that Claude reads through tools appears in the transcript, subject to the same truncation. Images, PDFs, and other binary or structured content appear only as placeholder `text` blocks. File names appear in tool-call inputs and outputs. | Yes; file contents and file names appear in the transcript through tool-call inputs and outputs (text only; other content is omitted). |
    | Artifacts | Yes; generated content appears inside tool-call inputs in the transcript. | Yes; generated content appears inside tool-call inputs in the transcript. |
    | Skills | Yes; skill content appears when the client sends it as message content, and it is not distinguished from other user text. | Yes; skill content appears in the transcript. |
    | Session metadata | Yes; owner (`user.id` and email address), organization, workspace, `product_surface`, `created_at`, and `updated_at`, from the list and retrieve endpoints. Local sessions carry no `status`. | Yes; owner, organization, status, timestamps, `product_surface`, and `scheduled_task_id`, from the list endpoint. |
    | Thinking blocks | No. | No. |
    | Images and other non-text content | No; each image, PDF, or other binary or structured block appears as a placeholder `text` block (for example, `[image content not shown]`) with `truncated` set to `true`. Raw file bytes are never returned. | No; non-text blocks are omitted, and raw file bytes are never returned. |
    | Token usage, cost, and latency | No; token usage and cost are available through the [Claude Enterprise Analytics API](https://platform.claude.com/docs/en/manage-claude/analytics-api#get-access-to-the-claude-enterprise-analytics-api). | No; token usage and cost are available through the [Claude Enterprise Analytics API](https://platform.claude.com/docs/en/manage-claude/analytics-api#get-access-to-the-claude-enterprise-analytics-api). |

    Remote session transcripts do not include every message that Claude received, and not every `user` message is from a person. See [What remote session transcripts leave out](https://platform.claude.com/docs/en/manage-claude/compliance-sessions#remote-transcript-gaps).

    See [Sessions on users’ machines](https://platform.claude.com/docs/en/manage-claude/compliance-sessions#retrieve-local-sessions) and [Sessions in the cloud](https://platform.claude.com/docs/en/manage-claude/compliance-sessions#retrieve-remote-sessions) for the endpoints and parameters.
  </Accordion>

  <Accordion title="How does session coverage compare with OpenTelemetry logging (OTEL) for Cowork and Claude Code?">
    [Cowork’s OpenTelemetry logging](https://support.claude.com/en/articles/14477985-monitor-claude-cowork-activity-with-opentelemetry) and [Claude Code monitoring](https://code.claude.com/docs/en/monitoring-usage) overlap with the session endpoints but answer different needs: OTEL streams per-event telemetry to infrastructure you run as activity occurs, whereas the Compliance API lets you retrieve retained per-session transcripts from Anthropic after the fact. OTEL can also capture prompts and responses, but Anthropic recommends the Compliance API for retrieving the content of Cowork and Claude Code sessions. For a table comparing local sessions, remote sessions, and OTEL, see the introduction to [Retrieve session transcripts](https://platform.claude.com/docs/en/manage-claude/compliance-sessions).

    OTEL events and Compliance API records share organization and user identifiers, so you can join them.
  </Accordion>

  <Accordion title="Is deleted content recoverable through the Compliance API?">
    No. You cannot recover content deleted through the Compliance API, chat content deleted by users in claude.ai, or deleted remote sessions. Export anything you need to retain before it’s deleted. See [Plan content retention](https://platform.claude.com/docs/en/manage-claude/compliance-integration-patterns#plan-content-retention).
  </Accordion>

  <Accordion title="What does the Compliance API not capture?">
    The Compliance API has known coverage boundaries: the Activity Feed records resource events but not prompt or response text, Claude Console and Claude API workloads authenticated with an API key expose no message content apart from [flagged messages](https://platform.claude.com/docs/en/manage-claude/enterprise-frontier-safeguards/safety-cases-api#read-a-message) that the Safety Cases API returns, and content removed by your retention policy, deleted by a user in claude.ai, or hard-deleted through the Compliance API is not recoverable. For the full coverage boundaries and delivery contract, see [Delivery guarantees and completeness](https://platform.claude.com/docs/en/manage-claude/compliance-integration-patterns#delivery-guarantees-and-completeness).

    Session transcripts have boundaries of their own. Local sessions are captured only as their requests reach the Claude API, so on-device activity that never reaches the API is not captured. Claude Code sessions authenticated with a Claude Console Developer API key, Claude Code sessions run through a third-party cloud platform (Amazon Bedrock, Google Cloud, or Microsoft Foundry), and [Claude Code cloud sessions](https://code.claude.com/docs/en/claude-code-on-the-web) (including Claude Code cloud scheduled tasks, formerly routines), which run on cloud infrastructure instead of the user’s machine, are not captured either, unless the cloud session belongs to a project in the [new projects experience](https://platform.claude.com/docs/en/manage-claude/compliance-content-data#the-new-projects-experience); organizations with HIPAA readiness enabled get local session data for Cowork and Claude Code only, stored for 30 days; and sessions for which zero data retention is in effect are excluded. No session transcript, local or remote, includes thinking blocks or tool definitions. Organizations that use [customer-managed encryption keys](https://platform.claude.com/docs/en/manage-claude/cmek) receive local session transcripts as usual. While the key cannot be used, the messages endpoint returns [503 Service Unavailable](https://platform.claude.com/docs/en/manage-claude/compliance-errors#local-sessions-temporarily-unavailable) instead of transcript content, and session metadata is still listed.

    No Compliance API endpoint lists an organization’s Cowork scheduled tasks or Claude Code cloud scheduled tasks. The Activity Feed does not record when a user creates, edits, or deletes one. Deleting a task also deletes the sessions that its runs started. See [Limits for scheduled tasks](https://platform.claude.com/docs/en/manage-claude/compliance-sessions#limits-for-scheduled-tasks).
  </Accordion>
</AccordionGroup>

## Integration and pagination

<AccordionGroup>
  <Accordion title="How do I correlate Compliance API records with my SIEM?">
    Join `Activity` records to your SIEM on `actor.user_id`, `actor.email_address`, `actor.ip_address`, `actor.user_agent`, and `created_at`. See [Design your compliance integration](https://platform.claude.com/docs/en/manage-claude/compliance-integration-patterns#correlate-with-your-siem) for the join-key table and consumption patterns.
  </Accordion>

  <Accordion title="Can one customer have multiple organizations under one parent?">
    Yes. A Claude Enterprise parent organization can have many linked claude.ai and Claude Console organizations, such as separate ones for production and staging. They share identity, SSO, and SCIM, and each one keeps its own billing, members, projects, and API keys. To list them with one key, see [List organizations](https://platform.claude.com/docs/en/manage-claude/compliance-org-data#list-organizations).
  </Accordion>

  <Accordion title="Are activities returned in order, and how do I detect when I have caught up to real time?">
    Activities are returned newest first, with ties in `created_at` broken by activity ID. To catch up, walk pages forward by `before_id` until `has_more` is `false`; that final response’s `first_id` is your new cursor and you have reached the present. The full loop, including initial backfill and the safety conditions on cursor persistence, is in [Cursor-driven incremental reads](https://platform.claude.com/docs/en/manage-claude/compliance-integration-patterns#cursor-driven-incremental-reads).
  </Accordion>

  <Accordion title="How do I get a sandbox to test the Compliance API?">
    To test only the [Activity Feed](https://platform.claude.com/docs/en/manage-claude/compliance-activity-feed), you do not need a Claude Enterprise organization: an organization admin can [enable the Compliance API](https://platform.claude.com/docs/en/manage-claude/compliance-api-access#set-up-the-compliance-api) on an eligible standalone Claude Console test organization and query the feed with a new Admin API key. If that organization’s [Compliance](https://platform.claude.com/data-controls/compliance) page (`platform.claude.com/data-controls/compliance`) in the Claude Console shows a page-not-found error, or doesn’t show the **Compliance API** section, the organization is not eligible for self-service enablement.

    To test every endpoint, set up a Claude Enterprise sandbox organization linked to a Claude Console organization under the same parent. This lets the sandbox exercise both the Activity Feed (through an Admin API key) and the chat, file, project, and session endpoints (through a Compliance Access Key).

    1. **Provision the Claude Enterprise organization.** Contact your Anthropic representative to set up a Claude Enterprise sandbox organization. On an existing Claude Enterprise organization, the primary owner can [enable the Compliance API directly in claude.ai](https://platform.claude.com/docs/en/manage-claude/compliance-api-access#set-up-the-compliance-api).
    2. **Create the Claude Console organization.** Create a Claude Console organization yourself at `platform.claude.com` using the same email address.
    3. **Link the two organizations.** Sign in as the primary owner of the Claude Enterprise organization and go to the [Organization and access](https://claude.ai/admin-settings/organization) page under **Organization settings** in claude.ai. Use the **Merge organizations** section to link the two under a shared parent. The section appears only when your organization has a parent organization and a verified domain. To verify a domain, follow the **Verify your domain(s)** step in [Set up single sign-on (SSO)](https://support.claude.com/en/articles/13132885-set-up-single-sign-on-sso). The section is hidden if your organization is a hybrid deployment or your parent organization is enrolled in [Centralized Management](https://support.claude.com/en/articles/18232924-get-started-with-centralized-management).

    Once linked, follow [Set up the Compliance API](https://platform.claude.com/docs/en/manage-claude/compliance-api-access) to create keys and start querying. Test organizations use the same enablement process as production organizations.
  </Accordion>
</AccordionGroup>
